---
title: Tool use with Claude
url: https://platform.claude.com/docs/en/agents-and-tools/tool-use/overview
description: Connect Claude to external tools and APIs. See where tools run, when Claude calls them, and which tool fits your task.
---

Tool use (also called function calling) lets Claude call functions that you define or that Anthropic provides. Claude determines when to call a tool based on the user’s request and the tool’s description. It then returns a structured call that your application runs (client tools) or that Anthropic runs (server tools).

Here’s a minimal example using a server tool, the [Web search tool](https://platform.claude.com/docs/en/agents-and-tools/tool-use/web-search-tool), which Anthropic runs for you:

<CodeGroup>
  ```bash cURL
  curl https://api.anthropic.com/v1/messages \
    -H "x-api-key: $ANTHROPIC_API_KEY" \
    -H "anthropic-version: 2026-10-21" \
    -H "content-type: application/json" \
    -d '{
      "model": "claude-opus-5-6",
      "max_tokens": 4096,
      "tools": [{"type": "web_search_20260209", "name": "web_search"}],
      "messages": [{"role": "user", "content": "What is the latest on the Mars rover?"}]
    }'
  ```

  ```bash CLI
  ant messages create \
    --model claude-opus-5-6 \
    --max-tokens 4096 \
    --tool '{type: web_search_20260209, name: web_search}' \
    --message '{role: user, content: "What is the latest on the Mars rover?"}'
  ```

  ```python Python
  client = anthropic.Anthropic()
  response = client.messages.create(
      model="claude-opus-5-6",
      max_tokens=4096,
      tools=[{"type": "web_search_20260209", "name": "web_search"}],
      messages=[{"role": "user", "content": "What is the latest on the Mars rover?"}],
  )
  print(response.content)
  ```

  ```typescript TypeScript
  const client = new Anthropic();
  const response = await client.messages.create({
    model: "claude-opus-5-6",
    max_tokens: 4096,
    tools: [{ type: "web_search_20260209", name: "web_search" }],
    messages: [{ role: "user", content: "What is the latest on the Mars rover?" }]
  });
  console.log(response.content);
  ```

  ```csharp C#
  AnthropicClient client = new();

  var parameters = new MessageCreateParams
  {
      Model = Model.ClaudeOpus5_6,
      MaxTokens = 4096,
      Tools = [new ToolUnion(new WebSearchTool20260209())],
      Messages = [new UserMessageParam { Content = "What is the latest on the Mars rover?" }]
  };

  var message = await client.Messages.Create(parameters);
  Console.WriteLine(message.Content);
  ```

  ```go Go
  client := anthropic.NewClient()

  response, err := client.Messages.New(context.TODO(), anthropic.MessageNewParams{
  	Model:     anthropic.ModelClaudeOpus5_6,
  	MaxTokens: 4096,
  	Tools: []anthropic.ToolUnionParam{
  		{OfWebSearchTool20260209: &anthropic.WebSearchTool20260209Param{}},
  	},
  	Messages: []anthropic.MessageParam{
  		anthropic.NewUserMessage(anthropic.NewTextBlock("What is the latest on the Mars rover?")),
  	},
  })
  if err != nil {
  	log.Fatal(err)
  }
  fmt.Println(response.Content)
  ```

  ```java Java
  import com.anthropic.models.messages.WebSearchTool20260209;

  void main() {
      AnthropicClient client = AnthropicOkHttpClient.fromEnv();

      MessageCreateParams params = MessageCreateParams.builder()
          .model(Model.CLAUDE_OPUS_5_6)
          .maxTokens(4096L)
          .addTool(WebSearchTool20260209.builder().build())
          .addUserMessage("What is the latest on the Mars rover?")
          .build();

      Message response = client.messages().create(params);
      IO.println(response.content());
  }
  ```

  ```php PHP
  $client = new Client();

  $message = $client->messages->create(
      model: 'claude-opus-5-6',
      maxTokens: 4096,
      tools: [
          ['type' => 'web_search_20260209', 'name' => 'web_search'],
      ],
      messages: [
          ['role' => 'user', 'content' => 'What is the latest on the Mars rover?'],
      ],
  );

  echo $message;
  ```

  ```ruby Ruby
  client = Anthropic::Client.new

  message = client.messages.create(
    model: Anthropic::Model::CLAUDE_OPUS_5_6,
    max_tokens: 4096,
    tools: [{ type: "web_search_20260209", name: "web_search" }],
    messages: [{ role: "user", content: "What is the latest on the Mars rover?" }]
  )
  puts message.content
  ```

  ```rust Rust
  let client = Client::from_env()?;

  let question = MessageParam::user("What is the latest on the Mars rover?");
  let params = MessageCreateParams::builder()
      .model(Model::ClaudeOpus5_6)
      .max_tokens(4096)
      .messages([question])
      .add_tool(WebSearchTool20260209::new())
      .build();
  let response = client.messages().create(params).await?;
  println!("{:#?}", response.content);
  ```
</CodeGroup>

Claude runs the search on Anthropic’s infrastructure and returns the cited results in the same response. To have Claude call a function that you define, pass a tool with an `input_schema`, then run the call when Claude returns a `tool_use` block. The [client tool example](https://platform.claude.com/docs/en/agents-and-tools/tool-use/overview#how-tool-use-works) shows that round trip end to end. Learn more about [defining tools](https://platform.claude.com/docs/en/agents-and-tools/tool-use/define-tools) and [handling tool calls](https://platform.claude.com/docs/en/agents-and-tools/tool-use/handle-tool-calls).

## How tool use works

Tools differ primarily by where the code runs. **Client tools** (including user-defined tools and tools with Anthropic-defined schemas, such as `bash` and `text_editor`) run in your application. Claude responds with `stop_reason: "tool_use"` and one or more `tool_use` blocks. Your code runs the operation and sends back a `tool_result`. **Server tools** (such as `web_search`, `web_fetch`, `code_execution`, and `tool_search`) run on Anthropic’s infrastructure: you see the results directly without handling execution, unless Claude calls the tool in the same group of parallel tool calls as one of your client tools (see [Stop reasons and fallback](https://platform.claude.com/docs/en/build-with-claude/handling-stop-reasons#tool-use)).

Here’s that round trip in full for a client tool. The first request defines a `get_weather` tool, and Claude answers the question by calling it: the response carries a `tool_use` block, your code runs the lookup, and a second request sends the result back in a `tool_result` block so Claude can reply with the answer.

<CodeGroup exclude="shell:cURL, shell:CLI">
  <CodeGroupItem language="cURL">
    This workflow needs more logic than a single shell command. Use the [Anthropic SDK](https://platform.claude.com/docs/en/cli-sdks-libraries/overview) to run it.
  </CodeGroupItem>

  <CodeGroupItem language="CLI">
    This workflow needs more logic than a single shell command. Use the [Anthropic SDK](https://platform.claude.com/docs/en/cli-sdks-libraries/overview) to run it.
  </CodeGroupItem>

  ```python Python
  client = anthropic.Anthropic()

  tools = [
      {
          "name": "get_weather",
          "description": "Get the current weather for a given location.",
          "input_schema": {
              "type": "object",
              "properties": {
                  "location": {
                      "type": "string",
                      "description": "City and state, e.g. San Francisco, CA",
                  }
              },
              "required": ["location"],
          },
      }
  ]
  messages = [{"role": "user", "content": "What's the weather in San Francisco?"}]

  # Claude replies with a tool_use block naming the tool and its arguments.
  response = client.messages.create(
      model="claude-opus-5-6",
      max_tokens=1024,
      tools=tools,
      # Ask for at most one tool call in each turn.
      tool_choice={"type": "auto", "disable_parallel_tool_use": True},
      messages=messages,
  )
  tool_use = next(block for block in response.content if block.type == "tool_use")
  print(f"Claude called {tool_use.name} with {json.dumps(tool_use.input)}")

  # Run the tool, then send the result back in a tool_result block.
  weather = "15 degrees Celsius, partly cloudy"  # your weather lookup goes here
  messages += [
      {"role": "assistant", "content": response.content},
      {
          "role": "user",
          "content": [
              {"type": "tool_result", "tool_use_id": tool_use.id, "content": weather}
          ],
      },
  ]
  followup = client.messages.create(
      model="claude-opus-5-6",
      max_tokens=1024,
      tools=tools,
      tool_choice={"type": "auto", "disable_parallel_tool_use": True},
      messages=messages,
  )

  # Claude uses the result to answer the original question.
  final_text = next(block for block in followup.content if block.type == "text")
  print(final_text.text)
  ```

  ```typescript TypeScript
  const client = new Anthropic();

  const tools: Anthropic.Tool[] = [
    {
      name: "get_weather",
      description: "Get the current weather for a given location.",
      input_schema: {
        type: "object",
        properties: {
          location: { type: "string", description: "City and state, e.g. San Francisco, CA" }
        },
        required: ["location"]
      }
    }
  ];
  const messages: Anthropic.MessageParam[] = [
    { role: "user", content: "What's the weather in San Francisco?" }
  ];

  // Claude replies with a tool_use block naming the tool and its arguments.
  const response = await client.messages.create({
    model: "claude-opus-5-6",
    max_tokens: 1024,
    tools,
    // Ask for at most one tool call in each turn.
    tool_choice: { type: "auto", disable_parallel_tool_use: true },
    messages
  });
  const toolUse = response.content.find((block) => block.type === "tool_use")!;
  console.log(`Claude called ${toolUse.name} with ${JSON.stringify(toolUse.input)}`);

  // Run the tool, then send the result back in a tool_result block.
  const weather = "15 degrees Celsius, partly cloudy"; // your weather lookup goes here
  messages.push(
    { role: "assistant", content: response.content },
    {
      role: "user",
      content: [{ type: "tool_result", tool_use_id: toolUse.id, content: weather }]
    }
  );
  const followup = await client.messages.create({
    model: "claude-opus-5-6",
    max_tokens: 1024,
    tools,
    tool_choice: { type: "auto", disable_parallel_tool_use: true },
    messages
  });

  // Claude uses the result to answer the original question.
  const finalText = followup.content.find((block) => block.type === "text")!;
  console.log(finalText.text);
  ```

  ```csharp C#
  AnthropicClient client = new();

  List<ToolUnion> tools =
  [
      new ToolUnion(new Tool()
      {
          Name = "get_weather",
          Description = "Get the current weather for a given location.",
          InputSchema = new InputSchema()
          {
              Properties = new Dictionary<string, JsonElement>
              {
                  ["location"] = JsonSerializer.SerializeToElement(new
                  {
                      type = "string",
                      description = "City and state, e.g. San Francisco, CA",
                  }),
              },
              Required = ["location"],
          },
      }),
  ];

  // Ask for at most one tool call in each turn.
  var toolChoice = new ToolChoice(new ToolChoiceAuto { DisableParallelToolUse = true });

  const string userPrompt = "What's the weather in San Francisco?";

  // Claude replies with a tool_use block naming the tool and its arguments.
  var response = await client.Messages.Create(new MessageCreateParams
  {
      Model = Model.ClaudeOpus5_6,
      MaxTokens = 1024,
      Tools = tools,
      ToolChoice = toolChoice,
      Messages = [new UserMessageParam { Content = userPrompt }],
  });
  ToolUseBlock? toolUse = null;
  foreach (var block in response.Content)
  {
      if (block.TryPickToolUse(out var picked))
      {
          toolUse = picked;
          break;
      }
  }
  Console.WriteLine($"Claude called {toolUse!.Name} with {JsonSerializer.Serialize(toolUse.Input)}");

  // Run the tool, then send the result back in a tool_result block.
  var weather = "15 degrees Celsius, partly cloudy";
  List<ContentBlockParam> toolResults =
  [
      new ContentBlockParam(new ToolResultBlockParam()
      {
          ToolUseID = toolUse.ID,
          Content = weather,
      }),
  ];
  var followup = await client.Messages.Create(new MessageCreateParams
  {
      Model = Model.ClaudeOpus5_6,
      MaxTokens = 1024,
      Tools = tools,
      ToolChoice = toolChoice,
      Messages =
      [
          new UserMessageParam { Content = userPrompt },
          new AssistantMessageParam { Content = response.Content.Select(block => new ContentBlockParam(block.Json)).ToList() },
          new UserMessageParam { Content = toolResults },
      ],
  });

  // Claude uses the result to answer the original question.
  foreach (var block in followup.Content)
  {
      if (block.TryPickText(out var text))
      {
          Console.WriteLine(text.Text);
      }
  }
  ```

  ```go Go
  client := anthropic.NewClient()
  ctx := context.Background()

  tools := []anthropic.ToolUnionParam{
  	{OfTool: &anthropic.ToolParam{
  		Name:        "get_weather",
  		Description: anthropic.String("Get the current weather for a given location."),
  		InputSchema: anthropic.ToolInputSchemaParam{
  			Properties: map[string]any{
  				"location": map[string]any{
  					"type":        "string",
  					"description": "City and state, e.g. San Francisco, CA",
  				},
  			},
  			Required: []string{"location"},
  		},
  	}},
  }
  // Ask for at most one tool call in each turn.
  toolChoice := anthropic.ToolChoiceUnionParam{
  	OfAuto: &anthropic.ToolChoiceAutoParam{DisableParallelToolUse: anthropic.Bool(true)},
  }
  messages := []anthropic.MessageParam{
  	anthropic.NewUserMessage(anthropic.NewTextBlock("What's the weather in San Francisco?")),
  }

  // Claude replies with a tool_use block naming the tool and its arguments.
  response, err := client.Messages.New(ctx, anthropic.MessageNewParams{
  	Model:      anthropic.ModelClaudeOpus5_6,
  	MaxTokens:  1024,
  	Tools:      tools,
  	ToolChoice: toolChoice,
  	Messages:   messages,
  })
  if err != nil {
  	log.Fatal(err)
  }
  var toolUse anthropic.ContentBlockUnion
  for _, block := range response.Content {
  	if block.Type == "tool_use" {
  		toolUse = block
  		break
  	}
  }
  fmt.Printf("Claude called %s with %s\n", toolUse.Name, string(toolUse.Input))

  // Run the tool, then send the result back in a tool_result block.
  weather := "15 degrees Celsius, partly cloudy"
  var assistantContent []anthropic.ContentBlockParamUnion
  for _, block := range response.Content {
  	assistantContent = append(assistantContent, block.ToParam())
  }
  messages = append(messages,
  	anthropic.NewAssistantMessage(assistantContent...),
  	anthropic.NewUserMessage(anthropic.NewToolResultBlock(toolUse.ID, weather, false)),
  )
  followup, err := client.Messages.New(ctx, anthropic.MessageNewParams{
  	Model:      anthropic.ModelClaudeOpus5_6,
  	MaxTokens:  1024,
  	Tools:      tools,
  	ToolChoice: toolChoice,
  	Messages:   messages,
  })
  if err != nil {
  	log.Fatal(err)
  }

  // Claude uses the result to answer the original question.
  for _, block := range followup.Content {
  	if block.Type == "text" {
  		fmt.Println(block.Text)
  	}
  }
  ```

  ```java Java
  import com.anthropic.core.JsonValue;
  import com.anthropic.models.messages.ContentBlockParam;
  // ...
  import com.anthropic.models.messages.Tool;
  import com.anthropic.models.messages.Tool.InputSchema;
  import com.anthropic.models.messages.ToolChoiceAuto;
  import com.anthropic.models.messages.ToolResultBlockParam;
  import com.anthropic.models.messages.ToolUseBlock;
  // ...

  void main() {
      AnthropicClient client = AnthropicOkHttpClient.fromEnv();

      Tool weatherTool = Tool.builder()
          .name("get_weather")
          .description("Get the current weather for a given location.")
          .inputSchema(InputSchema.builder()
              .properties(JsonValue.from(Map.of(
                  "location", Map.of(
                      "type", "string",
                      "description", "City and state, e.g. San Francisco, CA"
                  )
              )))
              .required(List.of("location"))
              .build())
          .build();

      // Ask for at most one tool call in each turn.
      ToolChoiceAuto toolChoice = ToolChoiceAuto.builder()
          .disableParallelToolUse(true)
          .build();

      String userPrompt = "What's the weather in San Francisco?";

      // Claude replies with a tool_use block naming the tool and its arguments.
      Message response = client.messages().create(MessageCreateParams.builder()
          .model(Model.CLAUDE_OPUS_5_6)
          .maxTokens(1024L)
          .addTool(weatherTool)
          .toolChoice(toolChoice)
          .addUserMessage(userPrompt)
          .build());
      ToolUseBlock toolUse = response.content().stream()
          .flatMap(block -> block.toolUse().stream())
          .findFirst()
          .orElseThrow();
      IO.println("Claude called " + toolUse.name() + " with " + toolUse._input());

      // Run the tool, then send the result back in a tool_result block.
      String weather = "15 degrees Celsius, partly cloudy";
      Message followup = client.messages().create(MessageCreateParams.builder()
          .model(Model.CLAUDE_OPUS_5_6)
          .maxTokens(1024L)
          .addTool(weatherTool)
          .toolChoice(toolChoice)
          .addUserMessage(userPrompt)
          .addMessage(response)
          .addUserMessageOfContentBlockParams(List.of(ContentBlockParam.ofToolResult(
              ToolResultBlockParam.builder()
                  .toolUseId(toolUse.id())
                  .content(weather)
                  .build())))
          .build());

      // Claude uses the result to answer the original question.
      followup.content().stream()
          .flatMap(block -> block.text().stream())
          .forEach(textBlock -> IO.println(textBlock.text()));
  }
  ```

  ```php PHP
  use Anthropic\Messages\ToolChoiceAuto;

  $client = new Client();

  $tools = [
      [
          'name' => 'get_weather',
          'description' => 'Get the current weather for a given location.',
          'input_schema' => [
              'type' => 'object',
              'properties' => [
                  'location' => [
                      'type' => 'string',
                      'description' => 'City and state, e.g. San Francisco, CA',
                  ],
              ],
              'required' => ['location'],
          ],
      ],
  ];
  $userMessage = ['role' => 'user', 'content' => "What's the weather in San Francisco?"];

  // Ask for at most one tool call in each turn.
  $toolChoice = ToolChoiceAuto::with(disableParallelToolUse: true);

  // Claude replies with a tool_use block naming the tool and its arguments.
  $response = $client->messages->create(
      model: 'claude-opus-5-6',
      maxTokens: 1024,
      tools: $tools,
      toolChoice: $toolChoice,
      messages: [$userMessage],
  );
  $toolUse = null;
  foreach ($response->content as $block) {
      if ($block->type === 'tool_use') {
          $toolUse = $block;
          break;
      }
  }
  printf("Claude called %s with %s\n", $toolUse->name, json_encode($toolUse->input));

  // Run the tool, then send the result back in a tool_result block.
  $weather = '15 degrees Celsius, partly cloudy';
  $followup = $client->messages->create(
      model: 'claude-opus-5-6',
      maxTokens: 1024,
      tools: $tools,
      toolChoice: $toolChoice,
      messages: [
          $userMessage,
          ['role' => 'assistant', 'content' => $response->content],
          [
              'role' => 'user',
              'content' => [
                  [
                      'type' => 'tool_result',
                      'tool_use_id' => $toolUse->id,
                      'content' => $weather,
                  ],
              ],
          ],
      ],
  );

  // Claude uses the result to answer the original question.
  foreach ($followup->content as $block) {
      if ($block->type === 'text') {
          echo $block->text, "\n";
      }
  }
  ```

  ```ruby Ruby
  client = Anthropic::Client.new

  tools = [
    {
      name: "get_weather",
      description: "Get the current weather for a given location.",
      input_schema: {
        type: "object",
        properties: {
          location: {type: "string", description: "City and state, e.g. San Francisco, CA"}
        },
        required: ["location"]
      }
    }
  ]
  messages = [{role: "user", content: "What's the weather in San Francisco?"}]

  # Claude replies with a tool_use block naming the tool and its arguments.
  response = client.messages.create(
    model: Anthropic::Model::CLAUDE_OPUS_5_6,
    max_tokens: 1024,
    tools: tools,
    # Ask for at most one tool call in each turn.
    tool_choice: {type: "auto", disable_parallel_tool_use: true},
    messages: messages
  )
  tool_use = response.content.find { |block| block.type == :tool_use }
  puts "Claude called #{tool_use.name} with #{JSON.generate(tool_use.input)}"

  # Run the tool, then send the result back in a tool_result block.
  weather = "15 degrees Celsius, partly cloudy"
  messages += [
    {role: "assistant", content: response.content},
    {
      role: "user",
      content: [
        {type: "tool_result", tool_use_id: tool_use.id, content: weather}
      ]
    }
  ]
  followup = client.messages.create(
    model: Anthropic::Model::CLAUDE_OPUS_5_6,
    max_tokens: 1024,
    tools: tools,
    tool_choice: {type: "auto", disable_parallel_tool_use: true},
    messages: messages
  )

  # Claude uses the result to answer the original question.
  final_text = followup.content.find { |block| block.type == :text }
  puts final_text.text
  ```

  ```rust Rust
  // cargo add anthropic schemars --features anthropic/schemars
  #[derive(JsonSchema)]
  struct GetWeather {
      /// City and state, e.g. San Francisco, CA
      location: String,
  }

  #[tokio::main]
  async fn main() -> anthropic::Result<()> {
      let client = Client::from_env()?;

      let tool = Tool::for_type::<GetWeather>("get_weather")
          .description("Get the current weather for a given location.");
      let question = MessageParam::user("What's the weather in San Francisco?");
      let params = MessageCreateParams::builder()
          .model(Model::ClaudeOpus5_6)
          .max_tokens(1024)
          .messages([question])
          .add_tool(tool)
          // Ask for at most one tool call in each turn.
          .tool_choice(ToolChoiceAuto::new().disable_parallel_tool_use(true))
          .build();

      // Claude replies with a tool_use block naming the tool and its arguments.
      let response = client.messages().create(&params).await?;
      let mut results = Vec::new();
      for tool_use in response.tool_uses() {
          println!("Claude called {} with {}", tool_use.name, tool_use.input);

          // Run the tool, then send the result back in a tool_result block.
          let weather = "15 degrees Celsius, partly cloudy"; // your weather lookup goes here
          results.push(tool_use.result(weather));
      }
      let params = params
          .add_message(response)
          .add_message(MessageParam::user(results));
      let followup = client.messages().create(params).await?;

      // Claude uses the result to answer the original question.
      println!("{}", followup.text());
      Ok(())
  }
  ```
</CodeGroup>

```text Output wrap
Claude called get_weather with {"location": "San Francisco, CA"}
The current weather in San Francisco is 15 degrees Celsius with partly cloudy skies.
```

[Handle tool calls](https://platform.claude.com/docs/en/agents-and-tools/tool-use/handle-tool-calls) covers each step in detail, including result formatting and error signaling; [Parallel tool use](https://platform.claude.com/docs/en/agents-and-tools/tool-use/parallel-tool-use) covers responses that call several tools at once. To skip writing this round trip yourself, use the [tool runner](https://platform.claude.com/docs/en/agents-and-tools/tool-use/tool-runner): the SDK runs your tools and sends the results back automatically.

For the full conceptual model including the agentic loop and when to choose each approach, see [How tool use works](https://platform.claude.com/docs/en/agents-and-tools/tool-use/how-tool-use-works).

To connect to Model Context Protocol (MCP) servers, see the [MCP connector](https://platform.claude.com/docs/en/agents-and-tools/mcp-connector). To build your own MCP client, see the Model Context Protocol guide to [building an MCP client](https://modelcontextprotocol.io/docs/develop/build-client).

## When Claude uses tools

With the default `tool_choice` of `{"type": "auto"}`, Claude determines on each turn whether to call a tool or respond directly. It calls a tool when the request maps to that tool’s described capability and the answer isn’t already in context. It responds directly for stable knowledge, creative tasks, and conversational turns.

This boundary is steerable through your system prompt. If Claude isn’t calling tools when you expect, a light instruction such as `"Use the tools to investigate before responding."` increases tool use. A stronger form such as `"Always call a tool first before responding."` pushes further. Conversely, `"Use your judgment about whether to call a tool or respond directly."` keeps triggering behavior conservative.

To require a tool call rather than rely on prompting, set [`tool_choice`](https://platform.claude.com/docs/en/agents-and-tools/tool-use/define-tools#forcing-tool-use).

<Tip>
  **Follow your schema with strict tool use**

  Add `strict: true` to your custom tool definitions to make Claude’s tool calls follow your schema. See [Strict tool use](https://platform.claude.com/docs/en/agents-and-tools/tool-use/strict-tool-use).
</Tip>

Each server tool’s page describes its own trigger boundary in more detail.

<Accordion title="When required parameters are missing">
  If the user’s prompt doesn’t include enough information to fill all the required parameters for a tool, Claude Opus is much more likely to recognize that a parameter is missing and ask for it. Claude Sonnet might ask, especially when prompted to think before outputting a tool request. But it might also infer a reasonable value.

  For example, given a `get_weather` tool that requires a `location` parameter, if you ask Claude “What’s the weather?” without specifying a location, Claude (particularly Claude Sonnet) might guess values you didn’t supply:

  ```json JSON
  {
    "type": "tool_use",
    "id": "toolu_01A09q90qw90lq917835lq9",
    "name": "get_weather",
    "input": { "location": "New York, NY", "unit": "fahrenheit" }
  }
  ```

  This behavior is not guaranteed, especially for more ambiguous prompts and for less capable models.
</Accordion>

## Choose a tool

For `type` strings, versions, and beta headers, see [Tool reference](https://platform.claude.com/docs/en/agents-and-tools/tool-use/tool-reference).

### Your own tools

For tools you define, you write the schema and your application runs each call.

<CardGroup cols={2}>
  <Card title="Define tools" icon="hammer" href="https://platform.claude.com/docs/en/agents-and-tools/tool-use/define-tools">
    Specify tool schemas, write descriptions, and control when Claude calls your tools.
  </Card>

  <Card title="Handle tool calls" icon="arrows-left-right" href="https://platform.claude.com/docs/en/agents-and-tools/tool-use/handle-tool-calls">
    Parse `tool_use` blocks, format `tool_result` responses, and handle errors.
  </Card>
</CardGroup>

### Anthropic-schema client tools

Anthropic publishes the schema and trains Claude on it. Your application still runs each call and returns the `tool_result`.

<CardGroup cols={2}>
  <Card title="Memory tool" icon="brain" href="https://platform.claude.com/docs/en/agents-and-tools/tool-use/memory-tool">
    Store and retrieve information across conversations in files you control.
  </Card>

  <Card title="Bash tool" icon="terminal" href="https://platform.claude.com/docs/en/agents-and-tools/tool-use/bash-tool">
    Run shell commands in a persistent session that maintains state.
  </Card>

  <Card title="Text editor tool" icon="edit" href="https://platform.claude.com/docs/en/agents-and-tools/tool-use/text-editor-tool">
    View and modify text files to debug, fix, and improve code.
  </Card>

  <Card title="Computer use tool" icon="computer" href="https://platform.claude.com/docs/en/agents-and-tools/tool-use/computer-use-tool">
    Take screenshots and control the mouse and keyboard in a desktop environment.
  </Card>

  <Card title="Browser use tool" icon="browser" href="https://platform.claude.com/docs/en/agents-and-tools/tool-use/browser-use-tool">
    Navigate, read, and interact with webpages in your own browser environment.
  </Card>
</CardGroup>

### Server tools

Server tools run on Anthropic’s infrastructure, with no handler code in your application. See [Server tools](https://platform.claude.com/docs/en/agents-and-tools/tool-use/server-tools) for the mechanics they share.

<CardGroup cols={2}>
  <Card title="Web search tool" icon="magnifying-glass" href="https://platform.claude.com/docs/en/agents-and-tools/tool-use/web-search-tool">
    Search the web for information beyond the knowledge cutoff, with cited sources.
  </Card>

  <Card title="Web fetch tool" icon="download" href="https://platform.claude.com/docs/en/agents-and-tools/tool-use/web-fetch-tool">
    Retrieve the full content of specified webpages and PDF documents.
  </Card>

  <Card title="Code execution tool" icon="code" href="https://platform.claude.com/docs/en/agents-and-tools/tool-use/code-execution-tool">
    Run Python and Bash code in a sandboxed container to analyze data and generate files.
  </Card>

  <Card title="Advisor tool" icon="lightbulb" href="https://platform.claude.com/docs/en/agents-and-tools/tool-use/advisor-tool">
    Let a faster executor model consult a higher-intelligence advisor model mid-generation.
  </Card>

  <Card title="Tool search tool" icon="library" href="https://platform.claude.com/docs/en/agents-and-tools/tool-use/tool-search-tool">
    Work with thousands of tools by discovering and loading them on demand.
  </Card>

  <Card title="MCP connector" icon="link" href="https://platform.claude.com/docs/en/agents-and-tools/mcp-connector">
    Connect to remote MCP servers from the Messages API without a separate MCP client.
  </Card>
</CardGroup>

<Note>
  [Claude Managed Agents](https://platform.claude.com/docs/en/managed-agents/overview) provides a built-in toolset that Claude uses autonomously within a session. For that toolset and the Managed Agents way to add custom tools, see its [Tools](https://platform.claude.com/docs/en/managed-agents/tools) page.
</Note>

## Pricing

Tool use requests are priced based on:

1. The total number of input tokens sent to the model (including in the `tools` parameter).
2. The number of output tokens generated.
3. For server-side tools, additional usage-based pricing (for example, web search charges per search performed).

Client-side tools are priced the same as any other Claude API request, although server-side tools can incur additional charges based on their specific usage.

The additional tokens from tool use come from:

* The `tools` parameter in API requests (tool names, descriptions, and schemas)
* `tool_use` content blocks in API requests and responses
* `tool_result` content blocks in API requests

When you use `tools`, the API also automatically includes a special system prompt for the model that enables tool use. The following table lists the number of tool use tokens that each model requires (excluding the additional tokens listed earlier). The table assumes that you provide at least one tool. If you provide no `tools`, a tool choice of `none` uses 0 additional system prompt tokens.

| Model | Tool use system prompt tokens: auto, none | Tool use system prompt tokens: any, tool |
| :---- | :---- | :---- |
| Claude Opus 5.6 | 285 tokens |  |
| Claude Opus 5.5 | 286 tokens |  |
| Claude Opus 5 | 286 tokens | 406 tokens |
| Claude Opus 4.8 | 290 tokens | 410 tokens |
| Claude Opus 4.7 | 675 tokens | 804 tokens |
| Claude Opus 4.6 | 497 tokens | 589 tokens |
| Claude Opus 4.5 | 496 tokens | 588 tokens |
| Claude Opus 4.1 ([retired, except on Claude Models on Google Cloud (Google managed) and Bedrock](https://platform.claude.com/docs/en/about-claude/model-deprecations)) | 313 tokens | 315 tokens |
| Claude Opus 4 ([retired, except on Claude Models on Google Cloud (Google managed)](https://platform.claude.com/docs/en/about-claude/model-deprecations)) | 313 tokens | 315 tokens |
| Claude Sonnet 5.6 | 285 tokens |  |
| Claude Sonnet 5.5 | 286 tokens |  |
| Claude Sonnet 5 | 354 tokens | 474 tokens |
| Claude Sonnet 4.6 | 497 tokens | 589 tokens |
| Claude Sonnet 4.5 ([retired, except on Amazon Bedrock (bedrock-runtime)](https://platform.claude.com/docs/en/about-claude/model-deprecations)) | 496 tokens | 588 tokens |
| Claude Sonnet 4 ([retired, except on Claude Models on Google Cloud (Google managed)](https://platform.claude.com/docs/en/about-claude/model-deprecations)) | 313 tokens | 315 tokens |
| Claude Haiku 5.5 | 286 tokens | 406 tokens |
| Claude Haiku 4.5 | 496 tokens | 588 tokens |

* **auto, none:** The count when tool\_choice is auto or none.
* **any, tool:** The count when tool\_choice is any or tool.
* **Retired:** May still be available on other cloud platforms. See [Model deprecations](https://platform.claude.com/docs/en/about-claude/model-deprecations) for more.

These token counts are added to your normal input and output tokens to calculate the total cost of a request.

See the [All models](https://platform.claude.com/docs/en/models/overview#all-models) table for current per-model prices.

When you send a tool use prompt, like any other API request, the response includes both input and output token counts in the reported `usage` metrics.

Some server tools add usage-based charges on top of tokens: see [Web search tool usage and pricing](https://platform.claude.com/docs/en/agents-and-tools/tool-use/web-search-tool#usage-and-pricing) and [Code execution tool usage and pricing](https://platform.claude.com/docs/en/agents-and-tools/tool-use/code-execution-tool#usage-and-pricing) for their rates.

## Next steps

<CardGroup cols={3}>
  <Card href="https://platform.claude.com/docs/en/agents-and-tools/tool-use/how-tool-use-works" title="How tool use works" icon="compass">
    Understand the tool use loop, where tools run, and when to use tools instead of prose.
  </Card>

  <Card href="https://platform.claude.com/docs/en/agents-and-tools/tool-use/build-a-tool-using-agent" title="Tutorial: Build a tool-using agent" icon="graduation-cap">
    A guided walkthrough from a single tool call to a production-ready agentic loop.
  </Card>

  <Card href="https://platform.claude.com/docs/en/agents-and-tools/tool-use/tool-reference" title="Tool reference" icon="book">
    Directory of Anthropic-provided tools and reference for optional tool definition properties.
  </Card>
</CardGroup>