---
title: Advisor tool
url: https://platform.claude.com/docs/en/agents-and-tools/tool-use/advisor-tool
description: Pair a faster executor model with a higher-intelligence advisor model that provides strategic guidance mid-generation.
featureMetadata:
  status: beta
  betaHeader: advisor-tool-2026-03-01
  zdr:
    eligibility: eligible
    note: Restrictions apply to [Covered Models](https://platform.claude.com/docs/en/manage-claude/api-and-data-retention#model-specific-data-retention-requirements). Advisor model output is returned in the API response; nothing is stored server-side after the response.
  supportedModels:
    - claude-fable-5-2
    - claude-mythos-5-2
    - claude-fable-5-1
    - claude-mythos-5-1
    - claude-fable-5
    - claude-mythos-5
    - claude-mythos-preview
    - claude-opus-5-6
    - claude-opus-5-5
    - claude-opus-5
    - claude-sonnet-5-6
    - claude-sonnet-5-5
    - claude-sonnet-5
    - claude-haiku-5-5
    - claude-haiku-4-5-20251001
    - claude-opus-4-8
    - claude-opus-4-7
    - claude-opus-4-6
    - claude-sonnet-4-6
  supportedPlatforms:
    Claude API: beta
    Claude Platform on AWS: beta
    Claude Models on Google Cloud (Anthropic managed): beta
---

**API support**: Usage differs by product.

* **Messages API**: Add an advisor tool (type `advisor_20260301`) to the request’s `tools`.
* **Managed Agents**: Set `advisor` in the agent’s `multiagent` block; there are no `max_uses` or `max_tokens` options.

The advisor tool lets a faster, lower-cost **executor model** consult a higher-intelligence **advisor model** mid-generation for strategic guidance. The advisor reads the conversation and produces a plan or course correction, and the executor continues with the task.

This pattern fits long-horizon agentic workloads (coding agents, computer use, multistep research pipelines) where most turns are mechanical but having an excellent plan is crucial. You get close to advisor-solo quality while the bulk of token generation occurs at executor-model rates. For measured results, including how the benefit shrinks as the executor’s own capability approaches the advisor’s, see [Optimizing for cost and intelligence](https://platform.claude.com/docs/en/about-claude/models/optimizing-for-cost-and-intelligence).

```mermaid
sequenceDiagram
  accTitle: How the executor model consults the advisor model
  accDescr: Your application sends a request with the advisor tool to the executor model, which begins the task. The executor emits a server_tool_use block, and Anthropic runs the advisor model server-side. The advisor reads the transcript and returns strategic guidance in an advisor_tool_result. The executor continues, informed by the advice, and returns the response to your application.
  participant U as Your application
  participant E as Executor model
  participant A as Advisor model

  U->>E: Request with advisor tool
  note over E: Executor begins the task
  E->>A: server_tool_use (server-side)
  note over A: Reads the transcript,<br/>returns strategic guidance
  A-->>E: advisor_tool_result
  note over E: Executor continues,<br/>informed by the advice
  E-->>U: Response
```

## When to use it

The advisor fits these configurations:

* **You currently use Sonnet on complex tasks:** Add a higher-tier advisor. Opus keeps total cost similar or lower; Claude Fable 5.2 maximizes the quality lift.
* **You currently use Haiku and want a step up in intelligence:** Add an Opus or Fable advisor. Expect higher cost than Haiku alone, but lower than switching the executor to a larger model.

Results are task-dependent. Evaluate on your own workload.

The advisor is a weaker fit for single-turn Q\&A (nothing to plan), pure pass-through model pickers where your users already choose their own cost and quality tradeoff, or workloads where every turn genuinely requires the advisor model’s full capability.

## Quick start

<Note>
  The advisor tool is in beta. Include the beta header `advisor-tool-2026-03-01` in your requests.
</Note>

The following request pairs a Claude Sonnet executor with a Claude Opus advisor:

<CodeGroup>
  ```bash cURL
  curl https://api.anthropic.com/v1/messages \
    -H "x-api-key: $ANTHROPIC_API_KEY" \
    -H "anthropic-version: 2026-10-21" \
    -H "anthropic-beta: advisor-tool-2026-03-01" \
    -H "content-type: application/json" \
    -d '{
      "model": "claude-sonnet-5",
      "max_tokens": 16000,
      "tools": [
        {
          "type": "advisor_20260301",
          "name": "advisor",
          "model": "claude-opus-5-6"
        }
      ],
      "messages": [{
        "role": "user",
        "content": "Build a concurrent worker pool in Go with graceful shutdown. Keep it brief."
      }]
    }'
  ```

  ```bash CLI
  ant beta:messages create --beta advisor-tool-2026-03-01 <<'YAML'
  model: claude-sonnet-5
  max_tokens: 16000
  tools:
    - type: advisor_20260301
      name: advisor
      model: claude-opus-5-6
  messages:
    - role: user
      content: Build a concurrent worker pool in Go with graceful shutdown. Keep it brief.
  YAML
  ```

  ```python Python
  client = anthropic.Anthropic()

  response = client.beta.messages.create(
      model="claude-sonnet-5",
      max_tokens=16000,
      betas=["advisor-tool-2026-03-01"],
      tools=[
          {
              "type": "advisor_20260301",
              "name": "advisor",
              "model": "claude-opus-5-6",
          }
      ],
      messages=[
          {
              "role": "user",
              "content": "Build a concurrent worker pool in Go with graceful shutdown. Keep it brief.",
          }
      ],
  )

  print(response)
  ```

  ```typescript TypeScript
  const client = new Anthropic();

  const response = await client.beta.messages.create({
    model: "claude-sonnet-5",
    max_tokens: 16000,
    betas: ["advisor-tool-2026-03-01"],
    tools: [
      {
        type: "advisor_20260301",
        name: "advisor",
        model: "claude-opus-5-6"
      }
    ],
    messages: [
      {
        role: "user",
        content: "Build a concurrent worker pool in Go with graceful shutdown. Keep it brief."
      }
    ]
  });

  console.log(response);
  ```

  ```csharp C#
  using Anthropic.Models.Beta.Messages;
  using Messages = Anthropic.Models.Messages;

  var client = new AnthropicClient();

  var parameters = new MessageCreateParams
  {
      Model = Messages::Model.ClaudeSonnet5,
      MaxTokens = 16000,
      Tools = new BetaToolUnion[]
      {
          new BetaAdvisorTool20260301
          {
              Model = Messages::Model.ClaudeOpus5_6
          }
      },
      Messages =
      [
          new BetaUserMessageParam
          {
              Content = "Build a concurrent worker pool in Go with graceful shutdown. Keep it brief."
          }
      ],
      Betas = ["advisor-tool-2026-03-01"]
  };

  var response = await client.Beta.Messages.Create(parameters);
  Console.WriteLine(response);
  ```

  ```go Go
  client := anthropic.NewClient()

  response, err := client.Beta.Messages.New(context.TODO(), anthropic.BetaMessageNewParams{
  	Model:     anthropic.ModelClaudeSonnet5,
  	MaxTokens: 16000,
  	Tools: []anthropic.BetaToolUnionParam{
  		{OfAdvisorTool20260301: &anthropic.BetaAdvisorTool20260301Param{
  			Model: anthropic.ModelClaudeOpus5_6,
  		}},
  	},
  	Messages: []anthropic.BetaMessageParam{
  		anthropic.NewBetaUserMessage(anthropic.NewBetaTextBlock("Build a concurrent worker pool in Go with graceful shutdown. Keep it brief.")),
  	},
  	Betas: []anthropic.AnthropicBeta{
  		anthropic.AnthropicBetaAdvisorTool2026_03_01,
  	},
  })
  if err != nil {
  	log.Fatal(err)
  }
  fmt.Println(response)
  ```

  ```java Java
  import com.anthropic.models.beta.messages.BetaAdvisorTool20260301;
  import com.anthropic.models.beta.messages.BetaMessage;
  import com.anthropic.models.beta.messages.MessageCreateParams;
  import com.anthropic.models.messages.Model;

  void main() {
      AnthropicClient client = AnthropicOkHttpClient.fromEnv();

      MessageCreateParams params = MessageCreateParams.builder()
          .model(Model.CLAUDE_SONNET_5)
          .maxTokens(16000L)
          .addTool(BetaAdvisorTool20260301.builder()
              .model(Model.CLAUDE_OPUS_5_6)
              .build())
          .addUserMessage("Build a concurrent worker pool in Go with graceful shutdown. Keep it brief.")
          .addBeta("advisor-tool-2026-03-01")
          .build();

      BetaMessage response = client.beta().messages().create(params);
      IO.println(response);
  }
  ```

  ```php PHP
  $client = new Client();

  $response = $client->beta->messages->create(
      maxTokens: 16000,
      messages: [
          [
              'role' => 'user',
              'content' => 'Build a concurrent worker pool in Go with graceful shutdown. Keep it brief.',
          ],
      ],
      model: Model::CLAUDE_SONNET_5,
      tools: [
          [
              'type' => 'advisor_20260301',
              'name' => 'advisor',
              'model' => Model::CLAUDE_OPUS_5_6,
          ],
      ],
      betas: ['advisor-tool-2026-03-01'],
  );

  echo $response;
  ```

  ```ruby Ruby
  client = Anthropic::Client.new

  response = client.beta.messages.create(
    model: Anthropic::Model::CLAUDE_SONNET_5,
    max_tokens: 16000,
    tools: [
      {
        type: "advisor_20260301",
        name: "advisor",
        model: Anthropic::Model::CLAUDE_OPUS_5_6
      }
    ],
    messages: [
      {
        role: "user",
        content: "Build a concurrent worker pool in Go with graceful shutdown. Keep it brief."
      }
    ],
    betas: ["advisor-tool-2026-03-01"]
  )

  puts response
  ```

  ```rust Rust
  use anthropic::{
      Client,
      types::{
          beta::{
              AnthropicBeta,
              messages::{BetaAdvisorTool20260301, BetaMessageParam, MessageCreateParams},
          },
          messages::Model,
      },
  };

  #[tokio::main]
  async fn main() -> anthropic::Result<()> {
      let client = Client::from_env()?;

      let question = BetaMessageParam::user(
          "Build a concurrent worker pool in Go with graceful shutdown. Keep it brief.",
      );
      let params = MessageCreateParams::builder()
          .model(Model::ClaudeSonnet5)
          .max_tokens(16000)
          .messages([question])
          .add_beta(AnthropicBeta::AdvisorTool2026_03_01)
          .add_tool(BetaAdvisorTool20260301::new(Model::ClaudeOpus5_6))
          .build();
      let response = client.beta().messages().create(params).await?;
      println!("{response:#?}");
      Ok(())
  }
  ```
</CodeGroup>

The advice arrives in an `advisor_tool_result` block in the response’s `content` (csharp, go: `Content`). This advisor returns [encrypted advice](https://platform.claude.com/docs/en/agents-and-tools/tool-use/advisor-tool#result-variants), which the executor can read but your application can’t. To read the advice yourself, use `claude-opus-4-8` as the advisor. For every valid pair of models, see [Model compatibility](https://platform.claude.com/docs/en/agents-and-tools/tool-use/advisor-tool#model-compatibility).

## How it works

When you add the advisor tool to your `tools` array, the executor model determines when to call it, like any other tool. When the executor calls the advisor:

1. The executor emits a [`server_tool_use`](https://platform.claude.com/docs/en/agents-and-tools/tool-use/server-tools) block with `name: "advisor"` and an empty `input`. The executor signals timing, and the server supplies context.
2. Anthropic runs the advisor model server-side in a separate inference pass and gives it the executor’s transcript as quoted context.
3. The advisor’s response returns to the executor as an `advisor_tool_result` block.
4. The executor continues generating, informed by the advice.

All of this occurs inside a single `/v1/messages` request, with no extra round trips on your side. The exception is a turn that pauses mid-call, which you resume with a follow-up request (see [Resuming a paused turn](https://platform.claude.com/docs/en/agents-and-tools/tool-use/advisor-tool#resuming-a-paused-turn)).

The transcript that the advisor reads includes your system prompt, the tool definitions, earlier turns and tool results, and the executor’s text so far in this turn. Don’t rely on the advisor seeing the executor’s thinking blocks. A plan that appears only in thinking might not reach it.

The advisor runs under its own Anthropic-supplied system prompt, without tools or context management. The executor receives only the advice text, not the advisor’s thinking.

## Tool parameters

| Parameter | Type | Default | Description |
| ----- | ----- | ----- | ----- |
| `type` | string | *required* | Must be `"advisor_20260301"`. |
| `name` | string | *required* | Must be `"advisor"`. |
| `model` | string | *required* | The advisor model ID, such as `claude-opus-5-6`. Must form a [valid pair](https://platform.claude.com/docs/en/agents-and-tools/tool-use/advisor-tool#model-compatibility) with the executor. Advisor calls are billed at this model’s rates. |
| `max_uses` | integer | unlimited | Maximum number of advisor calls allowed in a single turn. Once the executor reaches this cap, further advisor calls return an `advisor_tool_result_error` with `error_code: "max_uses_exceeded"` and the executor continues without further advice. See [Cost control](https://platform.claude.com/docs/en/agents-and-tools/tool-use/advisor-tool#cost-control) for conversation-level limits. |
| `max_tokens` | integer | advisor model’s output cap | Caps the advisor’s total output (thinking plus text) per call. Minimum 1024. See [Capping advisor output](https://platform.claude.com/docs/en/agents-and-tools/tool-use/advisor-tool#capping-advisor-output). |
| `caching` | object \| null | `null` (off) | Enables [prompt caching](https://platform.claude.com/docs/en/build-with-claude/prompt-caching) for the advisor’s own transcript across calls within a conversation. See [Advisor prompt caching](https://platform.claude.com/docs/en/agents-and-tools/tool-use/advisor-tool#advisor-prompt-caching). |

The `max_uses` cap applies to a whole turn, and a turn can span several requests. A request continues the turn when it [resumes after `pause_turn`](https://platform.claude.com/docs/en/agents-and-tools/tool-use/advisor-tool#resuming-a-paused-turn) or when its last message contains only `tool_result` blocks. Advisor calls from earlier requests in that turn count against the cap.

If you resume a turn with a resumption token, `max_uses` applies to each request, not to the whole turn. The turn can then make more than `max_uses` calls. For Resumable Messages, which are in beta, see [Controlling spend](https://platform.claude.com/docs/en/build-with-claude/resumption-pricing#controlling-spend) in Resumable Messages pricing.

The `caching` object has the shape `{"type": "ephemeral", "ttl": "5m" | "1h"}`. Unlike `cache_control` on content blocks, this is not a breakpoint marker. It is an on/off switch. The server determines where cache boundaries go.

The advisor tool also accepts the generic properties available on any tool definition: `cache_control`, `allowed_callers`, `defer_loading`, and `strict` (covered in [Structured outputs](https://platform.claude.com/docs/en/build-with-claude/structured-outputs)). See [Tool definition properties](https://platform.claude.com/docs/en/agents-and-tools/tool-use/tool-reference#tool-definition-properties) in the Tool reference for their semantics.

## Response structure

### Successful advisor call

An advisor call adds two blocks to the assistant’s content: `server_tool_use`, then `advisor_tool_result`. This example shows the plaintext [result variant](https://platform.claude.com/docs/en/agents-and-tools/tool-use/advisor-tool#result-variants), from a Claude Opus 4.8 advisor:

```json
{
  "role": "assistant",
  "content": [
    {
      "type": "text",
      "text": "Let me consult the advisor on this."
    },
    {
      "type": "server_tool_use",
      "id": "srvtoolu_abc123",
      "name": "advisor",
      "input": {}
    },
    {
      "type": "advisor_tool_result",
      "tool_use_id": "srvtoolu_abc123",
      "content": {
        "type": "advisor_result",
        "text": "Use a channel-based coordination pattern. The tricky part is draining in-flight work during shutdown: close the input channel first, then wait on a WaitGroup..."
      }
    },
    {
      "type": "text",
      "text": "Here's the implementation. I'm using a channel-based coordination pattern to avoid writer starvation..."
    }
  ]
}
```

The `server_tool_use.input` field is always empty, so the executor can’t pass the advisor anything through it. The server builds the advisor’s view from the transcript.

### Result variants

A successful call returns either plaintext or encrypted advice, depending on the advisor model. The `content.type` field of the `advisor_tool_result` block names the variant:

| Variant | Advice | Advisor models |
| ----- | ----- | ----- |
| `advisor_result` | Plaintext, in `text` | Claude Opus 4.8, Claude Opus 4.7, Claude Opus 4.6, Claude Sonnet 5, and Claude Sonnet 4.6 |
| `advisor_redacted_result` | Encrypted, in `encrypted_content` | All other advisor models |

To read the advice yourself, choose a plaintext advisor that [your executor accepts](https://platform.claude.com/docs/en/agents-and-tools/tool-use/advisor-tool#model-compatibility). Some executors accept only advisors that return encrypted advice.

With `claude-opus-4-8` as the advisor, the advice is plaintext:

```json
{
  "type": "advisor_tool_result",
  "tool_use_id": "srvtoolu_abc123",
  "content": {
    "type": "advisor_result",
    "text": "Use a channel-based coordination pattern. The tricky part is draining in-flight work during shutdown: close the input channel first, then wait on a WaitGroup..."
  }
}
```

With `claude-opus-5-6` as the advisor, the advice is encrypted:

```json
{
  "type": "advisor_tool_result",
  "tool_use_id": "srvtoolu_abc123",
  "content": {
    "type": "advisor_redacted_result",
    "encrypted_content": "EqQBCkYIBRgCIiQ5ZjE0N2M2OC0yYWIxLTRkZTktYjA3ZC1hZTUyMzkxYjhkMmU..."
  }
}
```

Send either variant back unchanged in later requests. The server decrypts encrypted advice for the executor.

Both result variants carry a `stop_reason` field when you set [`max_tokens`](https://platform.claude.com/docs/en/agents-and-tools/tool-use/advisor-tool#capping-advisor-output) on the tool definition, and omit it when you do not. It holds the advisor sub-call’s stop reason, typically `"end_turn"`, or `"max_tokens"` when the cap is hit. The values match the top-level Messages API [`stop_reason`](https://platform.claude.com/docs/en/build-with-claude/handling-stop-reasons).

If you switch advisor models mid-conversation, handle both variants. A switch is an edit to `tools`, so if the conversation has thinking blocks, read [Multi-turn conversations](https://platform.claude.com/docs/en/agents-and-tools/tool-use/advisor-tool#multi-turn-conversations) first.

### Error results

If the advisor call fails, the result carries an error:

```json
{
  "type": "advisor_tool_result",
  "tool_use_id": "srvtoolu_abc123",
  "content": {
    "type": "advisor_tool_result_error",
    "error_code": "overloaded"
  }
}
```

The executor receives the error and continues without further advice. The request itself does not fail.

| `error_code` | Meaning |
| ----- | ----- |
| `max_uses_exceeded` | The turn reached the [`max_uses`](https://platform.claude.com/docs/en/agents-and-tools/tool-use/advisor-tool#tool-parameters) cap set on the tool definition. Further advisor calls in the same turn return this error. |
| `too_many_requests` | The advisor sub-inference was rate-limited. |
| `overloaded` | The advisor sub-inference hit capacity limits. |
| `prompt_too_long` | The transcript exceeded the advisor model’s context window. |
| `execution_time_exceeded` | The advisor sub-inference timed out. |
| `model_not_found` | The configured advisor model is not available. |
| `unavailable` | Any other advisor failure. |

Advisor rate limits draw from the same per-model bucket as direct calls to the advisor model. A rate limit on the advisor appears as `too_many_requests` inside the tool result. A rate limit on the executor fails the whole request with HTTP 429.

## Multi-turn conversations

Pass the full assistant content, including `advisor_tool_result` blocks, back to the API in later requests. Round-trip the result blocks verbatim. With the newest Opus model as the advisor, as in this example, the result block’s `content` is the encrypted `advisor_redacted_result` variant. In the next request, the server decrypts it and renders the advice into the executor’s prompt (see [Result variants](https://platform.claude.com/docs/en/agents-and-tools/tool-use/advisor-tool#result-variants)). The mechanics are identical for any advisor model.

<CodeGroup exclude="shell:cURL, shell:CLI">
  <CodeGroupItem language="cURL">
    This workflow needs more logic than a single shell command. Use the Anthropic SDK to run it.
  </CodeGroupItem>

  <CodeGroupItem language="CLI">
    This workflow needs more logic than a single shell command. Use the Anthropic SDK to run it.
  </CodeGroupItem>

  ```python Python
  client = anthropic.Anthropic()

  tools = [
      {
          "type": "advisor_20260301",
          "name": "advisor",
          "model": "claude-opus-5-6",
      }
  ]

  messages = [
      {
          "role": "user",
          "content": "Build a concurrent worker pool in Go with graceful shutdown. Keep it brief.",
      }
  ]

  response = client.beta.messages.create(
      model="claude-sonnet-5",
      max_tokens=16000,
      betas=["advisor-tool-2026-03-01"],
      tools=tools,
      messages=messages,
  )

  # Append the full response content, including any advisor_tool_result blocks
  messages.append({"role": "assistant", "content": response.content})

  # Continue the conversation
  messages.append({"role": "user", "content": "Now add a max-in-flight limit of 10."})

  response = client.beta.messages.create(
      model="claude-sonnet-5",
      max_tokens=16000,
      betas=["advisor-tool-2026-03-01"],
      tools=tools,
      messages=messages,
  )
  ```

  ```typescript TypeScript
  const client = new Anthropic();

  const tools: Anthropic.Beta.Messages.BetaToolUnion[] = [
    {
      type: "advisor_20260301",
      name: "advisor",
      model: "claude-opus-5-6"
    }
  ];

  const messages: Anthropic.Beta.Messages.BetaMessageParam[] = [
    {
      role: "user",
      content: "Build a concurrent worker pool in Go with graceful shutdown. Keep it brief."
    }
  ];

  const response = await client.beta.messages.create({
    model: "claude-sonnet-5",
    max_tokens: 16000,
    betas: ["advisor-tool-2026-03-01"],
    tools,
    messages
  });

  // Append the full response content, including any advisor_tool_result blocks
  messages.push({ role: "assistant", content: response.content });

  // Continue the conversation
  messages.push({ role: "user", content: "Now add a max-in-flight limit of 10." });

  const followUp = await client.beta.messages.create({
    model: "claude-sonnet-5",
    max_tokens: 16000,
    betas: ["advisor-tool-2026-03-01"],
    tools,
    messages
  });
  ```

  ```csharp C#
  using Anthropic.Models.Beta.Messages;
  using Messages = Anthropic.Models.Messages;

  var client = new AnthropicClient();

  var tools = new BetaToolUnion[]
  {
      new BetaAdvisorTool20260301 { Model = Messages::Model.ClaudeOpus5_6 }
  };

  var messages = new List<BetaMessageParam>
  {
      new BetaUserMessageParam { Content = "Build a concurrent worker pool in Go with graceful shutdown. Keep it brief." }
  };

  var response = await client.Beta.Messages.Create(new MessageCreateParams
  {
      Model = Messages::Model.ClaudeSonnet5,
      MaxTokens = 16000,
      Tools = tools,
      Messages = messages,
      Betas = ["advisor-tool-2026-03-01"]
  });

  // Append the full response content, including any advisor_tool_result blocks
  messages.Add(new BetaAssistantMessageParam
  {
      Content = response.Content.Select(block => new BetaContentBlockParam(block.Json)).ToList()
  });

  // Continue the conversation
  messages.Add(new BetaUserMessageParam { Content = "Now add a max-in-flight limit of 10." });

  var followUp = await client.Beta.Messages.Create(new MessageCreateParams
  {
      Model = Messages::Model.ClaudeSonnet5,
      MaxTokens = 16000,
      Tools = tools,
      Messages = messages,
      Betas = ["advisor-tool-2026-03-01"]
  });
  ```

  ```go Go
  client := anthropic.NewClient()

  tools := []anthropic.BetaToolUnionParam{
  	{OfAdvisorTool20260301: &anthropic.BetaAdvisorTool20260301Param{
  		Model: anthropic.ModelClaudeOpus5_6,
  	}},
  }

  messages := []anthropic.BetaMessageParam{
  	anthropic.NewBetaUserMessage(anthropic.NewBetaTextBlock("Build a concurrent worker pool in Go with graceful shutdown. Keep it brief.")),
  }

  response, err := client.Beta.Messages.New(context.TODO(), anthropic.BetaMessageNewParams{
  	Model:     anthropic.ModelClaudeSonnet5,
  	MaxTokens: 16000,
  	Tools:     tools,
  	Messages:  messages,
  	Betas: []anthropic.AnthropicBeta{
  		anthropic.AnthropicBetaAdvisorTool2026_03_01,
  	},
  })
  if err != nil {
  	log.Fatal(err)
  }

  // Append the full response content, including any advisor_tool_result blocks.
  messages = append(messages, response.ToParam())

  // Continue the conversation
  messages = append(messages, anthropic.NewBetaUserMessage(anthropic.NewBetaTextBlock("Now add a max-in-flight limit of 10.")))

  response, err = client.Beta.Messages.New(context.TODO(), anthropic.BetaMessageNewParams{
  	Model:     anthropic.ModelClaudeSonnet5,
  	MaxTokens: 16000,
  	Tools:     tools,
  	Messages:  messages,
  	Betas: []anthropic.AnthropicBeta{
  		anthropic.AnthropicBetaAdvisorTool2026_03_01,
  	},
  })
  if err != nil {
  	log.Fatal(err)
  }
  ```

  ```java Java
  import com.anthropic.models.beta.messages.BetaAdvisorTool20260301;
  import com.anthropic.models.beta.messages.BetaMessage;
  import com.anthropic.models.beta.messages.BetaMessageParam;
  import com.anthropic.models.beta.messages.BetaToolUnion;
  import com.anthropic.models.beta.messages.MessageCreateParams;
  import com.anthropic.models.messages.Model;

  void main() {
      AnthropicClient client = AnthropicOkHttpClient.fromEnv();

      List<BetaToolUnion> tools = List.of(
          BetaToolUnion.ofAdvisorTool20260301(
              BetaAdvisorTool20260301.builder()
                  .model(Model.CLAUDE_OPUS_5_6)
                  .build()));

      List<BetaMessageParam> messages = new ArrayList<>();
      messages.add(BetaMessageParam.ofUser(
          "Build a concurrent worker pool in Go with graceful shutdown. Keep it brief."));

      BetaMessage response = client.beta().messages().create(MessageCreateParams.builder()
          .model(Model.CLAUDE_SONNET_5)
          .maxTokens(16000L)
          .tools(tools)
          .messages(messages)
          .addBeta("advisor-tool-2026-03-01")
          .build());

      // Append the full response content, including any advisor_tool_result blocks
      messages.add(response.toParam());

      // Continue the conversation
      messages.add(BetaMessageParam.ofUser("Now add a max-in-flight limit of 10."));

      BetaMessage followUp = client.beta().messages().create(MessageCreateParams.builder()
          .model(Model.CLAUDE_SONNET_5)
          .maxTokens(16000L)
          .tools(tools)
          .messages(messages)
          .addBeta("advisor-tool-2026-03-01")
          .build());
  }
  ```

  ```php PHP
  $client = new Client();

  $tools = [
      [
          'type' => 'advisor_20260301',
          'name' => 'advisor',
          'model' => Model::CLAUDE_OPUS_5_6,
      ],
  ];

  $messages = [
      [
          'role' => 'user',
          'content' => 'Build a concurrent worker pool in Go with graceful shutdown. Keep it brief.',
      ],
  ];

  $response = $client->beta->messages->create(
      maxTokens: 16000,
      messages: $messages,
      model: Model::CLAUDE_SONNET_5,
      tools: $tools,
      betas: ['advisor-tool-2026-03-01'],
  );

  // Append the full response content, including any advisor_tool_result blocks
  $messages[] = ['role' => 'assistant', 'content' => $response->content];

  // Continue the conversation
  $messages[] = ['role' => 'user', 'content' => 'Now add a max-in-flight limit of 10.'];

  $response = $client->beta->messages->create(
      maxTokens: 16000,
      messages: $messages,
      model: Model::CLAUDE_SONNET_5,
      tools: $tools,
      betas: ['advisor-tool-2026-03-01'],
  );
  ```

  ```ruby Ruby
  client = Anthropic::Client.new

  tools = [
    {
      type: "advisor_20260301",
      name: "advisor",
      model: Anthropic::Model::CLAUDE_OPUS_5_6
    }
  ]

  messages = [
    {
      role: "user",
      content: "Build a concurrent worker pool in Go with graceful shutdown. Keep it brief."
    }
  ]

  response = client.beta.messages.create(
    model: Anthropic::Model::CLAUDE_SONNET_5,
    max_tokens: 16000,
    tools: tools,
    messages: messages,
    betas: ["advisor-tool-2026-03-01"]
  )

  # Append the full response content, including any advisor_tool_result blocks
  messages << { role: "assistant", content: response.content }

  # Continue the conversation
  messages << { role: "user", content: "Now add a max-in-flight limit of 10." }

  response = client.beta.messages.create(
    model: Anthropic::Model::CLAUDE_SONNET_5,
    max_tokens: 16000,
    tools: tools,
    messages: messages,
    betas: ["advisor-tool-2026-03-01"]
  )
  ```

  ```rust Rust
  use anthropic::{
      Client,
      types::{
          beta::{
              AnthropicBeta,
              messages::{BetaAdvisorTool20260301, BetaMessageParam, MessageCreateParams},
          },
          messages::Model,
      },
  };

  #[tokio::main]
  async fn main() -> anthropic::Result<()> {
      let client = Client::from_env()?;

      let question = BetaMessageParam::user(
          "Build a concurrent worker pool in Go with graceful shutdown. Keep it brief.",
      );
      let params = MessageCreateParams::builder()
          .model(Model::ClaudeSonnet5)
          .max_tokens(16000)
          .messages([question])
          .add_beta(AnthropicBeta::AdvisorTool2026_03_01)
          .add_tool(BetaAdvisorTool20260301::new(Model::ClaudeOpus5_6))
          .build();
      let response = client.beta().messages().create(&params).await?;

      let params = params
          // Append the full response content, including any advisor_tool_result blocks
          .add_message(response)
          // Continue the conversation
          .add_message(BetaMessageParam::user(
              "Now add a max-in-flight limit of 10.",
          ));
      let response = client.beta().messages().create(params).await?;
      Ok(())
  }
  ```
</CodeGroup>

You can drop the advisor tool from `tools` in a follow-up request while the message history still contains `advisor_tool_result` blocks. The API accepts the request and keeps the historical blocks, but the model cannot call the advisor in that request. Two conditions apply:

* **No advisor call is still pending.** See [Resuming a paused turn](https://platform.claude.com/docs/en/agents-and-tools/tool-use/advisor-tool#resuming-a-paused-turn).
* **You still send the `advisor-tool-2026-03-01` beta header.** The API needs it to accept those history blocks. That header covers the `advisor_tool_result` blocks, not thinking blocks.

**Exception: a history that also contains thinking blocks.** Removing the advisor tool is an [edit to `tools`](https://platform.claude.com/docs/en/build-with-claude/preserved-thinking/prefix-checks#what-counts-as-an-edit). So is changing its `model`, `max_uses`, `max_tokens`, or `caching`. An edit to `tools` invalidates the thinking blocks already in the history.

* **What happens:** If the executor model [runs the prefix check](https://platform.claude.com/docs/en/build-with-claude/preserved-thinking/prefix-checks#enforcement), the request can get a [400 error](https://platform.claude.com/docs/en/api/errors#thinking-block-conversation-mismatch).
* **How to continue:** Set `thinking.block_binding.prefix_mismatch_behavior` to `"drop_block"` on that request and on every later request in the conversation. The API then drops those thinking blocks. This setting is in beta and needs the `thinking-binding-controls-2026-08-01` beta header.

<Note>
  The advisor tool has no built-in conversation-level cap. To limit advisor calls across a conversation, count them client-side. When you reach your ceiling, remove the advisor tool from your `tools` array. You do not need to strip `advisor_tool_result` blocks from your message history. If your history also contains thinking blocks, read the preceding exception first. In that case, unless you set `"drop_block"`, the request can get a [400 error](https://platform.claude.com/docs/en/api/errors#thinking-block-conversation-mismatch).
</Note>

### Resuming a paused turn

A response can end with `stop_reason: "pause_turn"` while an advisor call is still pending. When that occurs, the response contains the advisor’s `server_tool_use` block with no `advisor_tool_result` for it. To resume, append that assistant message to `messages` with its content unchanged, keeping the `server_tool_use` block, and send the request again with the same advisor tool and beta header. You do not need to add a user message or a `tool_result` block. The API runs the pending advisor call and continues the executor’s turn in the new response. A resumed turn can pause again. If it does, repeat the same step. Omitting the advisor tool from the resume request returns a 400 `invalid_request_error`, because the pending `server_tool_use` block has no tool definition to run against; include the tool whenever a call is pending. If instead the executor called one of your tools in the same turn, the response ends with `stop_reason: "tool_use"` while the advisor call is still pending. Send the `tool_result` blocks as usual, and the pending advisor call runs at the start of that next request. See [Mixing server tools and client tools in one turn](https://platform.claude.com/docs/en/agents-and-tools/tool-use/server-tools#mixing-server-tools-and-client-tools-in-one-turn).

If the request enables Resumable Messages, which are in beta, continue a `pause_turn` response with its resumption token. A continuation request that enables Resumable Messages and has no token can return a 400 error. For the steps, see [Server tools](https://platform.claude.com/docs/en/build-with-claude/resumption-special-cases#server-tools) in Resumable Messages with other features.

### Mid-conversation nudge for under-calling executors

If a Haiku executor has not called the advisor in its first assistant turn, add a short reminder. Send it as another user message before the second assistant turn. In Anthropic’s testing, the effect of this nudge on task pass rates depended on the executor:

* **Claude Haiku 4.5:** Pass rates rose by roughly 7 percentage points.
* **Sonnet:** Pass rates didn’t measurably change. If you nudge a Sonnet executor, follow the timing advice later in this section.
* **Opus:** Pass rates fell slightly, so don’t nudge Opus executors.

With the default `NUDGE_TURN` of 2, the reminder typically arrives after the model has oriented on the task but before it has committed to an approach.

<CodeGroup exclude="shell:cURL, shell:CLI">
  <CodeGroupItem language="cURL">
    This workflow needs more logic than a single shell command. Use the Anthropic SDK to run it.
  </CodeGroupItem>

  <CodeGroupItem language="CLI">
    This workflow needs more logic than a single shell command. Use the Anthropic SDK to run it.
  </CodeGroupItem>

  ```python Python
  client = anthropic.Anthropic()

  NUDGE_TURN = 2  # inject before this assistant turn if no advisor call yet
  NUDGE_TEXT = (
      "You have not consulted the advisor yet. If the task has a non-obvious "
      "design decision or a failure mode you haven't ruled out, call advisor "
      "now before committing to an approach."
  )
  MAX_TURNS = 10  # agent loop cap


  def run_your_tools(content):
      # Replace with your tool dispatch. Returns one tool_result block for each tool_use block.
      return [
          {
              "type": "tool_result",
              "tool_use_id": block.id,
              "content": "Replace with your tool output.",
          }
          for block in content
          if block.type == "tool_use"
      ]


  tools = [
      {
          "type": "advisor_20260301",
          "name": "advisor",
          "model": "claude-opus-5-6",
      },
      # ... your other tools
  ]
  task = "Build a concurrent worker pool in Go with graceful shutdown."
  messages = [{"role": "user", "content": task}]
  advisor_called = False

  for turn in range(1, MAX_TURNS + 1):
      response = client.beta.messages.create(
          model="claude-haiku-5-5",
          max_tokens=4096,
          betas=["advisor-tool-2026-03-01"],
          tools=tools,
          messages=messages,
      )
      messages.append({"role": "assistant", "content": response.content})
      advisor_called = advisor_called or any(
          block.type == "server_tool_use" and block.name == "advisor"
          for block in response.content
      )
      if response.stop_reason == "pause_turn":
          continue  # server tool pending; re-send to let the API complete it
      if response.stop_reason != "tool_use":
          # end_turn, or a stop such as max_tokens that needs handling
          # (explained after this example)
          break

      results = run_your_tools(response.content)  # list of tool_result blocks
      if results:
          messages.append({"role": "user", "content": results})
      # Skip this if your system prompt already tells the model to call sparingly.
      if turn == NUDGE_TURN - 1 and not advisor_called:
          messages.append({"role": "user", "content": NUDGE_TEXT})
  ```

  ```typescript TypeScript
  const client = new Anthropic();

  const NUDGE_TURN = 2; // inject before this assistant turn if no advisor call yet
  const NUDGE_TEXT =
    "You have not consulted the advisor yet. If the task has a non-obvious " +
    "design decision or a failure mode you haven't ruled out, call advisor " +
    "now before committing to an approach.";
  const MAX_TURNS = 10; // agent loop cap

  function runYourTools(
    content: Anthropic.Beta.Messages.BetaContentBlock[]
  ): Anthropic.Beta.Messages.BetaToolResultBlockParam[] {
    // Replace with your tool dispatch. Returns one tool_result block for each tool_use block.
    return content
      .filter((block) => block.type === "tool_use")
      .map((block) => ({
        type: "tool_result" as const,
        tool_use_id: block.id,
        content: "Replace with your tool output."
      }));
  }

  const tools: Anthropic.Beta.Messages.BetaToolUnion[] = [
    { type: "advisor_20260301", name: "advisor", model: "claude-opus-5-6" }
    // ... your other tools
  ];
  const task = "Build a concurrent worker pool in Go with graceful shutdown.";
  const messages: Anthropic.Beta.Messages.BetaMessageParam[] = [{ role: "user", content: task }];
  let advisorCalled = false;

  for (let turn = 1; turn <= MAX_TURNS; turn++) {
    const response = await client.beta.messages.create({
      model: "claude-haiku-5-5",
      max_tokens: 4096,
      betas: ["advisor-tool-2026-03-01"],
      tools,
      messages
    });
    messages.push({ role: "assistant", content: response.content });
    advisorCalled =
      advisorCalled ||
      response.content.some(
        (block) => block.type === "server_tool_use" && block.name === "advisor"
      );
    if (response.stop_reason === "pause_turn") {
      continue; // server tool pending; re-send to let the API complete it
    }
    if (response.stop_reason !== "tool_use") {
      // end_turn, or a stop such as max_tokens that needs handling
      // (explained after this example)
      break;
    }

    const results = runYourTools(response.content); // list of tool_result blocks
    if (results.length > 0) {
      messages.push({ role: "user", content: results });
    }
    // Skip this if your system prompt already tells the model to call sparingly.
    if (turn === NUDGE_TURN - 1 && !advisorCalled) {
      messages.push({ role: "user", content: NUDGE_TEXT });
    }
  }
  ```

  ```csharp C#
  using Anthropic.Models.Beta.Messages;
  using Messages = Anthropic.Models.Messages;

  var client = new AnthropicClient();

  const int NudgeTurn = 2; // inject before this assistant turn if no advisor call yet
  const string NudgeText =
      "You have not consulted the advisor yet. If the task has a non-obvious "
      + "design decision or a failure mode you haven't ruled out, call advisor "
      + "now before committing to an approach.";
  const int MaxTurns = 10; // agent loop cap

  // Replace with your tool dispatch. Returns one tool_result block for each tool_use block.
  List<BetaContentBlockParam> RunYourTools(IReadOnlyList<BetaContentBlock> content)
  {
      List<BetaContentBlockParam> results = [];
      foreach (var block in content)
      {
          if (block.TryPickToolUse(out var toolUse))
          {
              results.Add(new BetaToolResultBlockParam
              {
                  ToolUseID = toolUse.ID,
                  Content = "Replace with your tool output."
              });
          }
      }
      return results;
  }

  var tools = new BetaToolUnion[]
  {
      new BetaAdvisorTool20260301 { Model = Messages::Model.ClaudeOpus5_6 }
      // ... your other tools
  };
  var task = "Build a concurrent worker pool in Go with graceful shutdown.";
  var messages = new List<BetaMessageParam> { new BetaUserMessageParam { Content = task } };
  var advisorCalled = false;

  for (var turn = 1; turn <= MaxTurns; turn++)
  {
      var response = await client.Beta.Messages.Create(new MessageCreateParams
      {
          Model = Messages::Model.ClaudeHaiku5_5,
          MaxTokens = 4096,
          Tools = tools,
          Messages = messages,
          Betas = ["advisor-tool-2026-03-01"]
      });
      messages.Add(new BetaAssistantMessageParam
      {
          Content = response.Content.Select(block => new BetaContentBlockParam(block.Json)).ToList()
      });
      advisorCalled =
          advisorCalled
          || response.Content.Any(block =>
              block.TryPickServerToolUse(out var serverToolUse)
              && serverToolUse.Name.Value() == Name.Advisor
          );
      if (response.StopReason == BetaStopReason.PauseTurn)
      {
          continue; // server tool pending; re-send to let the API complete it
      }
      if (response.StopReason != BetaStopReason.ToolUse)
      {
          // end_turn, or a stop such as max_tokens that needs handling
          // (explained after this example)
          break;
      }

      var results = RunYourTools(response.Content); // list of tool_result blocks
      if (results.Count > 0)
      {
          messages.Add(new BetaUserMessageParam { Content = results });
      }
      // Skip this if your system prompt already tells the model to call sparingly.
      if (turn == NudgeTurn - 1 && !advisorCalled)
      {
          messages.Add(new BetaUserMessageParam { Content = NudgeText });
      }
  }
  ```

  ```go Go
  const (
  	nudgeTurn = 2 // inject before this assistant turn if no advisor call yet
  	nudgeText = "You have not consulted the advisor yet. If the task has a non-obvious " +
  		"design decision or a failure mode you haven't ruled out, call advisor " +
  		"now before committing to an approach."
  	maxTurns = 10 // agent loop cap
  )

  // Replace with your tool dispatch. Returns one tool_result block for each tool_use block.
  func runYourTools(content []anthropic.BetaContentBlockUnion) []anthropic.BetaContentBlockParamUnion {
  	var results []anthropic.BetaContentBlockParamUnion
  	for _, block := range content {
  		if block.Type == "tool_use" {
  			results = append(results, anthropic.NewBetaToolResultBlock(block.ID, "Replace with your tool output.", false))
  		}
  	}
  	return results
  }

  func main() {
  	client := anthropic.NewClient()

  	tools := []anthropic.BetaToolUnionParam{
  		{OfAdvisorTool20260301: &anthropic.BetaAdvisorTool20260301Param{
  			Model: anthropic.ModelClaudeOpus5_6,
  		}},
  		// ... your other tools
  	}
  	task := "Build a concurrent worker pool in Go with graceful shutdown."
  	messages := []anthropic.BetaMessageParam{
  		anthropic.NewBetaUserMessage(anthropic.NewBetaTextBlock(task)),
  	}
  	advisorCalled := false

  	for turn := 1; turn <= maxTurns; turn++ {
  		response, err := client.Beta.Messages.New(context.TODO(), anthropic.BetaMessageNewParams{
  			Model:     anthropic.ModelClaudeHaiku5_5,
  			MaxTokens: 4096,
  			Tools:     tools,
  			Messages:  messages,
  			Betas: []anthropic.AnthropicBeta{
  				anthropic.AnthropicBetaAdvisorTool2026_03_01,
  			},
  		})
  		if err != nil {
  			log.Fatal(err)
  		}

  		messages = append(messages, response.ToParam())

  		for _, block := range response.Content {
  			if block.Type == "server_tool_use" && block.Name == "advisor" {
  				advisorCalled = true
  			}
  		}
  		if response.StopReason == anthropic.BetaStopReasonPauseTurn {
  			continue // server tool pending; re-send to let the API complete it
  		}
  		if response.StopReason != anthropic.BetaStopReasonToolUse {
  			// end_turn, or a stop such as max_tokens that needs handling
  			// (explained after this example)
  			break
  		}

  		results := runYourTools(response.Content) // list of tool_result blocks
  		if len(results) > 0 {
  			messages = append(messages, anthropic.NewBetaUserMessage(results...))
  		}
  		// Skip this if your system prompt already tells the model to call sparingly.
  		if turn == nudgeTurn-1 && !advisorCalled {
  			messages = append(messages, anthropic.NewBetaUserMessage(anthropic.NewBetaTextBlock(nudgeText)))
  		}
  	}
  }
  ```

  ```java Java
  import com.anthropic.models.beta.messages.BetaAdvisorTool20260301;
  import com.anthropic.models.beta.messages.BetaContentBlock;
  import com.anthropic.models.beta.messages.BetaContentBlockParam;
  import com.anthropic.models.beta.messages.BetaMessage;
  import com.anthropic.models.beta.messages.BetaMessageParam;
  import com.anthropic.models.beta.messages.BetaServerToolUseBlock;
  import com.anthropic.models.beta.messages.BetaStopReason;
  import com.anthropic.models.beta.messages.BetaToolResultBlockParam;
  import com.anthropic.models.beta.messages.BetaToolUnion;
  import com.anthropic.models.beta.messages.MessageCreateParams;
  import com.anthropic.models.messages.Model;

  static final int NUDGE_TURN = 2; // inject before this assistant turn if no advisor call yet
  static final String NUDGE_TEXT =
      "You have not consulted the advisor yet. If the task has a non-obvious "
          + "design decision or a failure mode you haven't ruled out, call advisor "
          + "now before committing to an approach.";
  static final int MAX_TURNS = 10; // agent loop cap

  // Replace with your tool dispatch. Returns one tool_result block for each tool_use block.
  List<BetaContentBlockParam> runYourTools(List<BetaContentBlock> content) {
      List<BetaContentBlockParam> results = new ArrayList<>();
      for (BetaContentBlock block : content) {
          if (block.isToolUse()) {
              results.add(BetaContentBlockParam.ofToolResult(
                  BetaToolResultBlockParam.builder()
                      .toolUseId(block.asToolUse().id())
                      .content("Replace with your tool output.")
                      .build()));
          }
      }
      return results;
  }

  void main() {
      AnthropicClient client = AnthropicOkHttpClient.fromEnv();

      List<BetaToolUnion> tools = List.of(
          BetaToolUnion.ofAdvisorTool20260301(
              BetaAdvisorTool20260301.builder()
                  .model(Model.CLAUDE_OPUS_5_6)
                  .build())
          // ... your other tools
      );
      String task = "Build a concurrent worker pool in Go with graceful shutdown.";
      List<BetaMessageParam> messages = new ArrayList<>();
      messages.add(BetaMessageParam.ofUser(task));
      boolean advisorCalled = false;

      for (int turn = 1; turn <= MAX_TURNS; turn++) {
          BetaMessage response = client.beta().messages().create(MessageCreateParams.builder()
              .model(Model.CLAUDE_HAIKU_5_5)
              .maxTokens(4096L)
              .tools(tools)
              .messages(messages)
              .addBeta("advisor-tool-2026-03-01")
              .build());
          messages.add(response.toParam());
          advisorCalled = advisorCalled
              || response.content().stream().anyMatch(block ->
                  block.isServerToolUse()
                      && block.asServerToolUse().name().equals(BetaServerToolUseBlock.Name.ADVISOR));
          BetaStopReason stopReason = response.stopReason().orElse(null);
          if (BetaStopReason.PAUSE_TURN.equals(stopReason)) {
              continue; // server tool pending; re-send to let the API complete it
          }
          if (!BetaStopReason.TOOL_USE.equals(stopReason)) {
              // end_turn, or a stop such as max_tokens that needs handling
              // (explained after this example)
              break;
          }

          List<BetaContentBlockParam> results = runYourTools(response.content()); // list of tool_result blocks
          if (!results.isEmpty()) {
              messages.add(BetaMessageParam.ofUserOfContentBlockParams(results));
          }
          // Skip this if your system prompt already tells the model to call sparingly.
          if (turn == NUDGE_TURN - 1 && !advisorCalled) {
              messages.add(BetaMessageParam.ofUser(NUDGE_TEXT));
          }
      }
  }
  ```

  ```php PHP
  $client = new Client();

  const NUDGE_TURN = 2; // inject before this assistant turn if no advisor call yet
  const NUDGE_TEXT = 'You have not consulted the advisor yet. If the task has a non-obvious '
      . "design decision or a failure mode you haven't ruled out, call advisor "
      . 'now before committing to an approach.';
  const MAX_TURNS = 10; // agent loop cap

  // Replace with your tool dispatch. Returns one tool_result block for each tool_use block.
  function runYourTools(array $content): array
  {
      $results = [];
      foreach ($content as $block) {
          if ($block instanceof \Anthropic\Beta\Messages\BetaToolUseBlock) {
              $results[] = [
                  'type' => 'tool_result',
                  'tool_use_id' => $block->id,
                  'content' => 'Replace with your tool output.',
              ];
          }
      }
      return $results;
  }

  $tools = [
      ['type' => 'advisor_20260301', 'name' => 'advisor', 'model' => Model::CLAUDE_OPUS_5_6],
      // ... your other tools
  ];
  $task = 'Build a concurrent worker pool in Go with graceful shutdown.';
  $messages = [['role' => 'user', 'content' => $task]];
  $advisorCalled = false;

  for ($turn = 1; $turn <= MAX_TURNS; $turn++) {
      $response = $client->beta->messages->create(
          maxTokens: 4096,
          messages: $messages,
          model: Model::CLAUDE_HAIKU_5_5,
          tools: $tools,
          betas: ['advisor-tool-2026-03-01'],
      );
      $messages[] = ['role' => 'assistant', 'content' => $response->content];
      foreach ($response->content as $block) {
          if ($block instanceof \Anthropic\Beta\Messages\BetaServerToolUseBlock && $block->name === 'advisor') {
              $advisorCalled = true;
          }
      }
      if ($response->stopReason === 'pause_turn') {
          continue; // server tool pending; re-send to let the API complete it
      }
      if ($response->stopReason !== 'tool_use') {
          // end_turn, or a stop such as max_tokens that needs handling
          // (explained after this example)
          break;
      }

      $results = runYourTools($response->content); // list of tool_result blocks
      if ($results !== []) {
          $messages[] = ['role' => 'user', 'content' => $results];
      }
      // Skip this if your system prompt already tells the model to call sparingly.
      if ($turn === NUDGE_TURN - 1 && !$advisorCalled) {
          $messages[] = ['role' => 'user', 'content' => NUDGE_TEXT];
      }
  }
  ```

  ```ruby Ruby
  client = Anthropic::Client.new

  NUDGE_TURN = 2 # inject before this assistant turn if no advisor call yet
  NUDGE_TEXT =
    "You have not consulted the advisor yet. If the task has a non-obvious " \
    "design decision or a failure mode you haven't ruled out, call advisor " \
    "now before committing to an approach."
  MAX_TURNS = 10 # agent loop cap

  # Replace with your tool dispatch. Returns one tool_result block for each tool_use block.
  def run_your_tools(content)
    content.filter_map do |block|
      next unless block.type == :tool_use
      { type: "tool_result", tool_use_id: block.id, content: "Replace with your tool output." }
    end
  end

  tools = [
    { type: "advisor_20260301", name: "advisor", model: Anthropic::Model::CLAUDE_OPUS_5_6 }
    # ... your other tools
  ]
  task = "Build a concurrent worker pool in Go with graceful shutdown."
  messages = [{ role: "user", content: task }]
  advisor_called = false

  (1..MAX_TURNS).each do |turn|
    response = client.beta.messages.create(
      model: Anthropic::Model::CLAUDE_HAIKU_5_5,
      max_tokens: 4096,
      tools: tools,
      messages: messages,
      betas: ["advisor-tool-2026-03-01"]
    )
    messages << { role: "assistant", content: response.content }
    advisor_called ||= response.content.any? do |block|
      block.type == :server_tool_use && block.name == :advisor
    end
    next if response.stop_reason == :pause_turn # server tool pending; re-send to let the API complete it
    # end_turn, or a stop such as max_tokens that needs handling
    # (explained after this example)
    break unless response.stop_reason == :tool_use

    results = run_your_tools(response.content) # list of tool_result blocks
    messages << { role: "user", content: results } unless results.empty?
    # Skip this if your system prompt already tells the model to call sparingly.
    messages << { role: "user", content: NUDGE_TEXT } if turn == NUDGE_TURN - 1 && !advisor_called
  end
  ```

  ```rust Rust
  use anthropic::{
      Client,
      types::{
          beta::{
              AnthropicBeta,
              messages::{
                  BetaAdvisorTool20260301, BetaContentBlock, BetaMessage, BetaMessageParam,
                  BetaServerToolUseBlockName, BetaStopReason, BetaToolResultBlockParam,
                  MessageCreateParams,
              },
          },
          messages::Model,
      },
  };

  // Replace with your tool dispatch. Returns one tool_result block for each tool_use block.
  fn run_your_tools(response: &BetaMessage) -> Vec<BetaToolResultBlockParam> {
      response
          .tool_uses()
          .map(|call| call.result("Replace with your tool output."))
          .collect()
  }

  #[tokio::main]
  async fn main() -> anthropic::Result<()> {
      const NUDGE_TURN: u32 = 2; // inject before this assistant turn if no advisor call yet
      const NUDGE_TEXT: &str = "You have not consulted the advisor yet. If the task has a \
          non-obvious design decision or a failure mode you haven't ruled out, call advisor \
          now before committing to an approach.";
      const MAX_TURNS: u32 = 10; // agent loop cap

      let client = Client::from_env()?;

      let task =
          BetaMessageParam::user("Build a concurrent worker pool in Go with graceful shutdown.");
      let mut params = MessageCreateParams::builder()
          .model(Model::ClaudeHaiku5_5)
          .max_tokens(4096)
          .messages([task])
          .add_tool(BetaAdvisorTool20260301::new(Model::ClaudeOpus5_6))
          // ... your other tools
          .add_beta(AnthropicBeta::AdvisorTool2026_03_01)
          .build();
      let mut advisor_called = false;

      for turn in 1..=MAX_TURNS {
          let response = client.beta().messages().create(&params).await?;
          params = params.add_message(response.clone());
          advisor_called |= response.content.iter().any(|block| {
              matches!(
                  block,
                  BetaContentBlock::ServerToolUse(call)
                      if call.name == BetaServerToolUseBlockName::Advisor
              )
          });

          match response.stop_reason {
              Some(BetaStopReason::ToolUse) => {}
              // Server tool pending; re-send to let the API complete it
              Some(BetaStopReason::PauseTurn) => continue,
              // end_turn, or a stop such as max_tokens that needs handling
              // (explained after this example)
              _ => break,
          }

          let results = run_your_tools(&response);
          if !results.is_empty() {
              params = params.add_message(BetaMessageParam::user(results));
          }
          // Skip this if your system prompt already tells the model to call sparingly.
          if turn == NUDGE_TURN - 1 && !advisor_called {
              params = params.add_message(BetaMessageParam::user(NUDGE_TEXT));
          }
      }
      Ok(())
  }
  ```
</CodeGroup>

The loop ends on any stop reason other than `tool_use` or `pause_turn`. If `max_tokens` cuts a response off, drop the truncated assistant turn from `messages` and [retry with a higher `max_tokens`](https://platform.claude.com/docs/en/build-with-claude/handling-stop-reasons#max-tokens). When that turn contains no `tool_use` block, you can instead keep it and [continue the response](https://platform.claude.com/docs/en/build-with-claude/handling-stop-reasons#ensuring-complete-responses) with a new user message. Re-sending the truncated assistant turn as the last message is a [prefill](https://platform.claude.com/docs/en/api/errors#prefill-not-supported), which Claude 4.6 and later models reject.

Append the nudge as its own user message after the tool results rather than as a sibling block in the same message. Consecutive user messages are valid. In Anthropic’s testing on Claude Haiku 4.5 and Sonnet executors they behaved equivalently to a sibling block. The separate-message shape also keeps the reminder clearly distinct from tool output.

**Trade-offs:** The nudge raises the call rate, which can push trivially simple tasks into an unnecessary consult. If your workload mixes simple and complex tasks, consider raising `NUDGE_TURN` to 3 so two-turn tasks complete before the nudge fires, or gate the nudge on a task-complexity signal you already compute. If your system prompt already contains restraint language (“reserve the advisor for genuine uncertainty”), skip the nudge entirely, because the two instructions conflict.

**Timing:** A nudge can trigger a call before the executor has read the problem or gathered context. That call can displace a better-timed one. Before you add the nudge, measure when your executor first calls the advisor. If it already calls reliably, typically starting at turn N, set `NUDGE_TURN` greater than N.

Anthropic’s tests of a nudge at turn 2 had these results:

* Most nudged attempts called the advisor immediately: 74 percent on Sonnet and 98 percent on Claude Haiku 4.5.
* On workloads whose first call normally came at turn 7 or later, the nudge correlated with a 3 to 4 percentage-point drop in task performance.
* On a browse workload with a baseline call rate of 86 percent, the nudge raised advisor use at no cost to task performance.

### Forcing an advisor call

To force an advisor call on a request, set `tool_choice` (java, php: `toolChoice`; csharp, go: `ToolChoice`) to `{"type": "tool", "name": "advisor"}`. The API returns a `400 invalid_request_error` in either of these cases:

* The executor is a [model that rejects forced tool use](https://platform.claude.com/docs/en/agents-and-tools/tool-use/define-tools#forcing-tool-use).
* The request uses manual [extended thinking](https://platform.claude.com/docs/en/build-with-claude/extended-thinking) (`thinking: {type: "enabled"}`) rather than [adaptive thinking](https://platform.claude.com/docs/en/build-with-claude/thinking/adaptive).

If you can’t force a call, prompt for one. For an Opus executor, follow [Increasing advisor calls on Opus executors](https://platform.claude.com/docs/en/agents-and-tools/tool-use/advisor-tool#increasing-advisor-calls-on-opus-executors). For other executors, use the [mid-conversation nudge](https://platform.claude.com/docs/en/agents-and-tools/tool-use/advisor-tool#mid-conversation-nudge-for-under-calling-executors). A prompt doesn’t guarantee a call, so measure how often your executor makes one.

## Streaming

The advisor sub-inference does not stream. The executor’s stream pauses while the advisor runs; then the full result arrives in a single event.

The `server_tool_use` block with `name: "advisor"` signals that an advisor call is starting. The pause starts when that block closes (`content_block_stop`). During the pause, the stream is quiet except for standard SSE `ping` keepalives emitted roughly every 30 seconds. Short advisor calls might show no pings.

When the advisor call completes, the `advisor_tool_result` arrives fully formed in a single `content_block_start` event (no deltas). Executor output then resumes streaming.

A `message_delta` event follows with the updated `usage.iterations` array reflecting the advisor’s token counts.

## Usage and billing

Advisor calls run as a separate sub-inference billed at the advisor model’s rates. Usage is reported in the `usage.iterations[]` array:

```json
{
  "usage": {
    "input_tokens": 1760,
    "cache_read_input_tokens": 412,
    "cache_creation_input_tokens": 0,
    "output_tokens": 531,
    "iterations": [
      {
        "type": "message",
        "input_tokens": 412,
        "cache_read_input_tokens": 0,
        "cache_creation_input_tokens": 0,
        "output_tokens": 89
      },
      {
        "type": "advisor_message",
        "model": "claude-opus-5-6",
        "input_tokens": 823,
        "cache_read_input_tokens": 0,
        "cache_creation_input_tokens": 0,
        "output_tokens": 1612
      },
      {
        "type": "message",
        "input_tokens": 1348,
        "cache_read_input_tokens": 412,
        "cache_creation_input_tokens": 0,
        "output_tokens": 442
      }
    ]
  }
}
```

Top-level `usage` fields reflect executor tokens only. Advisor tokens are not rolled into the top-level totals because they are billed at a different rate. Iterations with `type: "advisor_message"` are billed at the advisor model’s rates, and iterations with `type: "message"` are billed at the executor model’s rates.

Every top-level `usage` field is the sum of that field across all executor iterations, including `input_tokens`, `output_tokens`, and `cache_read_input_tokens`. Because each executor iteration re-sends the growing conversation, later iterations’ inputs include earlier iterations’ output, so summed `input_tokens` exceeds the size of any single prompt. Use `usage.iterations` for a full per-iteration breakdown when building cost-tracking logic.

Advisor output is typically 400 to 700 text tokens, or 1,400 to 1,800 tokens total including thinking. The cost savings come from the advisor not generating your full final output. The executor does that at its lower rate.

The top-level `max_tokens` applies to executor output only. It does not bound advisor sub-inference tokens. To cap advisor output directly, set [`max_tokens` on the tool definition](https://platform.claude.com/docs/en/agents-and-tools/tool-use/advisor-tool#capping-advisor-output). The advisor’s tokens also do not draw from any [task budget](https://platform.claude.com/docs/en/build-with-claude/task-budgets) applied to the executor.

[Priority Tier](https://platform.claude.com/docs/en/api/service-tiers) applies to each model independently. A Priority Tier commitment on the executor model does not extend to the advisor. Advisor calls run at Priority Tier only if your organization also holds a commitment on the advisor model.

## Advisor prompt caching

There are two independent caching layers.

### Executor-side caching

The `advisor_tool_result` block is cacheable like any other content block. A `cache_control` breakpoint placed after it in a later request hits. The executor’s prompt always contains the plaintext advice regardless of whether your client received `text` or `encrypted_content`, so caching behavior is identical for both result variants.

### Advisor-side caching

Set `caching` on the tool definition to enable prompt caching for the advisor’s own transcript across calls within the same conversation:

<CodeGroup exclude="shell">
  ```python Python
  tools = [
      {
          "type": "advisor_20260301",
          "name": "advisor",
          "model": "claude-opus-5-6",
          "caching": {"type": "ephemeral", "ttl": "5m"},
      }
  ]
  ```

  ```typescript TypeScript
  const tools: Anthropic.Beta.Messages.BetaToolUnion[] = [
    {
      type: "advisor_20260301",
      name: "advisor",
      model: "claude-opus-5-6",
      caching: { type: "ephemeral", ttl: "5m" }
    }
  ];
  ```

  ```csharp C#
  using Anthropic.Models.Beta.Messages;
  using Messages = Anthropic.Models.Messages;

  var tools = new BetaToolUnion[]
  {
      new BetaAdvisorTool20260301
      {
          Model = Messages::Model.ClaudeOpus5_6,
          Caching = new BetaCacheControlEphemeral { Ttl = Ttl.Ttl5m }
      }
  };
  ```

  ```go Go
  tools := []anthropic.BetaToolUnionParam{
  	{OfAdvisorTool20260301: &anthropic.BetaAdvisorTool20260301Param{
  		Model:   anthropic.ModelClaudeOpus5_6,
  		Caching: anthropic.BetaCacheControlEphemeralParam{TTL: anthropic.BetaCacheControlEphemeralTTLTTL5m},
  	}},
  }
  ```

  ```java Java
  import com.anthropic.models.beta.messages.BetaAdvisorTool20260301;
  import com.anthropic.models.beta.messages.BetaCacheControlEphemeral;
  import com.anthropic.models.beta.messages.BetaToolUnion;
  import com.anthropic.models.messages.Model;

  List<BetaToolUnion> tools = List.of(
      BetaToolUnion.ofAdvisorTool20260301(BetaAdvisorTool20260301.builder()
          .model(Model.CLAUDE_OPUS_5_6)
          .caching(BetaCacheControlEphemeral.builder()
              .ttl(BetaCacheControlEphemeral.Ttl.TTL_5M)
              .build())
          .build()));
  ```

  ```php PHP
  $tools = [
      [
          'type' => 'advisor_20260301',
          'name' => 'advisor',
          'model' => Model::CLAUDE_OPUS_5_6,
          'caching' => ['type' => 'ephemeral', 'ttl' => '5m'],
      ],
  ];
  ```

  ```ruby Ruby
  tools = [
    {
      type: "advisor_20260301",
      name: "advisor",
      model: Anthropic::Model::CLAUDE_OPUS_5_6,
      caching: { type: "ephemeral", ttl: "5m" }
    }
  ]
  ```

  ```rust Rust
  use anthropic::types::{
      beta::messages::{
          BetaAdvisorTool20260301, BetaCacheControlEphemeral, BetaCacheControlEphemeralTtl,
      },
      messages::Model,
  };

  #[tokio::main]
  async fn main() -> anthropic::Result<()> {
      let advisor = BetaAdvisorTool20260301::new(Model::ClaudeOpus5_6)
          .caching(BetaCacheControlEphemeral::new().ttl(BetaCacheControlEphemeralTtl::FiveMinutes));
      let tools = [advisor];
      Ok(())
  }
  ```
</CodeGroup>

The advisor’s prompt on the Nth call is the (N-1)th call’s prompt with one more segment appended, so the prefix is stable across calls. With `caching` enabled, each advisor call writes a cache entry, and the next call reads up to that point and pays only for the delta. You’ll see `cache_read_input_tokens` become non-zero on the second and later `advisor_message` iterations.

**When to enable it:** The cache write costs more than the reads save when the advisor is called two or fewer times in each conversation. Caching breaks even at roughly three advisor calls and improves from there. Enable it for long agent loops, and keep it off for short tasks.

**Keep it consistent:** Set `caching` once and leave it for the whole conversation. Toggling it off and on mid-conversation causes cache misses. Each toggle is also an edit to `tools`. That edit can make the next request return a 400 error. [Multi-turn conversations](https://platform.claude.com/docs/en/agents-and-tools/tool-use/advisor-tool#multi-turn-conversations) explains when this happens and what to set.

<Warning>
  [`clear_thinking`](https://platform.claude.com/docs/en/build-with-claude/context-editing) with a `keep` value other than `"all"` shifts the advisor’s quoted transcript each turn, causing advisor-side cache misses. This is a cost degradation only. Advice quality is unaffected. When thinking is on without explicit `clear_thinking` configuration, Opus models before Claude Opus 4.5, Sonnet models before Claude Sonnet 4.6, and Haiku models through Claude Haiku 4.5 default to `keep: {type: "thinking_turns", value: 1}`, which triggers this behavior. Claude Opus 4.5 and later Opus models, Claude Sonnet 4.6 and later Sonnet models, Claude Haiku 5.5, and Claude Fable and Claude Mythos models keep all turns by default. Set `keep: "all"` to preserve advisor cache stability.
</Warning>

## Combining with other tools

The advisor tool composes with other server-side and client-side tools. Add them all to the same `tools` array:

<CodeGroup exclude="shell">
  ```python Python
  tools = [
      {
          "type": "web_search_20250305",
          "name": "web_search",
          "max_uses": 5,
      },
      {
          "type": "advisor_20260301",
          "name": "advisor",
          "model": "claude-opus-5-6",
      },
      {
          "name": "run_bash",
          "description": "Run a bash command",
          "input_schema": {
              "type": "object",
              "properties": {"command": {"type": "string"}},
          },
      },
  ]
  ```

  ```typescript TypeScript
  const tools: Anthropic.Beta.Messages.BetaToolUnion[] = [
    {
      type: "web_search_20250305",
      name: "web_search",
      max_uses: 5
    },
    {
      type: "advisor_20260301",
      name: "advisor",
      model: "claude-opus-5-6"
    },
    {
      name: "run_bash",
      description: "Run a bash command",
      input_schema: {
        type: "object",
        properties: { command: { type: "string" } }
      }
    }
  ];
  ```

  ```csharp C#
  using System.Text.Json;
  using Anthropic.Models.Beta.Messages;
  using Messages = Anthropic.Models.Messages;

  var tools = new BetaToolUnion[]
  {
      new BetaWebSearchTool20250305 { MaxUses = 5 },
      new BetaAdvisorTool20260301 { Model = Messages::Model.ClaudeOpus5_6 },
      new BetaTool
      {
          Name = "run_bash",
          Description = "Run a bash command",
          InputSchema = new()
          {
              Properties = new Dictionary<string, JsonElement>
              {
                  ["command"] = JsonSerializer.SerializeToElement(new { type = "string" })
              }
          }
      }
  };
  ```

  ```go Go
  tools := []anthropic.BetaToolUnionParam{
  	{OfWebSearchTool20250305: &anthropic.BetaWebSearchTool20250305Param{
  		MaxUses: anthropic.Int(5),
  	}},
  	{OfAdvisorTool20260301: &anthropic.BetaAdvisorTool20260301Param{
  		Model: anthropic.ModelClaudeOpus5_6,
  	}},
  	{OfTool: &anthropic.BetaToolParam{
  		Name:        "run_bash",
  		Description: anthropic.String("Run a bash command"),
  		InputSchema: anthropic.BetaToolInputSchemaParam{
  			Properties: map[string]any{
  				"command": map[string]any{"type": "string"},
  			},
  		},
  	}},
  }
  ```

  ```java Java
  import com.anthropic.core.JsonValue;
  import com.anthropic.models.beta.messages.BetaAdvisorTool20260301;
  import com.anthropic.models.beta.messages.BetaTool;
  import com.anthropic.models.beta.messages.BetaToolUnion;
  import com.anthropic.models.beta.messages.BetaWebSearchTool20250305;
  import com.anthropic.models.messages.Model;

  List<BetaToolUnion> tools = List.of(
      BetaToolUnion.ofWebSearchTool20250305(BetaWebSearchTool20250305.builder()
          .maxUses(5L)
          .build()),
      BetaToolUnion.ofAdvisorTool20260301(BetaAdvisorTool20260301.builder()
          .model(Model.CLAUDE_OPUS_5_6)
          .build()),
      BetaToolUnion.ofBetaTool(BetaTool.builder()
          .name("run_bash")
          .description("Run a bash command")
          .inputSchema(BetaTool.InputSchema.builder()
              .properties(JsonValue.from(Map.of(
                  "command", Map.of("type", "string"))))
              .build())
          .build()));
  ```

  ```php PHP
  $tools = [
      [
          'type' => 'web_search_20250305',
          'name' => 'web_search',
          'max_uses' => 5,
      ],
      [
          'type' => 'advisor_20260301',
          'name' => 'advisor',
          'model' => Model::CLAUDE_OPUS_5_6,
      ],
      [
          'name' => 'run_bash',
          'description' => 'Run a bash command',
          'input_schema' => [
              'type' => 'object',
              'properties' => ['command' => ['type' => 'string']],
          ],
      ],
  ];
  ```

  ```ruby Ruby
  tools = [
    {
      type: "web_search_20250305",
      name: "web_search",
      max_uses: 5
    },
    {
      type: "advisor_20260301",
      name: "advisor",
      model: Anthropic::Model::CLAUDE_OPUS_5_6
    },
    {
      name: "run_bash",
      description: "Run a bash command",
      input_schema: {
        type: "object",
        properties: { command: { type: "string" } }
      }
    }
  ]
  ```

  ```rust Rust
  // cargo add anthropic schemars --features anthropic/schemars
  use anthropic::types::{
      beta::messages::{BetaAdvisorTool20260301, BetaTool, BetaToolUnion, BetaWebSearchTool20250305},
      messages::Model,
  };
  use schemars::JsonSchema;

  #[derive(JsonSchema)]
  struct RunBash {
      command: Option<String>,
  }

  #[tokio::main]
  async fn main() -> anthropic::Result<()> {
      let run_bash = BetaTool::for_type::<RunBash>("run_bash").description("Run a bash command");

      let tools: Vec<BetaToolUnion> = vec![
          BetaWebSearchTool20250305::new().max_uses(5).into(),
          BetaAdvisorTool20260301::new(Model::ClaudeOpus5_6).into(),
          run_bash.into(),
      ];
      Ok(())
  }
  ```
</CodeGroup>

The executor can search the web, call the advisor, and use your custom tools in the same turn. The advisor’s plan can inform which tools the executor reaches for next.

| Feature | Interaction |
| ----- | ----- |
| [Batch processing](https://platform.claude.com/docs/en/build-with-claude/batch-processing) | Supported. `usage.iterations` is reported per item. |
| [Token counting](https://platform.claude.com/docs/en/build-with-claude/token-counting) | Returns the executor’s first-iteration input tokens only. For a rough advisor estimate, call `client.beta.messages.count_tokens()` (typescript: `client.beta.messages.countTokens()`; go, csharp: `client.Beta.Messages.CountTokens()`; java: `client.beta().messages().countTokens()`; php: `$client->beta->messages->countTokens()`; cli: `ant beta:messages count-tokens`; curl: `POST /v1/messages/count_tokens`; rust: `client.beta().messages().count_tokens()`) with `model` set to the advisor model and the same messages. |
| [Context editing](https://platform.claude.com/docs/en/build-with-claude/context-editing) | `clear_tool_uses` is not fully compatible with advisor tool blocks. With `clear_thinking`, see the earlier caching warning. |
| `pause_turn` | A dangling advisor call ends the response with `stop_reason: "pause_turn"` and a `server_tool_use` block with no result when no client `tool_use` block is awaiting your result in the same turn. The advisor runs on resumption. If the executor also called one of your tools in that turn, the response ends with `stop_reason: "tool_use"` instead, and the pending advisor call runs at the start of your next request, after you send the `tool_result` blocks. See [Resuming a paused turn](https://platform.claude.com/docs/en/agents-and-tools/tool-use/advisor-tool#resuming-a-paused-turn), [Mixing server tools and client tools in one turn](https://platform.claude.com/docs/en/agents-and-tools/tool-use/server-tools#mixing-server-tools-and-client-tools-in-one-turn), and [The server-side loop and pause\_turn](https://platform.claude.com/docs/en/agents-and-tools/tool-use/server-tools#the-server-side-loop-and-pause-turn). |

## Best practices

### Prompting for coding and agent tasks

The advisor tool ships with a built-in description that nudges the executor to call it near the start of complex tasks and when it hits difficulty. For research tasks, no additional prompting is typically needed.

On coding and agent tasks, the advisor produces higher intelligence at similar cost when it reduces total tool calls and conversation length. Two timings drive this improvement:

1. An early first advisor call, after a few exploratory reads are in the transcript.
2. For difficult tasks, a final advisor call after file writes and test outputs are in the transcript.

If your agent exposes other planner-like tools (for example, a todo list tool), prompt the model to call the advisor before those tools so the advisor’s plan funnels into them. The [suggested system prompt](https://platform.claude.com/docs/en/agents-and-tools/tool-use/advisor-tool#suggested-system-prompt-for-coding-tasks) reinforces the early-call pattern. Add your own funnel-in sentence pointing at whichever planner tools your agent exposes.

#### Suggested system prompt for coding tasks

Without system-prompt steering, the executor tends to under-call the advisor in some domains, particularly coding tasks. For coding tasks where you want consistent advisor timing and around two to three calls for each task, prepend the following blocks to your executor system prompt before any other sentences that mention the advisor.

Timing guidance:

```text wrap
You have access to an `advisor` tool backed by a stronger reviewer model. It takes NO parameters — when you call advisor(), your entire conversation history is automatically forwarded. They see the task, every tool call you've made, every result you've seen.

Call advisor BEFORE substantive work — before writing, before committing to an interpretation, before building on an assumption. If the task requires orientation first (finding files, fetching a source, seeing what's there), do that, then call advisor. Orientation is not substantive work. Writing, editing, and declaring an answer are.

Also call advisor:
- When you believe the task is complete. BEFORE this call, make your deliverable durable: write the file, save the result, commit the change. The advisor call takes time; if the session ends during it, a durable result persists and an unwritten one doesn't.
- When stuck — errors recurring, approach not converging, results that don't fit.
- When considering a change of approach.

On tasks longer than a few steps, call advisor at least once before committing to an approach and once before declaring done. On short reactive tasks where the next action is dictated by tool output you just read, you don't need to keep calling — the advisor adds most of its value on the first call, before the approach crystallizes.
```

How the executor should treat the advice (place directly after the timing block):

```text wrap
Give the advice serious weight. If you follow a step and it fails empirically, or you have primary-source evidence that contradicts a specific claim (the file says X, the paper states Y), adapt. A passing self-test is not evidence the advice is wrong — it's evidence your test doesn't check what the advice is checking.

If you've already retrieved data pointing one way and the advisor points another: don't silently switch. Surface the conflict in one more advisor call — "I found X, you suggest Y, which constraint breaks the tie?" The advisor saw your evidence but may have underweighted it; a reconcile call is cheaper than committing to the wrong branch.
```

#### Alternative system prompt for Haiku on coding workloads

Claude Haiku 4.5 applies the default advisor guidance conservatively. That keeps its call rate appropriately low on research and lookup workloads but gives up quality on coding workloads, where an early advisor consult is reliably worth its cost. On an internal coding benchmark, a close variant of the following block (the read-only carve-out in the Hard rule was added after measurement) raised Haiku pass rates by roughly 7.5 percentage points over the built-in default.

Use this block in place of the earlier timing and advice blocks when your Haiku executor runs predominantly coding or write-task workloads:

```text wrap
Consult a stronger reviewer who sees your full conversation transcript.

No parameters. When you call advisor(), your entire history (task, every tool call and result) is automatically forwarded. The advisor sees exactly what you've done.

Call advisor BEFORE substantive work -- before writing, before committing to an interpretation, before building on an assumption. If the task requires orientation first (finding files, fetching a source, seeing what's there), do that, then call advisor. Orientation is not substantive work. Writing, editing, and declaring an answer are.

Also call advisor:
- When you believe the task is complete. BEFORE this call, make your deliverable durable: write the file, save the result, commit the change. The advisor call takes time; if the session ends during it, a durable result persists and an unwritten one doesn't.
- When stuck -- errors recurring, approach not converging, results that don't fit.
- When considering a change of approach.

On tasks longer than a few steps, call advisor at least once before committing to an approach and once before declaring done. On short reactive tasks where the next action is dictated by tool output you just read, you don't need to keep calling -- the advisor adds most of its value on the first call, before the approach crystallizes.

Give the advice serious weight. If you follow a step and it fails empirically, or you have primary-source evidence that contradicts a specific claim (the file says X, the paper states Y), adapt. A passing self-test is not evidence the advice is wrong -- it's evidence your test doesn't check what the advice is checking.

If you've already retrieved data pointing one way and the advisor points another: don't silently switch. Surface the conflict in one more advisor call -- "I found X, you suggest Y, which constraint breaks the tie?" The advisor saw your evidence but may have underweighted it; a reconcile call is cheaper than committing to the wrong branch.

Call advisor for design, architecture, and risk questions where you won't touch a file. If your response would be analysis or a recommendation with no other tool calls, call advisor first -- that judgment call is exactly where a second opinion is highest-value.

Hard rule: your first write_file, edit_file, or state-changing bash call on a task must be preceded by an advisor call in the same or an earlier turn. Read-only orientation commands (ls, cat, grep, find) are not state-changing. This is a checkpoint, not a difficulty judgment. It applies to one-line edits too.
```

**Caveat:** On an internal browse-comprehension benchmark (n = 1,266), a close variant of this block cost roughly 4 percentage points of accuracy relative to the built-in default. If your workload mixes coding with substantial lookup or retrieval, stay with the [suggested blocks](https://platform.claude.com/docs/en/agents-and-tools/tool-use/advisor-tool#suggested-system-prompt-for-coding-tasks), or gate the swap on a workload-type signal you already compute.

#### Increasing advisor calls on Opus executors

Opus executors typically call the advisor at an appropriate rate without additional prompting. If your Opus executor is under-calling on your workload, add the following checkpoint to your system prompt:

```text wrap
Call advisor for design, architecture, and risk questions where you won't touch a file. If your response would be analysis or a recommendation with no other tool calls, call advisor first. That judgment call is exactly where a second opinion is highest-value. (This does not apply to simple factual lookups or arithmetic; those you answer directly.)

Hard rule: your first write_file, edit_file, or state-changing bash call on a task must be preceded by an advisor call in the same or an earlier turn. Read-only orientation commands (ls, cat, grep, find) are not state-changing. This is a checkpoint, not a difficulty judgment. It applies to one-line edits too.
```

**Caveat:** In Anthropic’s testing, a close variant of this block (the read-only carve-out in the Hard rule was added after measurement) raised pass rates on under-calling tasks by roughly 7 to 10 percentage points but caused Opus to over-call on tasks whose first action needs no planning. The net effect was roughly flat on a mixed workload. Only add it if you have observed Opus skipping the advisor on tasks where a consult would have helped. Do not add it as a default.

#### Trimming advisor output length

Advisor output is the advisor’s largest cost driver, and the top-level `max_tokens` does not bound it. The advisor receives both your system prompt and your user messages as quoted context about the executor’s task, so instructions that address the advisor directly are followed much more reliably than third-person descriptions. The most effective placement Anthropic tested is a line in the user message:

```text wrap
(Advisor: please keep your guidance under 80 words. I need a focused starting point, not a comprehensive plan.)
```

Your agent framework can prefix this line once and keep it there. The limit is a soft constraint. The advisor can exceed it, so ask for roughly 80 percent of your true ceiling.

<Note>
  In Anthropic’s testing this line also increased how often the executor consults the advisor, but the net effect was still lower total cost (more consults, each shorter).
</Note>

Pair this approach with the timing guidance in [Suggested system prompt for coding tasks](https://platform.claude.com/docs/en/agents-and-tools/tool-use/advisor-tool#suggested-system-prompt-for-coding-tasks) (or the [alternative Haiku block](https://platform.claude.com/docs/en/agents-and-tools/tool-use/advisor-tool#alternative-system-prompt-for-haiku-on-coding-workloads) if you swapped it in) for the strongest cost-versus-quality tradeoff. For a hard ceiling rather than a soft request, see [Capping advisor output](https://platform.claude.com/docs/en/agents-and-tools/tool-use/advisor-tool#capping-advisor-output).

### Capping advisor output

Set `max_tokens` on the tool definition to cap the advisor’s total output (thinking plus text) for each call:

<CodeGroup exclude="shell">
  ```python Python
  tools = [
      {
          "type": "advisor_20260301",
          "name": "advisor",
          "model": "claude-opus-5-6",
          "max_tokens": 2048,
      }
  ]
  ```

  ```typescript TypeScript
  const tools: Anthropic.Beta.Messages.BetaToolUnion[] = [
    {
      type: "advisor_20260301",
      name: "advisor",
      model: "claude-opus-5-6",
      max_tokens: 2048
    }
  ];
  ```

  ```csharp C#
  using Anthropic.Models.Beta.Messages;
  using Messages = Anthropic.Models.Messages;

  var tools = new BetaToolUnion[]
  {
      new BetaAdvisorTool20260301
      {
          Model = Messages::Model.ClaudeOpus5_6,
          MaxTokens = 2048
      }
  };
  ```

  ```go Go
  tools := []anthropic.BetaToolUnionParam{
  	{OfAdvisorTool20260301: &anthropic.BetaAdvisorTool20260301Param{
  		Model:     anthropic.ModelClaudeOpus5_6,
  		MaxTokens: anthropic.Int(2048),
  	}},
  }
  ```

  ```java Java
  import com.anthropic.models.beta.messages.BetaAdvisorTool20260301;
  import com.anthropic.models.beta.messages.BetaToolUnion;
  import com.anthropic.models.messages.Model;

  List<BetaToolUnion> tools = List.of(
      BetaToolUnion.ofAdvisorTool20260301(BetaAdvisorTool20260301.builder()
          .model(Model.CLAUDE_OPUS_5_6)
          .maxTokens(2048L)
          .build()));
  ```

  ```php PHP
  $tools = [
      [
          'type' => 'advisor_20260301',
          'name' => 'advisor',
          'model' => Model::CLAUDE_OPUS_5_6,
          'max_tokens' => 2048,
      ],
  ];
  ```

  ```ruby Ruby
  tools = [
    {
      type: "advisor_20260301",
      name: "advisor",
      model: Anthropic::Model::CLAUDE_OPUS_5_6,
      max_tokens: 2048
    }
  ]
  ```

  ```rust Rust
  use anthropic::types::{beta::messages::BetaAdvisorTool20260301, messages::Model};

  #[tokio::main]
  async fn main() -> anthropic::Result<()> {
      let tools = [BetaAdvisorTool20260301::new(Model::ClaudeOpus5_6).max_tokens(2048)];
      Ok(())
  }
  ```
</CodeGroup>

The minimum value is 1024. Setting `max_tokens` above the advisor model’s own output cap returns a 400 error. The cap applies to each advisor call independently and is not shared across calls in the same request.

This is not a hard truncation alone. The server also passes the advisor its remaining-token budget, so the advisor shapes its response to fit.

**Recommended starting point:** `max_tokens: 2048`. In Anthropic’s testing on a hard reasoning benchmark (n = 40 for each configuration), this reduced mean advisor output by roughly 7x compared with leaving the cap unset, with near-zero truncation and no detectable quality degradation. The minimum value of 1024 reduced output roughly 10x but truncated around 10 percent of calls. Accuracy differences across all configurations were within noise at this sample size. Validate on your own workload.

| `max_tokens` | Mean advisor output tokens | Calls truncated |
| ----- | ----- | ----- |
| unset | \~4,200 to 5,900 | n/a |
| 2048 | \~630 to 840 | \~0% |
| 1024 | \~370 to 480 | \~10% |

Hard reasoning tasks elicit substantially longer advisor output than the [typical 1,400 to 1,800 tokens](https://platform.claude.com/docs/en/agents-and-tools/tool-use/advisor-tool#usage-and-billing) quoted earlier for lighter workloads. Use this table to size the savings ratio, not as a universal baseline for advisor output.

When the advisor does hit the cap, the result block carries `stop_reason: "max_tokens"` on both [result variants](https://platform.claude.com/docs/en/agents-and-tools/tool-use/advisor-tool#result-variants), whichever advisor model you use. Use `stop_reason` to detect truncated advice and decide whether to raise the cap or let the executor proceed with partial guidance. The API also appends `[Advisor output truncated at max_tokens=2048.]` (naming your cap) to the advice text, so the executor receives the truncation notice in its own context; with a plaintext `advisor_result` advisor that marker is visible to your client as well. Both signals appear only when you set `max_tokens` on the tool definition.

```json
{
  "type": "advisor_tool_result",
  "tool_use_id": "srvtoolu_abc123",
  "content": {
    "type": "advisor_redacted_result",
    "encrypted_content": "EqQBCkYIBRgCIiQ3YTAwMjY1Mi1mZjM5LTQ1NGUtODgxNC1kNjNjNTk1ZWI3Y...",
    "stop_reason": "max_tokens"
  }
}
```

Check `output_tokens` on the corresponding `advisor_message` entry in `usage.iterations` to see how close each call came to its cap.

Compared with the [prompt-based approach](https://platform.claude.com/docs/en/agents-and-tools/tool-use/advisor-tool#trimming-advisor-output-length), `max_tokens` is a hard ceiling rather than a soft request. Use `max_tokens` when you need a guaranteed bound for cost or latency. Use the prompt-based approach (or both together) when you want to bias toward brevity without risking a mid-thought cut.

### Pairing with effort settings

Lower [effort](https://platform.claude.com/docs/en/build-with-claude/effort) can make the executor [call the advisor less often](https://platform.claude.com/docs/en/about-claude/models/optimizing-for-cost-and-intelligence#advisor-strategy-escalate-hard-decisions). Compare effort levels on your own models and workload, with and without the advisor.

### Cost control

* For conversation-level budgets, count advisor calls client-side. When you reach your cap, remove the advisor tool from `tools`. You do not need to strip `advisor_tool_result` blocks from your message history. If you send earlier thinking blocks back, removing the tool can return a 400 error. To avoid it, set `prefix_mismatch_behavior` to `"drop_block"`, as [Multi-turn conversations](https://platform.claude.com/docs/en/agents-and-tools/tool-use/advisor-tool#multi-turn-conversations) explains.
* Enable `caching` only for conversations where you expect three or more advisor calls.

## Model compatibility

The executor model (the top-level `model` field) and the advisor model (the `model` field inside the tool definition) must form a valid pair. Otherwise, the API returns a `400 invalid_request_error` that names the pair.

In general, the advisor must be at least as capable as both the executor and Claude Sonnet 4.6. Look up your executor model to see exactly which advisors it accepts:

**[Claude Fable 5.2](https://platform.claude.com/docs/en/models/fable-5-2/overview) & [Claude Mythos 5.2](https://platform.claude.com/docs/en/models/mythos-5-2/overview)** — *For demanding reasoning and long-horizon agentic work*

**Supported advisor models**

* [Claude Mythos 5.2](https://platform.claude.com/docs/en/models/mythos-5-2/overview) (claude-mythos-5-2)
* [Claude Fable 5.2](https://platform.claude.com/docs/en/models/fable-5-2/overview) (claude-fable-5-2)

**[Claude Opus 5.6](https://platform.claude.com/docs/en/models/opus-5-6/overview)** — *For long-running agentic coding and knowledge work*

**Supported advisor models**

* [Claude Mythos 5.2](https://platform.claude.com/docs/en/models/mythos-5-2/overview) (claude-mythos-5-2)
* [Claude Fable 5.2](https://platform.claude.com/docs/en/models/fable-5-2/overview) (claude-fable-5-2)
* [Claude Mythos 5.1](https://platform.claude.com/docs/en/models/mythos-5-1/overview) (claude-mythos-5-1)
* [Claude Fable 5.1](https://platform.claude.com/docs/en/models/fable-5-1/overview) (claude-fable-5-1)
* [Claude Mythos 5](https://platform.claude.com/docs/en/models/mythos-5/overview) (claude-mythos-5)
* [Claude Fable 5](https://platform.claude.com/docs/en/models/fable-5/overview) (claude-fable-5)
* [Claude Opus 5.6](https://platform.claude.com/docs/en/models/opus-5-6/overview) (claude-opus-5-6)
* [Claude Opus 5.5](https://platform.claude.com/docs/en/models/opus-5-5/overview) (claude-opus-5-5)
* [Claude Opus 5](https://platform.claude.com/docs/en/models/opus-5/overview) (claude-opus-5)

**[Claude Sonnet 5.6](https://platform.claude.com/docs/en/models/sonnet-5-6/overview)** — *The best combination of speed and intelligence*

**Supported advisor models**

* [Claude Mythos 5.2](https://platform.claude.com/docs/en/models/mythos-5-2/overview) (claude-mythos-5-2)
* [Claude Fable 5.2](https://platform.claude.com/docs/en/models/fable-5-2/overview) (claude-fable-5-2)
* [Claude Mythos 5.1](https://platform.claude.com/docs/en/models/mythos-5-1/overview) (claude-mythos-5-1)
* [Claude Fable 5.1](https://platform.claude.com/docs/en/models/fable-5-1/overview) (claude-fable-5-1)
* [Claude Mythos 5](https://platform.claude.com/docs/en/models/mythos-5/overview) (claude-mythos-5)
* [Claude Fable 5](https://platform.claude.com/docs/en/models/fable-5/overview) (claude-fable-5)
* [Claude Opus 5.6](https://platform.claude.com/docs/en/models/opus-5-6/overview) (claude-opus-5-6)
* [Claude Opus 5.5](https://platform.claude.com/docs/en/models/opus-5-5/overview) (claude-opus-5-5)
* [Claude Opus 5](https://platform.claude.com/docs/en/models/opus-5/overview) (claude-opus-5)
* [Claude Sonnet 5.6](https://platform.claude.com/docs/en/models/sonnet-5-6/overview) (claude-sonnet-5-6)

**[Claude Haiku 5.5](https://platform.claude.com/docs/en/models/haiku-5-5/overview)** — *For high-volume, latency-sensitive tasks such as classification, extraction, and routing*

**Supported advisor models**

* [Claude Mythos 5.2](https://platform.claude.com/docs/en/models/mythos-5-2/overview) (claude-mythos-5-2)
* [Claude Fable 5.2](https://platform.claude.com/docs/en/models/fable-5-2/overview) (claude-fable-5-2)
* [Claude Mythos 5.1](https://platform.claude.com/docs/en/models/mythos-5-1/overview) (claude-mythos-5-1)
* [Claude Fable 5.1](https://platform.claude.com/docs/en/models/fable-5-1/overview) (claude-fable-5-1)
* [Claude Mythos 5](https://platform.claude.com/docs/en/models/mythos-5/overview) (claude-mythos-5)
* [Claude Fable 5](https://platform.claude.com/docs/en/models/fable-5/overview) (claude-fable-5)
* [Claude Opus 5.6](https://platform.claude.com/docs/en/models/opus-5-6/overview) (claude-opus-5-6)
* [Claude Opus 5.5](https://platform.claude.com/docs/en/models/opus-5-5/overview) (claude-opus-5-5)
* [Claude Opus 5](https://platform.claude.com/docs/en/models/opus-5/overview) (claude-opus-5)
* [Claude Opus 4.8](https://platform.claude.com/docs/en/models/opus-4-8/overview) (claude-opus-4-8)
* [Claude Opus 4.7](https://platform.claude.com/docs/en/models/opus-4-7/overview) (claude-opus-4-7)
* [Claude Sonnet 5.6](https://platform.claude.com/docs/en/models/sonnet-5-6/overview) (claude-sonnet-5-6)
* [Claude Sonnet 5.5](https://platform.claude.com/docs/en/models/sonnet-5-5/overview) (claude-sonnet-5-5)
* [Claude Sonnet 5](https://platform.claude.com/docs/en/models/sonnet-5/overview) (claude-sonnet-5)
* [Claude Haiku 5.5](https://platform.claude.com/docs/en/models/haiku-5-5/overview) (claude-haiku-5-5)

**[Claude Fable 5.1](https://platform.claude.com/docs/en/models/fable-5-1/overview) & [Claude Mythos 5.1](https://platform.claude.com/docs/en/models/mythos-5-1/overview)**

**Supported advisor models**

* [Claude Mythos 5.2](https://platform.claude.com/docs/en/models/mythos-5-2/overview) (claude-mythos-5-2)
* [Claude Fable 5.2](https://platform.claude.com/docs/en/models/fable-5-2/overview) (claude-fable-5-2)
* [Claude Mythos 5.1](https://platform.claude.com/docs/en/models/mythos-5-1/overview) (claude-mythos-5-1)
* [Claude Fable 5.1](https://platform.claude.com/docs/en/models/fable-5-1/overview) (claude-fable-5-1)

**[Claude Fable 5](https://platform.claude.com/docs/en/models/fable-5/overview) & [Claude Mythos 5](https://platform.claude.com/docs/en/models/mythos-5/overview)**

**Supported advisor models**

* [Claude Mythos 5.2](https://platform.claude.com/docs/en/models/mythos-5-2/overview) (claude-mythos-5-2)
* [Claude Fable 5.2](https://platform.claude.com/docs/en/models/fable-5-2/overview) (claude-fable-5-2)
* [Claude Mythos 5.1](https://platform.claude.com/docs/en/models/mythos-5-1/overview) (claude-mythos-5-1)
* [Claude Fable 5.1](https://platform.claude.com/docs/en/models/fable-5-1/overview) (claude-fable-5-1)
* [Claude Mythos 5](https://platform.claude.com/docs/en/models/mythos-5/overview) (claude-mythos-5)
* [Claude Fable 5](https://platform.claude.com/docs/en/models/fable-5/overview) (claude-fable-5)
* [Claude Opus 5.6](https://platform.claude.com/docs/en/models/opus-5-6/overview) (claude-opus-5-6)
* [Claude Opus 5.5](https://platform.claude.com/docs/en/models/opus-5-5/overview) (claude-opus-5-5)
* [Claude Opus 5](https://platform.claude.com/docs/en/models/opus-5/overview) (claude-opus-5)

**[Claude Opus 5.5](https://platform.claude.com/docs/en/models/opus-5-5/overview)**

**Supported advisor models**

* [Claude Mythos 5.2](https://platform.claude.com/docs/en/models/mythos-5-2/overview) (claude-mythos-5-2)
* [Claude Fable 5.2](https://platform.claude.com/docs/en/models/fable-5-2/overview) (claude-fable-5-2)
* [Claude Mythos 5.1](https://platform.claude.com/docs/en/models/mythos-5-1/overview) (claude-mythos-5-1)
* [Claude Fable 5.1](https://platform.claude.com/docs/en/models/fable-5-1/overview) (claude-fable-5-1)
* [Claude Mythos 5](https://platform.claude.com/docs/en/models/mythos-5/overview) (claude-mythos-5)
* [Claude Fable 5](https://platform.claude.com/docs/en/models/fable-5/overview) (claude-fable-5)
* [Claude Opus 5.6](https://platform.claude.com/docs/en/models/opus-5-6/overview) (claude-opus-5-6)
* [Claude Opus 5.5](https://platform.claude.com/docs/en/models/opus-5-5/overview) (claude-opus-5-5)
* [Claude Opus 5](https://platform.claude.com/docs/en/models/opus-5/overview) (claude-opus-5)

**[Claude Opus 5](https://platform.claude.com/docs/en/models/opus-5/overview)**

**Supported advisor models**

* [Claude Mythos 5.2](https://platform.claude.com/docs/en/models/mythos-5-2/overview) (claude-mythos-5-2)
* [Claude Fable 5.2](https://platform.claude.com/docs/en/models/fable-5-2/overview) (claude-fable-5-2)
* [Claude Mythos 5.1](https://platform.claude.com/docs/en/models/mythos-5-1/overview) (claude-mythos-5-1)
* [Claude Fable 5.1](https://platform.claude.com/docs/en/models/fable-5-1/overview) (claude-fable-5-1)
* [Claude Mythos 5](https://platform.claude.com/docs/en/models/mythos-5/overview) (claude-mythos-5)
* [Claude Fable 5](https://platform.claude.com/docs/en/models/fable-5/overview) (claude-fable-5)
* [Claude Opus 5.6](https://platform.claude.com/docs/en/models/opus-5-6/overview) (claude-opus-5-6)
* [Claude Opus 5.5](https://platform.claude.com/docs/en/models/opus-5-5/overview) (claude-opus-5-5)
* [Claude Opus 5](https://platform.claude.com/docs/en/models/opus-5/overview) (claude-opus-5)

**[Claude Opus 4.8](https://platform.claude.com/docs/en/models/opus-4-8/overview)**

**Supported advisor models**

* [Claude Mythos 5.2](https://platform.claude.com/docs/en/models/mythos-5-2/overview) (claude-mythos-5-2)
* [Claude Fable 5.2](https://platform.claude.com/docs/en/models/fable-5-2/overview) (claude-fable-5-2)
* [Claude Mythos 5.1](https://platform.claude.com/docs/en/models/mythos-5-1/overview) (claude-mythos-5-1)
* [Claude Fable 5.1](https://platform.claude.com/docs/en/models/fable-5-1/overview) (claude-fable-5-1)
* [Claude Mythos 5](https://platform.claude.com/docs/en/models/mythos-5/overview) (claude-mythos-5)
* [Claude Fable 5](https://platform.claude.com/docs/en/models/fable-5/overview) (claude-fable-5)
* [Claude Opus 5.6](https://platform.claude.com/docs/en/models/opus-5-6/overview) (claude-opus-5-6)
* [Claude Opus 5.5](https://platform.claude.com/docs/en/models/opus-5-5/overview) (claude-opus-5-5)
* [Claude Opus 5](https://platform.claude.com/docs/en/models/opus-5/overview) (claude-opus-5)
* [Claude Opus 4.8](https://platform.claude.com/docs/en/models/opus-4-8/overview) (claude-opus-4-8)
* [Claude Opus 4.7](https://platform.claude.com/docs/en/models/opus-4-7/overview) (claude-opus-4-7)
* [Claude Sonnet 5.6](https://platform.claude.com/docs/en/models/sonnet-5-6/overview) (claude-sonnet-5-6)
* [Claude Sonnet 5.5](https://platform.claude.com/docs/en/models/sonnet-5-5/overview) (claude-sonnet-5-5)

**[Claude Opus 4.7](https://platform.claude.com/docs/en/models/opus-4-7/overview)**

**Supported advisor models**

* [Claude Mythos 5.2](https://platform.claude.com/docs/en/models/mythos-5-2/overview) (claude-mythos-5-2)
* [Claude Fable 5.2](https://platform.claude.com/docs/en/models/fable-5-2/overview) (claude-fable-5-2)
* [Claude Mythos 5.1](https://platform.claude.com/docs/en/models/mythos-5-1/overview) (claude-mythos-5-1)
* [Claude Fable 5.1](https://platform.claude.com/docs/en/models/fable-5-1/overview) (claude-fable-5-1)
* [Claude Mythos 5](https://platform.claude.com/docs/en/models/mythos-5/overview) (claude-mythos-5)
* [Claude Fable 5](https://platform.claude.com/docs/en/models/fable-5/overview) (claude-fable-5)
* [Claude Opus 5.6](https://platform.claude.com/docs/en/models/opus-5-6/overview) (claude-opus-5-6)
* [Claude Opus 5.5](https://platform.claude.com/docs/en/models/opus-5-5/overview) (claude-opus-5-5)
* [Claude Opus 5](https://platform.claude.com/docs/en/models/opus-5/overview) (claude-opus-5)
* [Claude Opus 4.8](https://platform.claude.com/docs/en/models/opus-4-8/overview) (claude-opus-4-8)
* [Claude Opus 4.7](https://platform.claude.com/docs/en/models/opus-4-7/overview) (claude-opus-4-7)
* [Claude Sonnet 5.6](https://platform.claude.com/docs/en/models/sonnet-5-6/overview) (claude-sonnet-5-6)
* [Claude Sonnet 5.5](https://platform.claude.com/docs/en/models/sonnet-5-5/overview) (claude-sonnet-5-5)

**[Claude Opus 4.6](https://platform.claude.com/docs/en/models/opus-4-6/overview)**

**Supported advisor models**

* [Claude Mythos 5.2](https://platform.claude.com/docs/en/models/mythos-5-2/overview) (claude-mythos-5-2)
* [Claude Fable 5.2](https://platform.claude.com/docs/en/models/fable-5-2/overview) (claude-fable-5-2)
* [Claude Mythos 5.1](https://platform.claude.com/docs/en/models/mythos-5-1/overview) (claude-mythos-5-1)
* [Claude Fable 5.1](https://platform.claude.com/docs/en/models/fable-5-1/overview) (claude-fable-5-1)
* [Claude Mythos 5](https://platform.claude.com/docs/en/models/mythos-5/overview) (claude-mythos-5)
* [Claude Fable 5](https://platform.claude.com/docs/en/models/fable-5/overview) (claude-fable-5)
* [Claude Opus 5.6](https://platform.claude.com/docs/en/models/opus-5-6/overview) (claude-opus-5-6)
* [Claude Opus 5.5](https://platform.claude.com/docs/en/models/opus-5-5/overview) (claude-opus-5-5)
* [Claude Opus 5](https://platform.claude.com/docs/en/models/opus-5/overview) (claude-opus-5)
* [Claude Opus 4.8](https://platform.claude.com/docs/en/models/opus-4-8/overview) (claude-opus-4-8)
* [Claude Opus 4.7](https://platform.claude.com/docs/en/models/opus-4-7/overview) (claude-opus-4-7)
* [Claude Opus 4.6](https://platform.claude.com/docs/en/models/opus-4-6/overview) (claude-opus-4-6)
* [Claude Sonnet 5.6](https://platform.claude.com/docs/en/models/sonnet-5-6/overview) (claude-sonnet-5-6)
* [Claude Sonnet 5.5](https://platform.claude.com/docs/en/models/sonnet-5-5/overview) (claude-sonnet-5-5)
* [Claude Sonnet 5](https://platform.claude.com/docs/en/models/sonnet-5/overview) (claude-sonnet-5)
* [Claude Haiku 5.5](https://platform.claude.com/docs/en/models/haiku-5-5/overview) (claude-haiku-5-5)

**[Claude Sonnet 5.5](https://platform.claude.com/docs/en/models/sonnet-5-5/overview)**

**Supported advisor models**

* [Claude Mythos 5.2](https://platform.claude.com/docs/en/models/mythos-5-2/overview) (claude-mythos-5-2)
* [Claude Fable 5.2](https://platform.claude.com/docs/en/models/fable-5-2/overview) (claude-fable-5-2)
* [Claude Mythos 5.1](https://platform.claude.com/docs/en/models/mythos-5-1/overview) (claude-mythos-5-1)
* [Claude Fable 5.1](https://platform.claude.com/docs/en/models/fable-5-1/overview) (claude-fable-5-1)
* [Claude Mythos 5](https://platform.claude.com/docs/en/models/mythos-5/overview) (claude-mythos-5)
* [Claude Fable 5](https://platform.claude.com/docs/en/models/fable-5/overview) (claude-fable-5)
* [Claude Opus 5.6](https://platform.claude.com/docs/en/models/opus-5-6/overview) (claude-opus-5-6)
* [Claude Opus 5.5](https://platform.claude.com/docs/en/models/opus-5-5/overview) (claude-opus-5-5)
* [Claude Opus 5](https://platform.claude.com/docs/en/models/opus-5/overview) (claude-opus-5)
* [Claude Sonnet 5.6](https://platform.claude.com/docs/en/models/sonnet-5-6/overview) (claude-sonnet-5-6)
* [Claude Sonnet 5.5](https://platform.claude.com/docs/en/models/sonnet-5-5/overview) (claude-sonnet-5-5)

**[Claude Sonnet 5](https://platform.claude.com/docs/en/models/sonnet-5/overview)**

**Supported advisor models**

* [Claude Mythos 5.2](https://platform.claude.com/docs/en/models/mythos-5-2/overview) (claude-mythos-5-2)
* [Claude Fable 5.2](https://platform.claude.com/docs/en/models/fable-5-2/overview) (claude-fable-5-2)
* [Claude Mythos 5.1](https://platform.claude.com/docs/en/models/mythos-5-1/overview) (claude-mythos-5-1)
* [Claude Fable 5.1](https://platform.claude.com/docs/en/models/fable-5-1/overview) (claude-fable-5-1)
* [Claude Mythos 5](https://platform.claude.com/docs/en/models/mythos-5/overview) (claude-mythos-5)
* [Claude Fable 5](https://platform.claude.com/docs/en/models/fable-5/overview) (claude-fable-5)
* [Claude Opus 5.6](https://platform.claude.com/docs/en/models/opus-5-6/overview) (claude-opus-5-6)
* [Claude Opus 5.5](https://platform.claude.com/docs/en/models/opus-5-5/overview) (claude-opus-5-5)
* [Claude Opus 5](https://platform.claude.com/docs/en/models/opus-5/overview) (claude-opus-5)
* [Claude Opus 4.8](https://platform.claude.com/docs/en/models/opus-4-8/overview) (claude-opus-4-8)
* [Claude Opus 4.7](https://platform.claude.com/docs/en/models/opus-4-7/overview) (claude-opus-4-7)
* [Claude Sonnet 5.6](https://platform.claude.com/docs/en/models/sonnet-5-6/overview) (claude-sonnet-5-6)
* [Claude Sonnet 5.5](https://platform.claude.com/docs/en/models/sonnet-5-5/overview) (claude-sonnet-5-5)
* [Claude Sonnet 5](https://platform.claude.com/docs/en/models/sonnet-5/overview) (claude-sonnet-5)
* [Claude Haiku 5.5](https://platform.claude.com/docs/en/models/haiku-5-5/overview) (claude-haiku-5-5)

**[Claude Sonnet 4.6](https://platform.claude.com/docs/en/models/sonnet-4-6/overview)**

**Supported advisor models**

* [Claude Mythos 5.2](https://platform.claude.com/docs/en/models/mythos-5-2/overview) (claude-mythos-5-2)
* [Claude Fable 5.2](https://platform.claude.com/docs/en/models/fable-5-2/overview) (claude-fable-5-2)
* [Claude Mythos 5.1](https://platform.claude.com/docs/en/models/mythos-5-1/overview) (claude-mythos-5-1)
* [Claude Fable 5.1](https://platform.claude.com/docs/en/models/fable-5-1/overview) (claude-fable-5-1)
* [Claude Mythos 5](https://platform.claude.com/docs/en/models/mythos-5/overview) (claude-mythos-5)
* [Claude Fable 5](https://platform.claude.com/docs/en/models/fable-5/overview) (claude-fable-5)
* [Claude Opus 5.6](https://platform.claude.com/docs/en/models/opus-5-6/overview) (claude-opus-5-6)
* [Claude Opus 5.5](https://platform.claude.com/docs/en/models/opus-5-5/overview) (claude-opus-5-5)
* [Claude Opus 5](https://platform.claude.com/docs/en/models/opus-5/overview) (claude-opus-5)
* [Claude Opus 4.8](https://platform.claude.com/docs/en/models/opus-4-8/overview) (claude-opus-4-8)
* [Claude Opus 4.7](https://platform.claude.com/docs/en/models/opus-4-7/overview) (claude-opus-4-7)
* [Claude Opus 4.6](https://platform.claude.com/docs/en/models/opus-4-6/overview) (claude-opus-4-6)
* [Claude Sonnet 5.6](https://platform.claude.com/docs/en/models/sonnet-5-6/overview) (claude-sonnet-5-6)
* [Claude Sonnet 5.5](https://platform.claude.com/docs/en/models/sonnet-5-5/overview) (claude-sonnet-5-5)
* [Claude Sonnet 5](https://platform.claude.com/docs/en/models/sonnet-5/overview) (claude-sonnet-5)
* [Claude Sonnet 4.6](https://platform.claude.com/docs/en/models/sonnet-4-6/overview) (claude-sonnet-4-6)
* [Claude Haiku 5.5](https://platform.claude.com/docs/en/models/haiku-5-5/overview) (claude-haiku-5-5)

**[Claude Haiku 4.5](https://platform.claude.com/docs/en/models/haiku-4-5/overview)**

**Supported advisor models**

* [Claude Mythos 5.2](https://platform.claude.com/docs/en/models/mythos-5-2/overview) (claude-mythos-5-2)
* [Claude Fable 5.2](https://platform.claude.com/docs/en/models/fable-5-2/overview) (claude-fable-5-2)
* [Claude Mythos 5.1](https://platform.claude.com/docs/en/models/mythos-5-1/overview) (claude-mythos-5-1)
* [Claude Fable 5.1](https://platform.claude.com/docs/en/models/fable-5-1/overview) (claude-fable-5-1)
* [Claude Mythos 5](https://platform.claude.com/docs/en/models/mythos-5/overview) (claude-mythos-5)
* [Claude Fable 5](https://platform.claude.com/docs/en/models/fable-5/overview) (claude-fable-5)
* [Claude Opus 5.6](https://platform.claude.com/docs/en/models/opus-5-6/overview) (claude-opus-5-6)
* [Claude Opus 5.5](https://platform.claude.com/docs/en/models/opus-5-5/overview) (claude-opus-5-5)
* [Claude Opus 5](https://platform.claude.com/docs/en/models/opus-5/overview) (claude-opus-5)
* [Claude Opus 4.8](https://platform.claude.com/docs/en/models/opus-4-8/overview) (claude-opus-4-8)
* [Claude Opus 4.7](https://platform.claude.com/docs/en/models/opus-4-7/overview) (claude-opus-4-7)
* [Claude Opus 4.6](https://platform.claude.com/docs/en/models/opus-4-6/overview) (claude-opus-4-6)
* [Claude Sonnet 5.6](https://platform.claude.com/docs/en/models/sonnet-5-6/overview) (claude-sonnet-5-6)
* [Claude Sonnet 5.5](https://platform.claude.com/docs/en/models/sonnet-5-5/overview) (claude-sonnet-5-5)
* [Claude Sonnet 5](https://platform.claude.com/docs/en/models/sonnet-5/overview) (claude-sonnet-5)
* [Claude Sonnet 4.6](https://platform.claude.com/docs/en/models/sonnet-4-6/overview) (claude-sonnet-4-6)
* [Claude Haiku 5.5](https://platform.claude.com/docs/en/models/haiku-5-5/overview) (claude-haiku-5-5)

### Advisor data retention requirements

[Covered Models](https://platform.claude.com/docs/en/manage-claude/api-and-data-retention#model-specific-data-retention-requirements), such as Claude Opus 5.6, require 30-day data retention unless your organization qualifies to use them with zero data retention. This requirement also applies when a Covered Model is the advisor. If your organization or workspace doesn’t meet it, the request fails. For the error and your options, see [Data retention required](https://platform.claude.com/docs/en/api/errors#data-retention-required).

If you can’t meet the requirement for Claude Opus 5.6, use Claude Opus 5.5. It isn’t a Covered Model, and it can advise the same executors.

### Platform availability

The advisor tool is available in beta on the Claude API, on [Claude Platform on AWS](https://platform.claude.com/docs/en/build-with-claude/claude-platform-on-aws), and on [Claude Models on Google Cloud (Anthropic managed)](https://platform.claude.com/docs/en/build-with-claude/claude-models-on-google-cloud/anthropic-managed).

## Advisor on Claude Managed Agents

[Claude Managed Agents](https://platform.claude.com/docs/en/managed-agents/overview) sessions support an advisor as well, configured as part of the agent rather than as a tool definition: set `"advisor": {"type": "enabled", "model": ...}` in the agent’s `multiagent` block, and the session’s primary thread can consult that model mid-turn. The setting takes no `max_uses`, `max_tokens`, or `caching` options, and advice is delivered as thread events on the session’s event stream rather than as `advisor_tool_result` blocks in the response. See [Give the session an advisor](https://platform.claude.com/docs/en/managed-agents/multiagent-orchestration#give-the-session-an-advisor).

## Next steps

<CardGroup cols={2}>
  <Card title="Memory tool" icon="brain" href="https://platform.claude.com/docs/en/agents-and-tools/tool-use/memory-tool">
    Store and retrieve information across conversations with a client-side memory directory.
  </Card>

  <Card title="Server tools" icon="tool" href="https://platform.claude.com/docs/en/agents-and-tools/tool-use/server-tools">
    Work with tools that Anthropic runs: `server_tool_use` blocks, `pause_turn` continuation, and domain filtering.
  </Card>

  <Card title="Tool reference" icon="book" href="https://platform.claude.com/docs/en/agents-and-tools/tool-use/tool-reference">
    Directory of Anthropic-provided tools and reference for optional tool definition properties.
  </Card>

  <Card title="Effort" icon="gauge" href="https://platform.claude.com/docs/en/build-with-claude/effort">
    Control how many tokens Claude uses when responding with the `effort` parameter, trading off between response thoroughness and token efficiency.
  </Card>
</CardGroup>

## Availability

Advisor tool is in beta on select models and eligible for zero data retention.

### API support

* **[Messages API](https://platform.claude.com/docs/en/build-with-claude/working-with-messages)**: Add an advisor tool (type `advisor_20260301`) with the advisor model to the request’s `tools`. It takes `max_uses`, `max_tokens` and caching options.
* **[Managed Agents](https://platform.claude.com/docs/en/managed-agents/overview)**: Set `advisor` to `{"type": "enabled", "model": …}` in the agent’s `multiagent` block. There are no `max_uses`, `max_tokens` or caching options, and advice arrives as thread events on the session’s event stream.

#### Claude API

| API | Status | Models |
| ----- | ----- | ----- |
| [Messages API](https://platform.claude.com/docs/en/build-with-claude/working-with-messages) | Beta | [Claude Fable 5.2](https://platform.claude.com/docs/en/models/fable-5-2/overview), [Claude Mythos 5.2](https://platform.claude.com/docs/en/models/mythos-5-2/overview), [Claude Fable 5.1](https://platform.claude.com/docs/en/models/fable-5-1/overview), [Claude Mythos 5.1](https://platform.claude.com/docs/en/models/mythos-5-1/overview), [Claude Fable 5](https://platform.claude.com/docs/en/models/fable-5/overview), [Claude Mythos 5](https://platform.claude.com/docs/en/models/mythos-5/overview), Claude Mythos Preview, [Claude Opus 5.6](https://platform.claude.com/docs/en/models/opus-5-6/overview), [Claude Opus 5.5](https://platform.claude.com/docs/en/models/opus-5-5/overview), [Claude Opus 5](https://platform.claude.com/docs/en/models/opus-5/overview), [Claude Opus 4.8](https://platform.claude.com/docs/en/models/opus-4-8/overview), [Claude Opus 4.7](https://platform.claude.com/docs/en/models/opus-4-7/overview), [Claude Opus 4.6](https://platform.claude.com/docs/en/models/opus-4-6/overview), [Claude Sonnet 5.6](https://platform.claude.com/docs/en/models/sonnet-5-6/overview), [Claude Sonnet 5.5](https://platform.claude.com/docs/en/models/sonnet-5-5/overview), [Claude Sonnet 5](https://platform.claude.com/docs/en/models/sonnet-5/overview), [Claude Sonnet 4.6](https://platform.claude.com/docs/en/models/sonnet-4-6/overview), [Claude Haiku 5.5](https://platform.claude.com/docs/en/models/haiku-5-5/overview), [Claude Haiku 4.5](https://platform.claude.com/docs/en/models/haiku-4-5/overview) |
| [Managed Agents](https://platform.claude.com/docs/en/managed-agents/overview) | Beta | Claude Fable 5.2, Claude Mythos 5.2, Claude Fable 5.1, Claude Mythos 5.1, Claude Fable 5, Claude Mythos 5, Claude Mythos Preview, Claude Opus 5.6, Claude Opus 5.5, Claude Opus 5, Claude Opus 4.8, Claude Opus 4.7, Claude Opus 4.6, Claude Sonnet 5.6, Claude Sonnet 5.5, Claude Sonnet 5, Claude Sonnet 4.6, Claude Haiku 5.5, Claude Haiku 4.5 |

#### [Claude Platform on AWS](https://platform.claude.com/docs/en/build-with-claude/claude-platform-on-aws)

| API | Status | Models |
| ----- | ----- | ----- |
| [Messages API](https://platform.claude.com/docs/en/build-with-claude/working-with-messages) | Beta | Claude Fable 5.2, Claude Fable 5.1, Claude Fable 5, Claude Opus 5.6, Claude Opus 5.5, Claude Opus 5, Claude Opus 4.8, Claude Opus 4.7, Claude Opus 4.6, Claude Sonnet 5.6, Claude Sonnet 5.5, Claude Sonnet 5, Claude Sonnet 4.6, Claude Haiku 5.5, Claude Haiku 4.5 |
| [Managed Agents](https://platform.claude.com/docs/en/managed-agents/overview) | Beta | Claude Fable 5.2, Claude Fable 5.1, Claude Fable 5, Claude Opus 5.6, Claude Opus 5.5, Claude Opus 5, Claude Opus 4.8, Claude Opus 4.7, Claude Opus 4.6, Claude Sonnet 5.6, Claude Sonnet 5.5, Claude Sonnet 5, Claude Sonnet 4.6, Claude Haiku 5.5, Claude Haiku 4.5 |

#### [Claude Models on Google Cloud (Anthropic managed)](https://platform.claude.com/docs/en/build-with-claude/claude-models-on-google-cloud/anthropic-managed)

| API | Status | Models |
| ----- | ----- | ----- |
| [Messages API](https://platform.claude.com/docs/en/build-with-claude/working-with-messages) | Beta | Claude Fable 5.2, Claude Mythos 5.2, Claude Fable 5.1, Claude Mythos 5.1, Claude Fable 5, Claude Mythos 5, Claude Opus 5.6, Claude Opus 5.5, Claude Opus 5, Claude Opus 4.8, Claude Opus 4.7, Claude Opus 4.6, Claude Sonnet 5.6, Claude Sonnet 5.5, Claude Sonnet 5, Claude Sonnet 4.6, Claude Haiku 5.5, Claude Haiku 4.5 |

### Required beta headers

[Beta headers overview](https://platform.claude.com/docs/en/api/beta-headers)

Beta headers allow you to access experimental features and new model capabilities before they become part of the standard API.

| Header | APIs |
| ----- | ----- |
| `advisor-tool-2026-03-01` | [Messages API](https://platform.claude.com/docs/en/build-with-claude/working-with-messages) |

### Data handling

[Data handling overview](https://platform.claude.com/docs/en/manage-claude/api-and-data-retention#feature-eligibility)

| Item | Zero data retention | HIPAA |
| ----- | ----- | ----- |
| Status | Eligible (restrictions apply to [Covered Models](https://platform.claude.com/docs/en/manage-claude/api-and-data-retention#model-specific-data-retention-requirements)) | Not eligible |
| Details | Advisor model output is returned in the API response; nothing is stored server-side after the response. | — |

Applicable endpoints:

* `/v1/messages` with `advisor` tool