---
title: Bash tool
url: https://platform.claude.com/docs/en/agents-and-tools/tool-use/bash-tool
description: Let Claude request shell commands that your application runs in a persistent bash session and returns as tool results.
featureMetadata:
  status: stable
  zdr:
    eligibility: eligible
    note: Restrictions apply to [Covered Models](https://platform.claude.com/docs/en/manage-claude/api-and-data-retention#model-specific-data-retention-requirements). Client-side tool run in your environment.
  supportedModels:
    - claude-fable-5-2
    - claude-mythos-5-2
    - claude-fable-5-1
    - claude-mythos-5-1
    - claude-fable-5
    - claude-mythos-5
    - claude-mythos-preview
    - claude-opus-5-6
    - claude-opus-5-5
    - claude-opus-5
    - claude-sonnet-5-6
    - claude-sonnet-5-5
    - claude-sonnet-5
    - claude-haiku-5-5
    - claude-haiku-4-5-20251001
    - claude-opus-4-8
    - claude-opus-4-7
    - claude-opus-4-6
    - claude-sonnet-4-6
    - claude-opus-4-5-20251101
  supportedPlatforms:
    Claude API: stable
    Amazon Bedrock: stable
    Amazon Bedrock (bedrock-runtime): stable
    Claude Platform on AWS: stable
    Claude Models on Google Cloud (Anthropic managed): stable
    Claude Models on Google Cloud (Google managed): stable
    Microsoft Foundry: stable
---

The bash tool is a [client tool](https://platform.claude.com/docs/en/agents-and-tools/tool-use/how-tool-use-works): Claude doesn’t run commands itself. When you include the tool in a request, Claude replies with a `tool_use` block that names the command to run. Your application runs that command in a bash session it owns and returns the output in a `tool_result` block.

Your application keeps one bash process alive across tool calls, so state persists between commands. The working directory, environment variables, and any files a command creates are still there for the next command.

The current version of the tool is `bash_20250124`. For model support, beta headers, and the earlier version, see [Tool versions](https://platform.claude.com/docs/en/agents-and-tools/tool-use/bash-tool#tool-versions). For all Anthropic-provided tools, see the [Tool reference](https://platform.claude.com/docs/en/agents-and-tools/tool-use/tool-reference).

## Use cases

* **Development workflows:** Run build commands, tests, and development tools
* **System automation:** Run scripts, manage files, automate tasks
* **Data processing:** Process files, run analysis scripts, manage datasets
* **Environment setup:** Install packages, configure environments

## Quick start

<CodeGroup>
  ```bash cURL
  curl https://api.anthropic.com/v1/messages \
    -H "content-type: application/json" \
    -H "x-api-key: $ANTHROPIC_API_KEY" \
    -H "anthropic-version: 2026-10-21" \
    -d '{
      "model": "claude-opus-5-6",
      "max_tokens": 1024,
      "tools": [
        {
          "type": "bash_20250124",
          "name": "bash"
        }
      ],
      "messages": [
        {
          "role": "user",
          "content": "List all Python files in the current directory."
        }
      ]
    }'
  ```

  ```bash CLI
  ant messages create \
    --model claude-opus-5-6 \
    --max-tokens 1024 \
    --tool '{type: bash_20250124, name: bash}' \
    --message '{role: user, content: List all Python files in the current directory.}'
  ```

  ```python Python
  client = anthropic.Anthropic()

  response = client.messages.create(
      model="claude-opus-5-6",
      max_tokens=1024,
      tools=[{"type": "bash_20250124", "name": "bash"}],
      messages=[
          {"role": "user", "content": "List all Python files in the current directory."}
      ],
  )

  print(response)
  ```

  ```typescript TypeScript
  const client = new Anthropic();

  const response = await client.messages.create({
    model: "claude-opus-5-6",
    max_tokens: 1024,
    tools: [{ type: "bash_20250124", name: "bash" }],
    messages: [
      {
        role: "user",
        content: "List all Python files in the current directory."
      }
    ]
  });

  console.log(response);
  ```

  ```csharp C#
  var client = new AnthropicClient();

  var response = await client.Messages.Create(
      new()
      {
          Model = Model.ClaudeOpus5_6,
          MaxTokens = 1024,
          Tools = [new ToolBash20250124()],
          Messages =
          [
              new UserMessageParam { Content = "List all Python files in the current directory." },
          ],
      }
  );

  Console.WriteLine(response);
  ```

  ```go Go
  client := anthropic.NewClient()

  response, err := client.Messages.New(context.TODO(), anthropic.MessageNewParams{
  	Model:     anthropic.ModelClaudeOpus5_6,
  	MaxTokens: 1024,
  	Tools: []anthropic.ToolUnionParam{
  		{OfBashTool20250124: &anthropic.ToolBash20250124Param{}},
  	},
  	Messages: []anthropic.MessageParam{
  		anthropic.NewUserMessage(anthropic.NewTextBlock("List all Python files in the current directory.")),
  	},
  })
  if err != nil {
  	log.Fatal(err)
  }
  fmt.Println(response)
  ```

  ```java Java
  import com.anthropic.models.messages.ToolBash20250124;

  void main() {
      AnthropicClient client = AnthropicOkHttpClient.fromEnv();

      Message response = client.messages().create(
          MessageCreateParams.builder()
              .model(Model.CLAUDE_OPUS_5_6)
              .maxTokens(1024)
              .addTool(ToolBash20250124.builder().build())
              .addUserMessage("List all Python files in the current directory.")
              .build()
      );

      IO.println(response);
  }
  ```

  ```php PHP
  use Anthropic\Messages\Model;
  use Anthropic\Messages\ToolBash20250124;

  $client = new Client();

  $response = $client->messages->create(
      model: Model::CLAUDE_OPUS_5_6,
      maxTokens: 1024,
      tools: [new ToolBash20250124()],
      messages: [
          ['role' => 'user', 'content' => 'List all Python files in the current directory.'],
      ],
  );

  echo $response;
  ```

  ```ruby Ruby
  client = Anthropic::Client.new

  response = client.messages.create(
    model: Anthropic::Model::CLAUDE_OPUS_5_6,
    max_tokens: 1024,
    tools: [{type: "bash_20250124", name: "bash"}],
    messages: [
      {role: "user", content: "List all Python files in the current directory."}
    ]
  )

  puts response
  ```

  ```rust Rust
  let client = Client::from_env()?;

  let question = MessageParam::user("List all Python files in the current directory.");
  let params = MessageCreateParams::builder()
      .model(Model::ClaudeOpus5_6)
      .max_tokens(1024)
      .messages([question])
      .add_tool(ToolBash20250124::new())
      .build();
  let response = client.messages().create(params).await?;
  println!("{response:#?}");
  ```
</CodeGroup>

Claude responds with `stop_reason: "tool_use"` and a `tool_use` block that contains the command for your application to run:

```json Output
{
  "id": "msg_01XAbCDeFgHiJkLmNoPQrStU",
  "model": "claude-opus-5-6",
  "stop_reason": "tool_use",
  "role": "assistant",
  "content": [
    {
      "type": "text",
      "text": "I'll list all Python files in the current directory for you."
    },
    {
      "type": "tool_use",
      "id": "toolu_01A09q90qw90lq917835lq9",
      "name": "bash",
      "input": {
        "command": "ls *.py"
      }
    }
  ]
}
```

Run `input.command` in your bash session and send the output back as a `tool_result`. See [Implement the bash tool](https://platform.claude.com/docs/en/agents-and-tools/tool-use/bash-tool#implement-the-bash-tool) for the round trip.

## How it works

Each tool call is one round trip between Claude and your application:

1. Claude returns a `tool_use` block containing the `command` to run.
2. Your application runs the command in its bash session.
3. Your application returns the command’s output, stdout and stderr together, to Claude in a `tool_result` block.
4. Claude either requests another command in the same session or responds with text.

Claude can also return several `tool_use` blocks in one response. Run them in order in the same session and return all of the results in one `user` message. See [Parallel tool use](https://platform.claude.com/docs/en/agents-and-tools/tool-use/parallel-tool-use).

The API is stateless. Nothing about your shell session travels between requests, so your application determines when the session starts, how long it lives, and when to restart it. For the full request and response cycle, see [Handle tool calls](https://platform.claude.com/docs/en/agents-and-tools/tool-use/handle-tool-calls).

## Parameters

A bash tool definition has two required fields, `type` and `name`, and the `name` must be `bash`. The tool is schema-less: you don’t provide an `input_schema`, because the schema is built into Claude’s model and can’t be modified. The following table lists the input fields Claude sets when it calls the tool.

| Parameter | Required | Description |
| ----- | ----- | ----- |
| `command` | Yes\* | The bash command to run |
| `restart` | No | Set to `true` to restart the bash session |

\*Required unless using `restart`

To handle `restart: true`, kill the shell process, start a new one, and return a `tool_result` that confirms the restart. A restarted session starts clean: the working directory, environment variables, and any running processes are gone.

<Accordion title="Example usage">
  Run a command:

  ```json
  {
    "command": "ls -la *.py"
  }
  ```

  Restart the session:

  ```json
  {
    "restart": true
  }
  ```
</Accordion>

## Tool versions

`bash_20250124` is the current version of the tool, and it requires no beta header. Every model from Claude Sonnet 3.7 ([retired](https://platform.claude.com/docs/en/about-claude/model-deprecations)) onward accepts it, including all current Claude models.

The `bash_20241022` version works only with the October 2024 Claude Sonnet 3.5 model ([retired](https://platform.claude.com/docs/en/about-claude/model-deprecations)). Requests that use it need the `anthropic-beta: computer-use-2024-10-22` header, and the SDK exposes it only in its beta namespace. New integrations should use `bash_20250124`.

## Example: Multistep automation

Claude can chain commands across tool calls to complete a multistep task:

```text
User request:
"Install the requests library and create a simple Python script that
fetches a joke from an API, then run it."

Claude's tool uses:
1. Install package
   {"command": "pip install requests"}

2. Create script
   {"command": "cat > fetch_joke.py << 'EOF'\nimport requests\nresponse = requests.get('https://official-joke-api.appspot.com/random_joke')\njoke = response.json()\nprint(f\"Setup: {joke['setup']}\")\nprint(f\"Punchline: {joke['punchline']}\")\nEOF"}

3. Run script
   {"command": "python fetch_joke.py"}
```

The session maintains state between commands, so files created in step 2 are available in step 3.

## Implement the bash tool

Claude determines which command to run. Your application owns everything else: the shell process, the timeout, and the safety checks. The following steps show a minimal implementation.

<Steps>
  <Step title="Create a persistent bash session">
    Start one long-lived bash process and run every command inside it. Because a pipe to a live process never reports end-of-file, the session prints a unique sentinel line after each command to mark where that command’s output ends:

    <CodeGroup exclude="shell">
      ```python Python
      import subprocess
      import uuid


      class BashSession:
          """A bash process that stays alive between commands so state persists."""

          def __init__(self):
              # Unset the API key and tokens so Claude's commands don't inherit them
              keys = ["ANTHROPIC_API_KEY", "ANTHROPIC_AUTH_TOKEN", "ANTHROPIC_IDENTITY_TOKEN"]
              unset = [arg for key in keys for arg in ("-u", key)]
              self.process = subprocess.Popen(
                  ["/usr/bin/env", *unset, "/bin/bash"],
                  stdin=subprocess.PIPE,
                  stdout=subprocess.PIPE,
                  stderr=subprocess.STDOUT,  # interleave errors with output, in order
                  start_new_session=True,  # own process group: a timeout can kill every child
                  text=True,
              )

          def execute_command(self, command):
              """Run a command in the session and return its output."""
              sentinel = f"__CLAUDE_BASH_DONE_{uuid.uuid4().hex}__"  # unique for each call
              self.process.stdin.write(f"{command}\necho {sentinel}\n")
              self.process.stdin.flush()

              output = []
              for line in self.process.stdout:
                  if sentinel in line:  # this command's output is complete
                      break
                  output.append(line)
              return "".join(output)

          def restart(self):
              self.process.kill()
              self.process.wait()
              self.__init__()


      bash_session = BashSession()
      print(bash_session.execute_command("cd /tmp && pwd"))
      print(bash_session.execute_command("pwd"))  # still /tmp: the session kept its state
      ```

      ```typescript TypeScript
      import { spawn, type ChildProcessWithoutNullStreams } from "node:child_process";
      import { createInterface, type Interface } from "node:readline";
      import { randomUUID } from "node:crypto";

      // A bash process that stays alive between commands so state persists.
      class BashSession {
        process!: ChildProcessWithoutNullStreams;
        private lines!: Interface;

        constructor() {
          this.start();
        }

        private start(): void {
          // Unset the API key and tokens so Claude's commands don't inherit them
          const keys = ["ANTHROPIC_API_KEY", "ANTHROPIC_AUTH_TOKEN", "ANTHROPIC_IDENTITY_TOKEN"];
          const unset = keys.flatMap((key) => ["-u", key]);
          this.process = spawn("/usr/bin/env", [...unset, "/bin/bash"], {
            detached: true // own process group: a timeout can kill every child
          });
          this.process.stdin.write("exec 2>&1\n"); // interleave errors with output, in order
          this.lines = createInterface({ input: this.process.stdout });
        }

        // Run a command in the session and return its output.
        executeCommand(command: string): Promise<string> {
          const sentinel = `__CLAUDE_BASH_DONE_${randomUUID()}__`; // unique for each call
          const output: string[] = [];
          const result = new Promise<string>((resolve) => {
            const onLine = (line: string): void => {
              if (line.includes(sentinel)) {
                // this command's output is complete
                this.lines.off("line", onLine);
                resolve(output.join(""));
              } else {
                output.push(`${line}\n`);
              }
            };
            this.lines.on("line", onLine);
          });
          this.process.stdin.write(`${command}\necho ${sentinel}\n`);
          return result;
        }

        restart(): void {
          this.process.kill("SIGKILL");
          this.lines.close();
          this.start();
        }
      }

      const session = new BashSession();
      console.log(await session.executeCommand("cd /tmp && pwd"));
      console.log(await session.executeCommand("pwd")); // still /tmp: the session kept its state
      session.process.stdin.end(); // closing stdin ends the shell so the script can exit
      ```

      ```csharp C#
      using System.Diagnostics;
      using System.Text;

      var session = new BashSession();
      Console.Write(session.ExecuteCommand("cd /tmp && pwd"));
      Console.Write(session.ExecuteCommand("pwd")); // still /tmp: the session kept its state

      // A bash process that stays alive between commands so state persists.
      class BashSession
      {
          public Process Process { get; private set; }

          public BashSession()
          {
              Process = Start();
          }

          static Process Start()
          {
              // Unset the API key and tokens so Claude's commands don't inherit them
              var process = Process.Start(new ProcessStartInfo("/usr/bin/env")
              {
                  ArgumentList =
                  {
                      "-u", "ANTHROPIC_API_KEY", "-u", "ANTHROPIC_AUTH_TOKEN",
                      "-u", "ANTHROPIC_IDENTITY_TOKEN", "/bin/bash"
                  },
                  RedirectStandardInput = true,
                  RedirectStandardOutput = true
              })!;
              process.StandardInput.Write("exec 2>&1\n"); // interleave errors with output, in order
              process.StandardInput.Flush();
              return process;
          }

          // Run a command in the session and return its output.
          public string ExecuteCommand(string command)
          {
              var sentinel = $"__CLAUDE_BASH_DONE_{Guid.NewGuid():N}__"; // unique for each call
              Process.StandardInput.Write($"{command}\necho {sentinel}\n");
              Process.StandardInput.Flush();

              var output = new StringBuilder();
              while (Process.StandardOutput.ReadLine() is string line)
              {
                  if (line.Contains(sentinel)) // this command's output is complete
                  {
                      break;
                  }
                  output.Append(line).Append('\n');
              }
              return output.ToString();
          }

          public void Restart()
          {
              Process.Kill(entireProcessTree: true);
              Process.WaitForExit();
              Process = Start();
          }
      }
      ```

      ```go Go
      import (
      	"bufio"
      	"crypto/rand"
      	"encoding/hex"
      	"fmt"
      	"io"
      	"log"
      	"os/exec"
      	"strings"
      	"syscall"
      )

      // BashSession is a bash process that stays alive between commands so state persists.
      type BashSession struct {
      	cmd    *exec.Cmd
      	stdin  io.WriteCloser
      	output *bufio.Reader
      }

      func NewBashSession() (*BashSession, error) {
      	// Unset the API key and tokens so Claude's commands don't inherit them
      	cmd := exec.Command("/usr/bin/env", "-u", "ANTHROPIC_API_KEY", "-u", "ANTHROPIC_AUTH_TOKEN",
      		"-u", "ANTHROPIC_IDENTITY_TOKEN", "/bin/bash")
      	cmd.SysProcAttr = &syscall.SysProcAttr{Setpgid: true} // own process group: a timeout can kill every child
      	stdin, err := cmd.StdinPipe()
      	if err != nil {
      		return nil, err
      	}
      	stdout, err := cmd.StdoutPipe()
      	if err != nil {
      		return nil, err
      	}
      	cmd.Stderr = cmd.Stdout // interleave errors with output, in order
      	if err := cmd.Start(); err != nil {
      		return nil, err
      	}
      	return &BashSession{cmd: cmd, stdin: stdin, output: bufio.NewReader(stdout)}, nil
      }

      // ExecuteCommand runs a command in the session and returns its output.
      func (s *BashSession) ExecuteCommand(command string) string {
      	buf := make([]byte, 16)
      	rand.Read(buf)
      	sentinel := fmt.Sprintf("__CLAUDE_BASH_DONE_%s__", hex.EncodeToString(buf)) // unique for each call
      	fmt.Fprintf(s.stdin, "%s\necho %s\n", command, sentinel)

      	var output strings.Builder
      	for {
      		line, err := s.output.ReadString('\n')
      		if err != nil || strings.Contains(line, sentinel) { // this command's output is complete
      			break
      		}
      		output.WriteString(line)
      	}
      	return output.String()
      }

      // Restart kills the shell and starts a fresh session in its place.
      func (s *BashSession) Restart() error {
      	s.cmd.Process.Kill()
      	s.cmd.Wait()
      	fresh, err := NewBashSession()
      	if err != nil {
      		return err
      	}
      	*s = *fresh
      	return nil
      }

      func main() {
      	session, err := NewBashSession()
      	if err != nil {
      		log.Fatal(err)
      	}
      	fmt.Print(session.ExecuteCommand("cd /tmp && pwd"))
      	fmt.Print(session.ExecuteCommand("pwd")) // still /tmp: the session kept its state
      }
      ```

      ```java Java
      import java.io.BufferedReader;
      import java.io.BufferedWriter;
      import java.io.IOException;
      import java.io.InputStreamReader;
      import java.io.OutputStreamWriter;
      import java.util.UUID;

      // A bash process that stays alive between commands so state persists.
      class BashSession {
          Process process;
          BufferedWriter stdin;
          BufferedReader output;

          BashSession() throws IOException {
              start();
          }

          void start() throws IOException {
              // Unset the API key and tokens so Claude's commands don't inherit them
              ProcessBuilder builder = new ProcessBuilder(
                  "/usr/bin/env", "-u", "ANTHROPIC_API_KEY", "-u", "ANTHROPIC_AUTH_TOKEN",
                  "-u", "ANTHROPIC_IDENTITY_TOKEN", "/bin/bash");
              builder.redirectErrorStream(true); // interleave errors with output, in order
              process = builder.start();
              stdin = new BufferedWriter(new OutputStreamWriter(process.getOutputStream()));
              output = new BufferedReader(new InputStreamReader(process.getInputStream()));
          }

          // Run a command in the session and return its output.
          String executeCommand(String command) throws IOException {
              String sentinel = "__CLAUDE_BASH_DONE_" + UUID.randomUUID() + "__"; // unique for each call
              stdin.write(command + "\necho " + sentinel + "\n");
              stdin.flush();

              StringBuilder result = new StringBuilder();
              String line;
              while ((line = output.readLine()) != null) {
                  if (line.contains(sentinel)) { // this command's output is complete
                      break;
                  }
                  result.append(line).append("\n");
              }
              return result.toString();
          }

          void restart() throws IOException, InterruptedException {
              process.destroyForcibly();
              process.waitFor();
              start();
          }
      }

      void main() throws Exception {
          BashSession session = new BashSession();
          IO.println(session.executeCommand("cd /tmp && pwd"));
          IO.println(session.executeCommand("pwd")); // still /tmp: the session kept its state
      }
      ```

      ```php PHP
      // A bash process that stays alive between commands so state persists.
      class BashSession
      {
          public $process;
          public $stdin;
          public $output;

          public function __construct()
          {
              $this->start();
          }

          private function start(): void
          {
              // setsid gives the shell its own process group: a timeout can kill every child
              $this->process = proc_open(
                  // Unset the API key and tokens so Claude's commands don't inherit them
                  [
                      'setsid', '/usr/bin/env', '-u', 'ANTHROPIC_API_KEY', '-u', 'ANTHROPIC_AUTH_TOKEN',
                      '-u', 'ANTHROPIC_IDENTITY_TOKEN', '/bin/bash',
                  ],
                  [0 => ['pipe', 'r'], 1 => ['pipe', 'w'], 2 => ['redirect', 1]], // interleave errors with output
                  $pipes
              );
              $this->stdin = $pipes[0];
              $this->output = $pipes[1];
          }

          // Run a command in the session and return its output.
          public function executeCommand(string $command): string
          {
              $sentinel = '__CLAUDE_BASH_DONE_' . bin2hex(random_bytes(16)) . '__'; // unique for each call
              fwrite($this->stdin, "{$command}\necho {$sentinel}\n");
              fflush($this->stdin);

              $output = '';
              while (($line = fgets($this->output)) !== false) {
                  if (str_contains($line, $sentinel)) { // this command's output is complete
                      break;
                  }
                  $output .= $line;
              }
              return $output;
          }

          public function restart(): void
          {
              proc_terminate($this->process, 9);
              proc_close($this->process);
              $this->start();
          }
      }

      $session = new BashSession();
      echo $session->executeCommand('cd /tmp && pwd');
      echo $session->executeCommand('pwd'); // still /tmp: the session kept its state
      ```

      ```ruby Ruby
      require "open3"
      require "securerandom"

      # A bash process that stays alive between commands so state persists.
      class BashSession
        attr_reader :output, :wait_thread

        def initialize
          start
        end

        # Run a command in the session and return its output.
        def execute_command(command)
          sentinel = "__CLAUDE_BASH_DONE_#{SecureRandom.hex(16)}__" # unique for each call
          @stdin.write("#{command}\necho #{sentinel}\n")
          @stdin.flush

          output = +""
          @output.each_line do |line|
            break if line.include?(sentinel) # this command's output is complete

            output << line
          end
          output
        end

        def restart
          Process.kill("KILL", @wait_thread.pid)
          @wait_thread.join
          start
        end

        private

        def start
          # popen2e interleaves errors with output, in order; pgroup gives the shell its
          # own process group so a timeout can kill every child
          @stdin, @output, @wait_thread = Open3.popen2e(
            # Unset the API key and tokens so Claude's commands don't inherit them
            "/usr/bin/env", "-u", "ANTHROPIC_API_KEY", "-u", "ANTHROPIC_AUTH_TOKEN",
            "-u", "ANTHROPIC_IDENTITY_TOKEN", "/bin/bash", pgroup: true
          )
        end
      end

      session = BashSession.new
      puts session.execute_command("cd /tmp && pwd")
      puts session.execute_command("pwd") # still /tmp: the session kept its state
      ```

      ```rust Rust
      // cargo add nix uuid tokio --features nix/signal,uuid/v4,tokio/full
      use std::{io, process::Stdio};

      use nix::{
          sys::signal::{Signal, killpg},
          unistd::Pid,
      };
      use tokio::{
          io::{AsyncBufReadExt, AsyncWriteExt, BufReader},
          process::{Child, ChildStdin, ChildStdout, Command},
      };
      use uuid::Uuid;

      /// A bash process that stays alive between commands so state persists.
      struct BashSession {
          process: Child,
          stdin: ChildStdin,
          stdout: BufReader<ChildStdout>,
      }

      impl BashSession {
          fn new() -> io::Result<Self> {
              let mut process = Command::new("/bin/bash")
                  .args(["-c", "exec /bin/bash 2>&1"]) // interleave errors with output, in order
                  // Remove the API key and tokens so Claude's commands don't inherit them
                  .env_remove("ANTHROPIC_API_KEY")
                  .env_remove("ANTHROPIC_AUTH_TOKEN")
                  .env_remove("ANTHROPIC_IDENTITY_TOKEN")
                  .process_group(0) // own process group: a timeout can kill every child
                  .stdin(Stdio::piped())
                  .stdout(Stdio::piped())
                  .spawn()?;
              let stdin = process.stdin.take().ok_or(io::ErrorKind::BrokenPipe)?;
              let stdout = process.stdout.take().ok_or(io::ErrorKind::BrokenPipe)?;
              Ok(Self {
                  process,
                  stdin,
                  stdout: BufReader::new(stdout),
              })
          }

          /// Runs a command in the session and returns its output.
          async fn execute_command(&mut self, command: &str) -> io::Result<String> {
              let sentinel = format!("__CLAUDE_BASH_DONE_{}__", Uuid::new_v4()); // unique for each call
              let script = format!("{command}\necho {sentinel}\n");
              self.stdin.write_all(script.as_bytes()).await?;

              let mut output = String::new();
              let mut lines = (&mut self.stdout).split(b'\n');
              while let Some(line) = lines.next_segment().await? {
                  let line = String::from_utf8_lossy(&line);
                  if let Some((rest, _)) = line.split_once(&sentinel) {
                      output.push_str(rest);
                      break; // this command's output is complete
                  }
                  output.push_str(&line);
                  output.push('\n');
              }
              Ok(output)
          }

          /// Kills the shell and every process it started, then starts a new one.
          async fn restart(&mut self) -> io::Result<()> {
              if let Some(pid) = self.process.id() {
                  // The whole group might have exited already
                  let _ = killpg(Pid::from_raw(pid.cast_signed()), Signal::SIGKILL);
              }
              self.process.wait().await?;
              *self = Self::new()?;
              Ok(())
          }
      }

      #[tokio::main]
      async fn main() -> io::Result<()> {
          let mut bash_session = BashSession::new()?;
          print!("{}", bash_session.execute_command("cd /tmp && pwd").await?);
          // Still /tmp: the session kept its state
          print!("{}", bash_session.execute_command("pwd").await?);
          Ok(())
      }
      ```
    </CodeGroup>

    The session interleaves stderr with stdout, so error messages land where they occurred. The example leaves out what a complete implementation also needs: a timeout that kills the shell and every process it started when a command hangs, then restarts the session. The [Use command timeouts](https://platform.claude.com/docs/en/agents-and-tools/tool-use/bash-tool#follow-implementation-best-practices) best practice shows one way to add it.
  </Step>

  <Step title="Process Claude’s tool calls">
    Extract and run commands from Claude’s responses:

    <CodeGroup exclude="shell">
      ```python Python
      tool_results = []
      for content in response.content:
          if content.type == "tool_use" and content.name == "bash":
              if content.input.get("restart"):
                  bash_session.restart()
                  result = "Bash session restarted"
              else:
                  command = content.input.get("command")
                  result = bash_session.execute_command(command)

              # One tool_result for each tool_use block, all returned in the next user message
              tool_results.append(
                  {"type": "tool_result", "tool_use_id": content.id, "content": result}
              )
      ```

      ```typescript TypeScript
      const toolResults: { type: string; tool_use_id: string; content: string }[] = [];
      for (const block of response.content) {
        if (block.type === "tool_use" && block.name === "bash") {
          let result: string;
          if (block.input.restart) {
            bashSession.restart();
            result = "Bash session restarted";
          } else {
            result = await bashSession.executeCommand(block.input.command ?? "");
          }

          // One tool_result for each tool_use block, all returned in the next user message
          toolResults.push({ type: "tool_result", tool_use_id: block.id, content: result });
        }
      }
      ```

      ```csharp C#
      var toolResults = new List<ToolResultBlockParam>();
      foreach (var block in response.Content)
      {
          if (block.TryPickToolUse(out var toolUse) && toolUse.Name == "bash")
          {
              string result;
              if (toolUse.Input.TryGetValue("restart", out var restart) && restart.GetBoolean())
              {
                  bashSession.Restart();
                  result = "Bash session restarted";
              }
              else
              {
                  var command = toolUse.Input["command"].GetString() ?? "";
                  result = bashSession.ExecuteCommand(command);
              }

              // One tool_result for each tool_use block, all returned in the next user message
              toolResults.Add(new ToolResultBlockParam { ToolUseID = toolUse.ID, Content = result });
          }
      }
      ```

      ```go Go
      var toolResults []anthropic.ContentBlockParamUnion
      for _, block := range response.Content {
      	if block.Type == "tool_use" && block.Name == "bash" {
      		var input struct {
      			Command string `json:"command"`
      			Restart bool   `json:"restart"`
      		}
      		if err := json.Unmarshal(block.Input, &input); err != nil {
      			log.Fatal(err)
      		}

      		var result string
      		if input.Restart {
      			bashSession.Restart()
      			result = "Bash session restarted"
      		} else {
      			result = bashSession.ExecuteCommand(input.Command)
      		}

      		// One tool_result for each tool_use block, all returned in the next user message
      		toolResults = append(toolResults, anthropic.NewToolResultBlock(block.ID, result, false))
      	}
      }
      ```

      ```java Java
      List<Map<String, Object>> toolResults = new ArrayList<>();
      for (ContentBlock block : response.content()) {
          if (block.type().equals("tool_use") && block.name().equals("bash")) {
              String result;
              if (Boolean.TRUE.equals(block.input().get("restart"))) {
                  bashSession.restart();
                  result = "Bash session restarted";
              } else {
                  String command = (String) block.input().get("command");
                  result = bashSession.executeCommand(command);
              }

              // One tool_result for each tool_use block, all returned in the next user message
              toolResults.add(Map.of("type", "tool_result", "tool_use_id", block.id(), "content", result));
          }
      }
      ```

      ```php PHP
      $toolResults = [];
      foreach ($response->content as $block) {
          if ($block->type === 'tool_use' && $block->name === 'bash') {
              if (!empty($block->input['restart'])) {
                  $bashSession->restart();
                  $result = 'Bash session restarted';
              } else {
                  $result = $bashSession->executeCommand($block->input['command']);
              }

              // One tool_result for each tool_use block, all returned in the next user message
              $toolResults[] = ['type' => 'tool_result', 'tool_use_id' => $block->id, 'content' => $result];
          }
      }
      ```

      ```ruby Ruby
      tool_results = []
      response.content.each do |block|
        next unless block.type == :tool_use && block.name == "bash"

        result =
          if block.input[:restart]
            bash_session.restart
            "Bash session restarted"
          else
            bash_session.execute_command(block.input[:command])
          end

        # One tool_result for each tool_use block, all returned in the next user message
        tool_results << {type: "tool_result", tool_use_id: block.id, content: result}
      end
      ```

      ```rust Rust
      #[derive(Deserialize)]
      struct BashInput {
          command: Option<String>,
          #[serde(default)]
          restart: bool,
      }

      async fn process(response: &Message, bash_session: &mut BashSession) -> anyhow::Result<()> {
          let mut tool_results = Vec::new();
          for call in response.tool_uses().filter(|call| call.name == "bash") {
              let BashInput { command, restart } = call.parse_input()?;
              let result = if restart {
                  bash_session.restart().await?;
                  "Bash session restarted".to_string()
              } else {
                  let command = command.context("missing command")?;
                  bash_session.execute_command(&command).await?
              };

              // One tool_result for each tool_use block, all returned in the next user message
              tool_results.push(call.result(result));
          }
          Ok(())
      }
      ```
    </CodeGroup>
  </Step>

  <Step title="Return the result to Claude">
    Send the `tool_result` back in a `user` message that continues the same conversation. Claude either requests another command in the same session or completes its answer:

    <CodeGroup>
      ```bash cURL
      curl https://api.anthropic.com/v1/messages \
        -H "content-type: application/json" \
        -H "x-api-key: $ANTHROPIC_API_KEY" \
        -H "anthropic-version: 2026-10-21" \
        -d '{
          "model": "claude-opus-5-6",
          "max_tokens": 1024,
          "tools": [
            {
              "type": "bash_20250124",
              "name": "bash"
            }
          ],
          "messages": [
            {
              "role": "user",
              "content": "List all Python files in the current directory."
            },
            {
              "role": "assistant",
              "content": [
                {
                  "type": "tool_use",
                  "id": "toolu_01A09q90qw90lq917835lq9",
                  "name": "bash",
                  "input": {
                    "command": "ls *.py"
                  }
                }
              ]
            },
            {
              "role": "user",
              "content": [
                {
                  "type": "tool_result",
                  "tool_use_id": "toolu_01A09q90qw90lq917835lq9",
                  "content": "analysis.py\nprocess_data.py\n"
                }
              ]
            }
          ]
        }'
      ```

      ```bash CLI
      ant messages create <<'YAML'
      model: claude-opus-5-6
      max_tokens: 1024
      tools:
        - type: bash_20250124
          name: bash
      messages:
        - role: user
          content: List all Python files in the current directory.
        - role: assistant
          content:
            - type: tool_use
              id: toolu_01A09q90qw90lq917835lq9
              name: bash
              input:
                command: ls *.py
        - role: user
          content:
            - type: tool_result
              tool_use_id: toolu_01A09q90qw90lq917835lq9
              content: |
                analysis.py
                process_data.py
      YAML
      ```

      ```python Python
      client = anthropic.Anthropic()

      response = client.messages.create(
          model="claude-opus-5-6",
          max_tokens=1024,
          tools=[{"type": "bash_20250124", "name": "bash"}],
          messages=[
              {"role": "user", "content": "List all Python files in the current directory."},
              {
                  "role": "assistant",
                  "content": [
                      {
                          "type": "tool_use",
                          "id": "toolu_01A09q90qw90lq917835lq9",
                          "name": "bash",
                          "input": {"command": "ls *.py"},
                      }
                  ],
              },
              {
                  "role": "user",
                  "content": [
                      {
                          "type": "tool_result",
                          "tool_use_id": "toolu_01A09q90qw90lq917835lq9",
                          "content": "analysis.py\nprocess_data.py\n",
                      }
                  ],
              },
          ],
      )

      print(response.content)
      ```

      ```typescript TypeScript
      const client = new Anthropic();

      const response = await client.messages.create({
        model: "claude-opus-5-6",
        max_tokens: 1024,
        tools: [{ type: "bash_20250124", name: "bash" }],
        messages: [
          {
            role: "user",
            content: "List all Python files in the current directory."
          },
          {
            role: "assistant",
            content: [
              {
                type: "tool_use",
                id: "toolu_01A09q90qw90lq917835lq9",
                name: "bash",
                input: { command: "ls *.py" }
              }
            ]
          },
          {
            role: "user",
            content: [
              {
                type: "tool_result",
                tool_use_id: "toolu_01A09q90qw90lq917835lq9",
                content: "analysis.py\nprocess_data.py\n"
              }
            ]
          }
        ]
      });

      console.log(response.content);
      ```

      ```csharp C#
      var client = new AnthropicClient();

      var response = await client.Messages.Create(
          new()
          {
              Model = Model.ClaudeOpus5_6,
              MaxTokens = 1024,
              Tools = [new ToolBash20250124()],
              Messages =
              [
                  new UserMessageParam { Content = "List all Python files in the current directory." },
                  new AssistantMessageParam
                  {
                      Content = new List<ContentBlockParam>
                      {
                          new ContentBlockParam(new ToolUseBlockParam()
                          {
                              ID = "toolu_01A09q90qw90lq917835lq9",
                              Name = "bash",
                              Input = new Dictionary<string, JsonElement>
                              {
                                  ["command"] = JsonSerializer.SerializeToElement("ls *.py"),
                              },
                          }),
                      },
                  },
                  new UserMessageParam
                  {
                      Content = new List<ContentBlockParam>
                      {
                          new ContentBlockParam(new ToolResultBlockParam()
                          {
                              ToolUseID = "toolu_01A09q90qw90lq917835lq9",
                              Content = "analysis.py\nprocess_data.py\n",
                          }),
                      },
                  },
              ],
          }
      );

      Console.WriteLine(response);
      ```

      ```go Go
      client := anthropic.NewClient()

      response, err := client.Messages.New(context.TODO(), anthropic.MessageNewParams{
      	Model:     anthropic.ModelClaudeOpus5_6,
      	MaxTokens: 1024,
      	Tools: []anthropic.ToolUnionParam{
      		{OfBashTool20250124: &anthropic.ToolBash20250124Param{}},
      	},
      	Messages: []anthropic.MessageParam{
      		anthropic.NewUserMessage(anthropic.NewTextBlock("List all Python files in the current directory.")),
      		anthropic.NewAssistantMessage(
      			anthropic.NewToolUseBlock(
      				"toolu_01A09q90qw90lq917835lq9",
      				map[string]any{"command": "ls *.py"},
      				"bash",
      			),
      		),
      		anthropic.NewUserMessage(
      			anthropic.NewToolResultBlock(
      				"toolu_01A09q90qw90lq917835lq9",
      				"analysis.py\nprocess_data.py\n",
      				false,
      			),
      		),
      	},
      })
      if err != nil {
      	log.Fatal(err)
      }
      fmt.Println(response.Content)
      ```

      ```java Java
      import com.anthropic.core.JsonValue;
      import com.anthropic.models.messages.ContentBlockParam;
      // ...
      import com.anthropic.models.messages.ToolBash20250124;
      import com.anthropic.models.messages.ToolResultBlockParam;
      import com.anthropic.models.messages.ToolUseBlockParam;
      // ...
      void main() {
          AnthropicClient client = AnthropicOkHttpClient.fromEnv();

          MessageCreateParams params = MessageCreateParams.builder()
              .model(Model.CLAUDE_OPUS_5_6)
              .maxTokens(1024)
              .addTool(ToolBash20250124.builder().build())
              .addUserMessage("List all Python files in the current directory.")
              .addAssistantMessageOfContentBlockParams(
                  List.of(
                      ContentBlockParam.ofToolUse(
                          ToolUseBlockParam.builder()
                              .id("toolu_01A09q90qw90lq917835lq9")
                              .name("bash")
                              .input(
                                  ToolUseBlockParam.Input.builder()
                                      .putAdditionalProperty("command", JsonValue.from("ls *.py"))
                                      .build()
                              )
                              .build()
                      )
                  )
              )
              .addUserMessageOfContentBlockParams(
                  List.of(
                      ContentBlockParam.ofToolResult(
                          ToolResultBlockParam.builder()
                              .toolUseId("toolu_01A09q90qw90lq917835lq9")
                              .content("analysis.py\nprocess_data.py\n")
                              .build()
                      )
                  )
              )
              .build();

          Message response = client.messages().create(params);
          IO.println(response.content());
      }
      ```

      ```php PHP
      use Anthropic\Messages\Model;
      use Anthropic\Messages\ToolBash20250124;

      $client = new Client();

      $response = $client->messages->create(
          model: Model::CLAUDE_OPUS_5_6,
          maxTokens: 1024,
          tools: [new ToolBash20250124()],
          messages: [
              ['role' => 'user', 'content' => 'List all Python files in the current directory.'],
              [
                  'role' => 'assistant',
                  'content' => [
                      [
                          'type' => 'tool_use',
                          'id' => 'toolu_01A09q90qw90lq917835lq9',
                          'name' => 'bash',
                          'input' => ['command' => 'ls *.py'],
                      ],
                  ],
              ],
              [
                  'role' => 'user',
                  'content' => [
                      [
                          'type' => 'tool_result',
                          'tool_use_id' => 'toolu_01A09q90qw90lq917835lq9',
                          'content' => "analysis.py\nprocess_data.py\n",
                      ],
                  ],
              ],
          ],
      );

      print_r($response->content);
      ```

      ```ruby Ruby
      client = Anthropic::Client.new

      response = client.messages.create(
        model: Anthropic::Model::CLAUDE_OPUS_5_6,
        max_tokens: 1024,
        tools: [{type: "bash_20250124", name: "bash"}],
        messages: [
          {role: "user", content: "List all Python files in the current directory."},
          {
            role: "assistant",
            content: [
              {
                type: "tool_use",
                id: "toolu_01A09q90qw90lq917835lq9",
                name: "bash",
                input: {command: "ls *.py"}
              }
            ]
          },
          {
            role: "user",
            content: [
              {
                type: "tool_result",
                tool_use_id: "toolu_01A09q90qw90lq917835lq9",
                content: "analysis.py\nprocess_data.py\n"
              }
            ]
          }
        ]
      )

      puts response.content
      ```

      ```rust Rust
      let client = Client::from_env()?;

      let call = ToolUseBlockParam::builder()
          .id("toolu_01A09q90qw90lq917835lq9")
          .name("bash")
          .input(json!({ "command": "ls *.py" }))
          .build();
      let result = ContentBlockParam::tool_result(&call.id, "analysis.py\nprocess_data.py\n");
      let messages = [
          MessageParam::user("List all Python files in the current directory."),
          MessageParam::assistant([call]),
          MessageParam::user([result]),
      ];

      let params = MessageCreateParams::builder()
          .model(Model::ClaudeOpus5_6)
          .max_tokens(1024)
          .messages(messages)
          .add_tool(ToolBash20250124::new())
          .build();
      let response = client.messages().create(params).await?;
      println!("{:#?}", response.content);
      ```
    </CodeGroup>

    Repeat the run-and-return cycle while `stop_reason` is `tool_use`. For the full loop, see [Handling results from client tools](https://platform.claude.com/docs/en/agents-and-tools/tool-use/handle-tool-calls#handling-results-from-client-tools).
  </Step>

  <Step title="Implement safety measures">
    Add validation and restrictions. Use an allowlist rather than a blocklist: a blocklist misses any command it didn’t anticipate. The example also rejects shell operators that appear as separate words:

    <CodeGroup exclude="shell">
      ```python Python
      import shlex

      ALLOWED_COMMANDS = {"ls", "cat", "echo", "pwd", "grep", "find", "wc", "head", "tail"}
      SHELL_OPERATORS = {"&&", "||", "|", ";", "&", ">", "<", ">>"}


      def validate_command(command):
          # Allow only commands from an explicit allowlist
          try:
              tokens = shlex.split(command)
          except ValueError:
              return False, "Could not parse command"

          if not tokens:
              return False, "Empty command"

          executable = tokens[0]
          if executable not in ALLOWED_COMMANDS:
              return False, f"Command '{executable}' is not in the allowlist"

          # Reject shell operators written as separate words
          for token in tokens[1:]:
              if token in SHELL_OPERATORS or token.startswith(("$", "`")):
                  return False, f"Shell operator '{token}' is not allowed"

          return True, None
      ```

      ```typescript TypeScript
      const ALLOWED_COMMANDS = new Set([
        "ls",
        "cat",
        "echo",
        "pwd",
        "grep",
        "find",
        "wc",
        "head",
        "tail"
      ]);
      const SHELL_OPERATORS = new Set(["&&", "||", "|", ";", "&", ">", "<", ">>"]);

      function validateCommand(command: string): { ok: boolean; reason?: string } {
        // Split on whitespace: enough for a tripwire check
        const tokens = command.split(/\s+/).filter((token) => token.length > 0);
        if (tokens.length === 0) {
          return { ok: false, reason: "Empty command" };
        }

        // Allow only commands from an explicit allowlist
        const executable = tokens[0];
        if (!ALLOWED_COMMANDS.has(executable)) {
          return { ok: false, reason: `Command '${executable}' is not in the allowlist` };
        }

        // Reject shell operators written as separate words
        for (const token of tokens.slice(1)) {
          const bare = token.replace(/^["']+/, ""); // a quoted token can still smuggle an expansion
          if (SHELL_OPERATORS.has(token) || bare.startsWith("$") || bare.startsWith("`")) {
            return { ok: false, reason: `Shell operator '${token}' is not allowed` };
          }
        }

        return { ok: true };
      }
      ```

      ```csharp C#
      var allowedCommands = new HashSet<string>
      {
          "ls", "cat", "echo", "pwd", "grep", "find", "wc", "head", "tail"
      };
      var shellOperators = new HashSet<string> { "&&", "||", "|", ";", "&", ">", "<", ">>" };

      (bool Ok, string? Reason) ValidateCommand(string command)
      {
          // Split on whitespace: enough for a tripwire check
          var tokens = command.Split((char[]?)null, StringSplitOptions.RemoveEmptyEntries);
          if (tokens.Length == 0)
          {
              return (false, "Empty command");
          }

          // Allow only commands from an explicit allowlist
          var executable = tokens[0];
          if (!allowedCommands.Contains(executable))
          {
              return (false, $"Command '{executable}' is not in the allowlist");
          }

          // Reject shell operators written as separate words
          foreach (var token in tokens.Skip(1))
          {
              var bare = token.TrimStart('"', '\''); // a quoted token can still smuggle an expansion
              if (shellOperators.Contains(token) || bare.StartsWith('$') || bare.StartsWith('`'))
              {
                  return (false, $"Shell operator '{token}' is not allowed");
              }
          }

          return (true, null);
      }
      ```

      ```go Go
      var allowedCommands = map[string]bool{
      	"ls": true, "cat": true, "echo": true, "pwd": true, "grep": true,
      	"find": true, "wc": true, "head": true, "tail": true,
      }

      var shellOperators = map[string]bool{
      	"&&": true, "||": true, "|": true, ";": true, "&": true,
      	">": true, "<": true, ">>": true,
      }

      func validateCommand(command string) (bool, string) {
      	// Split on whitespace: enough for a tripwire check
      	tokens := strings.Fields(command)
      	if len(tokens) == 0 {
      		return false, "Empty command"
      	}

      	// Allow only commands from an explicit allowlist
      	executable := tokens[0]
      	if !allowedCommands[executable] {
      		return false, fmt.Sprintf("Command %q is not in the allowlist", executable)
      	}

      	// Reject shell operators written as separate words
      	for _, token := range tokens[1:] {
      		bare := strings.TrimLeft(token, `"'`) // a quoted token can still smuggle an expansion
      		if shellOperators[token] || strings.HasPrefix(bare, "$") || strings.HasPrefix(bare, "`") {
      			return false, fmt.Sprintf("Shell operator %q is not allowed", token)
      		}
      	}

      	return true, ""
      }
      ```

      ```java Java
      import java.util.List;
      import java.util.Set;

      static final Set<String> ALLOWED_COMMANDS =
          Set.of("ls", "cat", "echo", "pwd", "grep", "find", "wc", "head", "tail");
      static final Set<String> SHELL_OPERATORS = Set.of("&&", "||", "|", ";", "&", ">", "<", ">>");

      record Validation(boolean ok, String reason) {}

      Validation validateCommand(String command) {
          // Split on whitespace: enough for a tripwire check
          List<String> tokens = List.of(command.trim().split("\\s+"));
          if (tokens.size() == 1 && tokens.get(0).isEmpty()) {
              return new Validation(false, "Empty command");
          }

          // Allow only commands from an explicit allowlist
          String executable = tokens.get(0);
          if (!ALLOWED_COMMANDS.contains(executable)) {
              return new Validation(false, "Command '" + executable + "' is not in the allowlist");
          }

          // Reject shell operators written as separate words
          for (String token : tokens.subList(1, tokens.size())) {
              String bare = token.replaceFirst("^[\"']+", ""); // a quoted token can still smuggle an expansion
              if (SHELL_OPERATORS.contains(token) || bare.startsWith("$") || bare.startsWith("`")) {
                  return new Validation(false, "Shell operator '" + token + "' is not allowed");
              }
          }

          return new Validation(true, null);
      }
      ```

      ```php PHP
      const ALLOWED_COMMANDS = ['ls', 'cat', 'echo', 'pwd', 'grep', 'find', 'wc', 'head', 'tail'];
      const SHELL_OPERATORS = ['&&', '||', '|', ';', '&', '>', '<', '>>'];

      function validateCommand(string $command): array
      {
          // Split on whitespace: enough for a tripwire check
          $tokens = preg_split('/\\s+/', trim($command), -1, PREG_SPLIT_NO_EMPTY);
          if ($tokens === false || $tokens === []) {
              return [false, 'Empty command'];
          }

          // Allow only commands from an explicit allowlist
          $executable = $tokens[0];
          if (!in_array($executable, ALLOWED_COMMANDS, true)) {
              return [false, "Command '{$executable}' is not in the allowlist"];
          }

          // Reject shell operators written as separate words
          foreach (array_slice($tokens, 1) as $token) {
              $bare = ltrim($token, '"\''); // a quoted token can still smuggle an expansion
              if (in_array($token, SHELL_OPERATORS, true) || str_starts_with($bare, '$') || str_starts_with($bare, '`')) {
                  return [false, "Shell operator '{$token}' is not allowed"];
              }
          }

          return [true, null];
      }
      ```

      ```ruby Ruby
      require "shellwords"

      ALLOWED_COMMANDS = %w[ls cat echo pwd grep find wc head tail].freeze
      SHELL_OPERATORS = ["&&", "||", "|", ";", "&", ">", "<", ">>"].freeze

      def validate_command(command)
        # Allow only commands from an explicit allowlist
        begin
          tokens = Shellwords.split(command)
        rescue ArgumentError
          return [false, "Could not parse command"]
        end

        return [false, "Empty command"] if tokens.empty?

        executable = tokens[0]
        unless ALLOWED_COMMANDS.include?(executable)
          return [false, "Command '#{executable}' is not in the allowlist"]
        end

        # Reject shell operators written as separate words
        tokens[1..].each do |token|
          if SHELL_OPERATORS.include?(token) || token.start_with?("$", "`")
            return [false, "Shell operator '#{token}' is not allowed"]
          end
        end

        [true, nil]
      end
      ```

      ```rust Rust
      const ALLOWED_COMMANDS: &[&str] = &[
          "ls", "cat", "echo", "pwd", "grep", "find", "wc", "head", "tail",
      ];

      const SHELL_OPERATORS: &[&str] = &["&&", "||", "|", ";", "&", ">", "<", ">>"];

      fn validate_command(command: &str) -> Result<(), String> {
          // Split on whitespace: enough for a tripwire check
          let mut tokens = command.split_whitespace();

          // Allow only commands from an explicit allowlist
          let executable = tokens.next().ok_or("Empty command")?;
          if !ALLOWED_COMMANDS.contains(&executable) {
              return Err(format!("Command '{executable}' is not in the allowlist"));
          }

          // Reject shell operators written as separate words
          for token in tokens {
              // A quoted token can still smuggle an expansion
              let bare = token.trim_start_matches(['"', '\'']);
              if SHELL_OPERATORS.contains(&token) || bare.starts_with(['$', '`']) {
                  return Err(format!("Shell operator '{token}' is not allowed"));
              }
          }

          Ok(())
      }
      ```
    </CodeGroup>

    This check is a tripwire for obvious mistakes, not an enforcement boundary. It rejects the spaced chaining (`&&`), pipes, and redirection that the other examples on this page use. It does not catch an operator glued to a word, such as `cat data.txt|grep x`, because the tokenizer keeps `data.txt|grep` inside one token. Decide which commands and operators your application allows. The real control is isolation: run the whole session inside a container or a virtual machine (see [Security](https://platform.claude.com/docs/en/agents-and-tools/tool-use/bash-tool#security)).
  </Step>
</Steps>

### Handle errors

When a command fails or the session breaks, tell Claude what occurred. Return the message as the `tool_result` content and set `is_error` to `true`, which marks the tool call as failed. See [Handling errors with is\_error](https://platform.claude.com/docs/en/agents-and-tools/tool-use/handle-tool-calls#handling-errors-with-is-error).

<AccordionGroup>
  <Accordion title="Command execution timeout">
    If a command takes too long to run:

    ```json
    {
      "role": "user",
      "content": [
        {
          "type": "tool_result",
          "tool_use_id": "toolu_01A09q90qw90lq917835lq9",
          "content": "Error: command did not finish within 30 seconds",
          "is_error": true
        }
      ]
    }
    ```
  </Accordion>

  <Accordion title="Command not found">
    If a command doesn’t exist:

    ```json
    {
      "role": "user",
      "content": [
        {
          "type": "tool_result",
          "tool_use_id": "toolu_01A09q90qw90lq917835lq9",
          "content": "bash: nonexistentcommand: command not found",
          "is_error": true
        }
      ]
    }
    ```
  </Accordion>

  <Accordion title="Permission denied">
    If there are permission issues:

    ```json
    {
      "role": "user",
      "content": [
        {
          "type": "tool_result",
          "tool_use_id": "toolu_01A09q90qw90lq917835lq9",
          "content": "bash: /root/sensitive-file: Permission denied",
          "is_error": true
        }
      ]
    }
    ```
  </Accordion>
</AccordionGroup>

### Follow implementation best practices

<AccordionGroup>
  <Accordion title="Use command timeouts">
    A command that never completes, such as one that waits for input, blocks the session forever because its sentinel line never arrives. Give every command a deadline. When the deadline passes, stop the shell and everything the command started, then restart the session:

    <CodeGroup exclude="shell">
      ```python Python
      import concurrent.futures
      import os
      import signal


      def execute_with_timeout(session, command, timeout=30):
          """Run a command in the session, replacing the session if the command hangs."""
          with concurrent.futures.ThreadPoolExecutor(max_workers=1) as pool:
              future = pool.submit(session.execute_command, command)
              try:
                  return future.result(timeout=timeout)
              except concurrent.futures.TimeoutError:
                  # The group is the shell and every process the command started
                  os.killpg(session.process.pid, signal.SIGKILL)
                  session.restart()
                  return f"Error: command did not finish within {timeout} seconds"
      ```

      ```typescript TypeScript
      // Run a command in the session, replacing the session if the command hangs.
      async function executeWithTimeout(
        session: BashSession,
        command: string,
        timeoutMs = 30000
      ): Promise<string> {
        let timer: NodeJS.Timeout | undefined;
        const timedOut = new Promise<never>((_, reject) => {
          timer = setTimeout(() => reject(new Error("timeout")), timeoutMs);
        });
        try {
          return await Promise.race([session.executeCommand(command), timedOut]);
        } catch {
          // The group is the shell and every process the command started
          if (session.process.pid !== undefined) {
            process.kill(-session.process.pid, "SIGKILL");
          }
          session.restart();
          return `Error: command did not finish within ${timeoutMs / 1000} seconds`;
        } finally {
          clearTimeout(timer);
        }
      }
      ```

      ```csharp C#
      using System.Diagnostics;

      // Run a command in the session, replacing the session if the command hangs.
      static string ExecuteWithTimeout(BashSession session, string command, int timeoutSeconds = 30)
      {
          var work = Task.Run(() => session.ExecuteCommand(command));
          if (work.Wait(TimeSpan.FromSeconds(timeoutSeconds)))
          {
              return work.Result;
          }

          // Stop the shell and every process it started, then start a fresh session
          session.Process.Kill(entireProcessTree: true);
          session.Restart();
          return $"Error: command did not finish within {timeoutSeconds} seconds";
      }
      ```

      ```go Go
      // executeWithTimeout runs a command, replacing the session if the command hangs.
      func executeWithTimeout(session *BashSession, command string, timeoutSeconds int) string {
      	done := make(chan string, 1)
      	go func() { done <- session.ExecuteCommand(command) }()

      	select {
      	case result := <-done:
      		return result
      	case <-time.After(time.Duration(timeoutSeconds) * time.Second):
      		// The group is the shell and every process the command started
      		syscall.Kill(-session.cmd.Process.Pid, syscall.SIGKILL)
      		session.Restart()
      		return fmt.Sprintf("Error: command did not finish within %d seconds", timeoutSeconds)
      	}
      }
      ```

      ```java Java
      // Run a command in the session, replacing the session if the command hangs.
      String executeWithTimeout(BashSession session, String command, int timeoutSeconds) throws Exception {
          ExecutorService pool = Executors.newSingleThreadExecutor();
          try {
              Future<String> future = pool.submit(() -> session.executeCommand(command));
              return future.get(timeoutSeconds, TimeUnit.SECONDS);
          } catch (TimeoutException e) {
              // Stop the shell and every process it started, then start a fresh session
              session.process.descendants().forEach(ProcessHandle::destroyForcibly);
              session.process.destroyForcibly();
              session.restart();
              return "Error: command did not finish within " + timeoutSeconds + " seconds";
          } finally {
              pool.shutdownNow();
          }
      }
      ```

      ```php PHP
      // Run a command but give up if it does not finish within the deadline. PHP blocks on
      // pipe reads, so the deadline lives inside the read loop: stream_select() waits for
      // readable output before each fgets() so the loop can check the deadline.
      function executeWithTimeout(BashSession $session, string $command, int $timeout = 30): string
      {
          $sentinel = '__CLAUDE_BASH_DONE_' . bin2hex(random_bytes(16)) . '__'; // unique for each call
          fwrite($session->stdin, "{$command}\necho {$sentinel}\n");
          fflush($session->stdin);

          $deadline = microtime(true) + $timeout;
          $output = '';
          while (microtime(true) < $deadline) {
              $read = [$session->output];
              $write = null;
              $except = null;
              if (stream_select($read, $write, $except, 1) === 0) {
                  continue; // no output yet; check the deadline again
              }
              $line = fgets($session->output);
              if ($line === false || str_contains($line, $sentinel)) {
                  return $output; // this command's output is complete
              }
              $output .= $line;
          }

          // The group is the shell and every process the command started
          posix_kill(-proc_get_status($session->process)['pid'], 9); // 9 = SIGKILL
          $session->restart();
          return "Error: command did not finish within {$timeout} seconds";
      }
      ```

      ```ruby Ruby
      require "timeout"

      # Run a command in the session, replacing the session if the command hangs.
      def execute_with_timeout(session, command, timeout: 30)
        Timeout.timeout(timeout) { session.execute_command(command) }
      rescue Timeout::Error
        # The group is the shell and every process the command started
        Process.kill("KILL", -session.wait_thread.pid)
        session.restart
        "Error: command did not finish within #{timeout} seconds"
      end
      ```

      ```rust Rust
      use std::{io, time::Duration};

      /// Runs a command in the session, replacing the session if the command hangs.
      async fn execute_with_timeout(
          session: &mut BashSession,
          command: &str,
          timeout: Duration,
      ) -> io::Result<String> {
          if let Ok(output) = tokio::time::timeout(timeout, session.execute_command(command)).await {
              return output;
          }

          // Kills the shell and every process the command started, then starts a new shell
          session.restart().await?;
          Ok(format!(
              "Error: command did not finish within {} seconds",
              timeout.as_secs()
          ))
      }
      ```
    </CodeGroup>

    The kill stops the hung command and everything it started. Return the message as an error `tool_result` (see [Handle errors](https://platform.claude.com/docs/en/agents-and-tools/tool-use/bash-tool#handle-errors)), which marks the tool call as failed.
  </Accordion>

  <Accordion title="Maintain session state">
    Keep the bash session persistent to maintain environment variables and working directory:

    <CodeGroup exclude="shell">
      ```python Python
      # Commands run in the same session maintain state
      commands = [
          "cd /tmp",
          "echo 'Hello' > test.txt",
          "cat test.txt",  # The session is still in /tmp
      ]
      ```

      ```typescript TypeScript
      // Commands run in the same session maintain state
      const commands = [
        "cd /tmp",
        "echo 'Hello' > test.txt",
        "cat test.txt" // The session is still in /tmp
      ];
      ```

      ```csharp C#
      // Commands run in the same session maintain state
      string[] commands =
      [
          "cd /tmp",
          "echo 'Hello' > test.txt",
          "cat test.txt", // The session is still in /tmp
      ];
      ```

      ```go Go
      // Commands run in the same session maintain state
      commands := []string{
      	"cd /tmp",
      	"echo 'Hello' > test.txt",
      	"cat test.txt", // The session is still in /tmp
      }
      ```

      ```java Java
      // Commands run in the same session maintain state
      List<String> commands = List.of(
          "cd /tmp",
          "echo 'Hello' > test.txt",
          "cat test.txt" // The session is still in /tmp
      );
      ```

      ```php PHP
      // Commands run in the same session maintain state
      $commands = [
          'cd /tmp',
          "echo 'Hello' > test.txt",
          'cat test.txt', // The session is still in /tmp
      ];
      ```

      ```ruby Ruby
      # Commands run in the same session maintain state
      commands = [
        "cd /tmp",
        "echo 'Hello' > test.txt",
        "cat test.txt" # The session is still in /tmp
      ]
      ```

      ```rust Rust
      // Commands run in the same session maintain state
      let commands = [
          "cd /tmp",
          "echo 'Hello' > test.txt",
          "cat test.txt", // The session is still in /tmp
      ];
      ```
    </CodeGroup>
  </Accordion>

  <Accordion title="Handle large outputs">
    Truncate large outputs to prevent token limit issues:

    <CodeGroup exclude="shell">
      ```python Python
      def truncate_output(output, max_lines=100):
          lines = output.split("\n")
          if len(lines) > max_lines:
              truncated = "\n".join(lines[:max_lines])
              return f"{truncated}\n\n... Output truncated ({len(lines)} total lines) ..."
          return output
      ```

      ```typescript TypeScript
      function truncateOutput(output: string, maxLines = 100): string {
        const lines = output.split("\n");
        if (lines.length > maxLines) {
          const truncated = lines.slice(0, maxLines).join("\n");
          return `${truncated}\n\n... Output truncated (${lines.length} total lines) ...`;
        }
        return output;
      }
      ```

      ```csharp C#
      string TruncateOutput(string output, int maxLines = 100)
      {
          var lines = output.Split('\n');
          if (lines.Length > maxLines)
          {
              var truncated = string.Join("\n", lines.Take(maxLines));
              return $"{truncated}\n\n... Output truncated ({lines.Length} total lines) ...";
          }
          return output;
      }
      ```

      ```go Go
      func truncateOutput(output string, maxLines int) string {
      	lines := strings.Split(output, "\n")
      	if len(lines) > maxLines {
      		truncated := strings.Join(lines[:maxLines], "\n")
      		return fmt.Sprintf("%s\n\n... Output truncated (%d total lines) ...", truncated, len(lines))
      	}
      	return output
      }
      ```

      ```java Java
      String truncateOutput(String output, int maxLines) {
          String[] lines = output.split("\n", -1);
          if (lines.length > maxLines) {
              String truncated = String.join("\n", Arrays.copyOf(lines, maxLines));
              return truncated + "\n\n... Output truncated (" + lines.length + " total lines) ...";
          }
          return output;
      }
      ```

      ```php PHP
      function truncateOutput(string $output, int $maxLines = 100): string
      {
          $lines = explode("\n", $output);
          if (count($lines) > $maxLines) {
              $truncated = implode("\n", array_slice($lines, 0, $maxLines));
              return "{$truncated}\n\n... Output truncated (" . count($lines) . ' total lines) ...';
          }
          return $output;
      }
      ```

      ```ruby Ruby
      def truncate_output(output, max_lines: 100)
        lines = output.split("\n", -1)
        return output unless lines.length > max_lines

        truncated = lines.first(max_lines).join("\n")
        "#{truncated}\n\n... Output truncated (#{lines.length} total lines) ..."
      end
      ```

      ```rust Rust
      fn truncate_output(output: &str, max_lines: usize) -> String {
          let lines: Vec<_> = output.lines().collect();
          let total = lines.len();
          if total > max_lines {
              let truncated = lines[..max_lines].join("\n");
              format!("{truncated}\n\n... Output truncated ({total} total lines) ...")
          } else {
              output.to_string()
          }
      }
      ```
    </CodeGroup>
  </Accordion>

  <Accordion title="Log all commands">
    Keep an audit trail. Route every command through one wrapper that records the command before it runs and the output after it completes. A command that hangs or breaks the session still leaves a record:

    <CodeGroup exclude="shell">
      ```python Python
      import logging

      logging.basicConfig(level=logging.INFO, format="%(asctime)s %(message)s")


      def execute_and_log(session, command):
          """Run a command in the session and keep an audit record of it."""
          logging.info("command=%r", command)
          output = session.execute_command(command)
          logging.info("output=%r", output[:200])  # first 200 characters
          return output
      ```

      ```typescript TypeScript
      // Run a command in the session and keep an audit record of it.
      async function executeAndLog(session: BashSession, command: string): Promise<string> {
        console.error(`command=${JSON.stringify(command)}`);
        const output = await session.executeCommand(command);
        console.error(`output=${JSON.stringify(output.slice(0, 200))}`); // first 200 characters
        return output;
      }
      ```

      ```csharp C#
      // Run a command in the session and keep an audit record of it.
      static string ExecuteAndLog(BashSession session, string command)
      {
          Console.Error.WriteLine($"command={command}");
          var output = session.ExecuteCommand(command);
          Console.Error.WriteLine($"output={output[..Math.Min(output.Length, 200)]}"); // first 200 characters
          return output;
      }
      ```

      ```go Go
      // executeAndLog runs a command in the session and keeps an audit record of it.
      func executeAndLog(session *BashSession, command string) string {
      	log.Printf("command=%q", command)
      	output := session.ExecuteCommand(command)
      	log.Printf("output=%q", output[:min(len(output), 200)]) // first 200 characters
      	return output
      }
      ```

      ```java Java
      static final Logger AUDIT = Logger.getLogger("bash-audit");

      // Run a command in the session and keep an audit record of it.
      String executeAndLog(BashSession session, String command) throws IOException {
          AUDIT.info("command=" + command);
          String output = session.executeCommand(command);
          AUDIT.info("output=" + output.substring(0, Math.min(output.length(), 200))); // first 200 characters
          return output;
      }
      ```

      ```php PHP
      // Run a command in the session and keep an audit record of it.
      function executeAndLog(BashSession $session, string $command): string
      {
          error_log("command={$command}");
          $output = $session->executeCommand($command);
          error_log('output=' . substr($output, 0, 200)); // first 200 characters
          return $output;
      }
      ```

      ```ruby Ruby
      require "logger"

      AUDIT = Logger.new($stderr)

      # Run a command in the session and keep an audit record of it.
      def execute_and_log(session, command)
        AUDIT.info("command=#{command.inspect}")
        output = session.execute_command(command)
        AUDIT.info("output=#{output[0, 200].inspect}") # first 200 characters
        output
      end
      ```

      ```rust Rust
      /// Runs a command in the session and keeps an audit record of it.
      async fn execute_and_log(session: &mut BashSession, command: &str) -> std::io::Result<String> {
          eprintln!("command={command:?}");
          let output = session.execute_command(command).await?;
          let start = format!("{output:.200}"); // first 200 characters
          eprintln!("output={start:?}");
          Ok(output)
      }
      ```
    </CodeGroup>

    The records go to `stderr` by default; point them at a file or your logging pipeline to keep them. Include whatever ties the record to the request in your application, such as the end user and the `tool_use_id`.
  </Accordion>
</AccordionGroup>

## Security

<Warning>
  Your application runs whatever command Claude requests. Run the session in an isolated environment, such as a container or a virtual machine, as the least-privileged user that can do the work. Treat every command as untrusted input.
</Warning>

Beyond isolation, add these controls:

* Validate commands before running them, with an allowlist rather than a blocklist. See [Implement the bash tool](https://platform.claude.com/docs/en/agents-and-tools/tool-use/bash-tool#implement-the-bash-tool).
* Set resource limits on the shell process (CPU, memory, and disk), for example with `ulimit`.
* Log every command and its output so you can audit what ran.
* Redact credentials and other secrets from output before returning it to Claude.

## Pricing

The bash tool definition adds the following input tokens to your request. This is in addition to the per-model [tool use system prompt](https://platform.claude.com/docs/en/agents-and-tools/tool-use/overview#pricing) that applies whenever any tool is present.

| Model | Additional input tokens |
| ----- | ----- |
| Claude 4.7 and later models and Claude Mythos Preview | 325 tokens |
| Claude 4.6 and earlier models | 244 tokens |

Additional tokens are consumed by:

* Command outputs (stdout/stderr)
* Error messages
* Large file contents

See [tool use pricing](https://platform.claude.com/docs/en/agents-and-tools/tool-use/overview#pricing) for complete pricing details.

## Common patterns

### Development workflows

* Running tests: `pytest && coverage report`
* Building projects: `npm install && npm run build`
* Running Git operations: `git status && git add . && git commit -m "message"`

For guidance on using Git as a checkpoint-and-recovery mechanism in long-running agent workflows, see [state management best practices](https://platform.claude.com/docs/en/build-with-claude/prompt-engineering/claude-prompting-best-practices#state-management-best-practices).

### File operations

* Processing data: `wc -l *.csv && ls -lh *.csv`
* Searching files: `find . -name "*.py" | xargs grep "pattern"`
* Creating backups: `tar -czf backup.tar.gz ./data`

### System tasks

* Checking resources: `df -h && free -m`
* Managing processes: `ps aux | grep python`
* Setting up the environment: `export PATH=$PATH:/new/path && echo $PATH`

## Limitations

* **No interactive commands:** The session can’t run `vim`, `less`, password prompts, or any command that waits for input on stdin.
* **No GUI applications:** The session is command-line only.
* **Session scope:** Bash session state is client-side. Your application is responsible for maintaining the shell session between turns.
* **Output limits:** The API doesn’t truncate tool results (an oversized request is rejected). Truncate large outputs in your application before returning them to Claude.
* **No streaming:** Output reaches Claude only when your application returns the `tool_result` in the next request.

## Combining with other tools

The bash tool pairs well with the [Text editor tool](https://platform.claude.com/docs/en/agents-and-tools/tool-use/text-editor-tool): Claude edits a file with one tool and requests the command that runs it with the other.

<Note>
  If you’re also using the [Code execution tool](https://platform.claude.com/docs/en/agents-and-tools/tool-use/code-execution-tool), Claude has access to two separate execution environments: your local bash session and Anthropic’s sandboxed container. State is not shared between them. See [Using code execution with other execution tools](https://platform.claude.com/docs/en/agents-and-tools/tool-use/code-execution-tool#using-code-execution-with-other-execution-tools) for guidance on prompting Claude to distinguish between environments.
</Note>

## Next steps

<CardGroup cols={2}>
  <Card title="Text editor tool" icon="file" href="https://platform.claude.com/docs/en/agents-and-tools/tool-use/text-editor-tool">
    View and modify text files to debug, fix, and improve code.
  </Card>

  <Card title="Tool use with Claude" icon="tool" href="https://platform.claude.com/docs/en/agents-and-tools/tool-use/overview">
    Connect Claude to external tools and APIs. See where tools run, when Claude calls them, and which tool fits your task.
  </Card>
</CardGroup>

## Availability

Bash tool is available on every model and eligible for zero data retention and HIPAA readiness.

### API support

#### Claude API, [Amazon Bedrock](https://platform.claude.com/docs/en/build-with-claude/claude-in-amazon-bedrock), [Amazon Bedrock (bedrock-runtime)](https://platform.claude.com/docs/en/build-with-claude/claude-on-amazon-bedrock-legacy), [Claude Platform on AWS](https://platform.claude.com/docs/en/build-with-claude/claude-platform-on-aws), [Claude Models on Google Cloud (Anthropic managed)](https://platform.claude.com/docs/en/build-with-claude/claude-models-on-google-cloud/anthropic-managed), [Claude Models on Google Cloud (Google managed)](https://platform.claude.com/docs/en/build-with-claude/claude-models-on-google-cloud/google-managed), [Microsoft Foundry](https://platform.claude.com/docs/en/build-with-claude/claude-in-microsoft-foundry)

| API | Status | Models |
| ----- | ----- | ----- |
| [Messages API](https://platform.claude.com/docs/en/build-with-claude/working-with-messages) | Available | [All models](https://platform.claude.com/docs/en/models/overview) |

### Data handling

[Data handling overview](https://platform.claude.com/docs/en/manage-claude/api-and-data-retention#feature-eligibility)

| Item | Zero data retention | HIPAA |
| ----- | ----- | ----- |
| Status | Eligible (restrictions apply to [Covered Models](https://platform.claude.com/docs/en/manage-claude/api-and-data-retention#model-specific-data-retention-requirements)) | Eligible |
| Details | Client-side tool run in your environment. | — |

Applicable endpoints:

* `/v1/messages` with `bash` tool