---
title: Browser and computer use with the SDK toolsets
url: https://platform.claude.com/docs/en/agents-and-tools/tool-use/browser-use-sdk
description: Run the browser use tool or the computer use tool from the Python or TypeScript SDK. The SDK runs the loop and the checks you configure, and you supply the browser or the desktop.
featureMetadata:
  status: beta
  supportedModels:
    - claude-fable-5-2
    - claude-mythos-5-2
    - claude-fable-5-1
    - claude-mythos-5-1
    - claude-fable-5
    - claude-mythos-5
    - claude-opus-5-6
    - claude-opus-5-5
    - claude-opus-5
    - claude-sonnet-5-6
    - claude-sonnet-5-5
    - claude-sonnet-5
    - claude-haiku-5-5
    - claude-opus-4-8
  supportedPlatforms:
    Claude API: beta
    Amazon Bedrock: beta
    Claude Platform on AWS: beta
    Claude Models on Google Cloud (Anthropic managed): beta
    Claude Models on Google Cloud (Google managed): beta
    Microsoft Foundry: beta
---

With the browser and computer toolsets in the Python and TypeScript SDKs, you can build an agent that works in a web browser or on a desktop. It can use applications with no programmatic interface. Through the [browser use tool](https://platform.claude.com/docs/en/agents-and-tools/tool-use/browser-use-tool), Claude navigates, reads, and interacts with webpages. Through the [computer use tool](https://platform.claude.com/docs/en/agents-and-tools/tool-use/computer-use-tool), Claude receives screenshots of a desktop and uses the mouse and keyboard.

The SDK connects Claude to your browser or desktop. It runs the checks you configure, such as a URL policy for `navigate` or an approval callback. It sends each call that passes to your driver and builds the `tool_result` from what the driver returns. The [tool runner](https://platform.claude.com/docs/en/agents-and-tools/tool-use/tool-runner) can run the agentic loop for you.

You supply the driver, which operates the browser or desktop. Start from a [provider’s driver](https://platform.claude.com/docs/en/agents-and-tools/tool-use/browser-use-sdk#use-a-driver-from-a-provider). With one, an agent takes a few lines of code. If none fits, write your own with a browser automation library such as Playwright.

Most of this page is about the browser toolset. [Computer toolset](https://platform.claude.com/docs/en/agents-and-tools/tool-use/browser-use-sdk#computer-toolset) covers what differs.

Writing your own driver is an advanced case, covered in [Implement a driver](https://platform.claude.com/docs/en/agents-and-tools/tool-use/browser-use-sdk#implement-a-driver). The claude-quickstarts repository also has an [example browser driver](https://github.com/anthropics/claude-quickstarts/tree/main/browser-toolset) in Python and TypeScript. It controls Chromium through the Chrome DevTools Protocol (CDP), and it isn’t production code.

<Note>
  The browser toolset class is in beta and available in the [Python SDK](https://github.com/anthropics/anthropic-sdk-python/blob/main/browser-toolset.md) and the [TypeScript SDK](https://github.com/anthropics/anthropic-sdk-typescript/blob/main/browser-toolset.md). The computer toolset class is in beta in the same SDKs, which have a [Python computer toolset guide](https://github.com/anthropics/anthropic-sdk-python/blob/main/computer-toolset.md) and a [TypeScript computer toolset guide](https://github.com/anthropics/anthropic-sdk-typescript/blob/main/computer-toolset.md).
</Note>

## Use a driver from a provider

With a driver from a provider, such as one under [Partner integrations](https://platform.claude.com/docs/en/agents-and-tools/tool-use/browser-use-sdk#partner-integrations), you can build an agent in a few lines of code. The provider in this example is made up. Replace `example_browser_provider` (typescript: `example-browser-provider`) and `ExampleBrowser` with a real provider’s package and driver class, and set them up as the provider’s docs describe.

<CodeGroup exclude="shell:cURL, shell:CLI, csharp, go, java, php, ruby">
  ```python Python
  from anthropic import Anthropic
  from example_browser_provider import ExampleBrowser  # made-up provider

  client = Anthropic()
  with ExampleBrowser() as browser:
      runner = client.beta.messages.tool_runner(
          model="claude-opus-5-6",
          max_tokens=1024,
          tools=[browser],
          messages=[
              {"role": "user", "content": "Open example.com and tell me its heading."}
          ],
      )
      for message in runner:
          print(message)
  ```

  ```typescript TypeScript
  import Anthropic from "@anthropic-ai/sdk";
  import { ExampleBrowser } from "example-browser-provider"; // made-up provider

  const client = new Anthropic();
  const browser = new ExampleBrowser();
  try {
    const runner = client.beta.messages.toolRunner({
      model: "claude-opus-5-6",
      max_tokens: 1024,
      tools: [browser],
      messages: [{ role: "user", content: "Open example.com and tell me its heading." }]
    });
    for await (const message of runner) {
      console.log(message);
    }
  } finally {
    await browser.close();
  }
  ```
</CodeGroup>

Pass the driver instance itself as the `tools` entry. The runner never closes the toolset, so one instance can serve several runs. Close it when you’re done.

The example’s client calls the Claude API. For another platform listed under [API support](https://platform.claude.com/docs/en/agents-and-tools/tool-use/browser-use-sdk#availability-feature-support), create that platform’s SDK client instead. Each platform’s page shows its client.

To write your own driver, see [Implement a driver](https://platform.claude.com/docs/en/agents-and-tools/tool-use/browser-use-sdk#implement-a-driver).

## Partner integrations

Browser Use, Browserbase, Daytona, and E2B publish their own drivers for the SDK toolsets.

<CardGroup cols={2}>
  <Card id="browser-use" title="Browser Use" image="https://platform.claude.com/docs/images/partner-logos/browser-use.svg" imageDark="https://platform.claude.com/docs/images/partner-logos/browser-use-dark.svg" href="https://docs.browser-use.com/open-source/customize/integrations/toolsets-for-claude">
    Browser Use driver for the browser toolset.
  </Card>

  <Card id="browserbase" title="Browserbase" image="https://platform.claude.com/docs/images/partner-logos/browserbase.svg" imageDark="https://platform.claude.com/docs/images/partner-logos/browserbase-dark.svg" href="https://docs.stagehand.dev/v4/integrations/agent-frameworks/claude-cua-toolset-quickstart">
    Browserbase Stagehand driver for the browser toolset.
  </Card>

  <Card id="daytona" title="Daytona" image="https://platform.claude.com/docs/images/partner-logos/daytona.svg" imageDark="https://platform.claude.com/docs/images/partner-logos/daytona-dark.svg" href="https://www.daytona.io/docs/en/guides/claude/claude-draws-daytona-sandbox/">
    Daytona driver for the computer toolset.
  </Card>

  <Card id="e2-b" title="E2B" image="https://platform.claude.com/docs/images/partner-logos/e2b.svg" imageDark="https://platform.claude.com/docs/images/partner-logos/e2b-dark.svg" href="https://docs.e2b.dev/agents/claude-toolsets">
    E2B drivers for the browser and computer toolsets.
  </Card>
</CardGroup>

Partner code is also available on GitHub: the [Browser Use quickstart](https://github.com/browser-use/browser-use/tree/main/examples/integrations/toolsets-for-claude), the [Browserbase toolset](https://github.com/browserbase/claude-cua-toolset), and the [E2B example](https://github.com/e2b-dev/e2b-cookbook/tree/main/examples/anthropic-computer-use-orangehrm-js).

<Warning>
  Do these two things before you run a driver against anything but a throwaway browser:

  * [Write a URL policy](https://platform.claude.com/docs/en/agents-and-tools/tool-use/browser-use-sdk#write-a-url-policy). Without one, the SDK checks no URL. For a browser that a provider hosts, also read [Remote and hosted browsers](https://platform.claude.com/docs/en/agents-and-tools/tool-use/browser-use-sdk#remote-and-hosted-browsers).
  * Use a browser profile that isn’t signed in to any account whose data or actions you wouldn’t hand to Claude. See [Isolate the browser host](https://platform.claude.com/docs/en/agents-and-tools/tool-use/browser-use-sdk#isolate-the-browser-host).

  [Run the toolset safely](https://platform.claude.com/docs/en/agents-and-tools/tool-use/browser-use-sdk#run-the-toolset-safely) covers the rest.
</Warning>

## Customize a driver

The examples in this section use `MyBrowser`, the driver from the [advanced example](https://platform.claude.com/docs/en/agents-and-tools/tool-use/browser-use-sdk#quick-start) later on this page.

### Enable or disable members

`configs` takes the per-member settings described under [Configure the toolset](https://platform.claude.com/docs/en/agents-and-tools/tool-use/browser-use-tool#configure-the-toolset). List only the members you change:

<CodeGroup exclude="shell:cURL, shell:CLI, csharp, go, java, php, ruby">
  ```python Python
  # A MyBrowser that also implements read_console
  browser = MyBrowser(
      backend, configs={"read_console": {"enabled": True}, "navigate": {"enabled": False}}
  )
  ```

  ```typescript TypeScript
  // A MyBrowser that also implements read_console
  const browser = new MyBrowser(backend, {
    configs: { read_console: { enabled: true }, navigate: { enabled: false } }
  });
  ```
</CodeGroup>

The SDK refuses a call to a disabled member before your code runs. Enabling a member your class doesn’t implement is a configuration error, unless the class overrides `execute`.

### Add before and after hooks

Override `execute` and call the parent’s `execute`. Code before that call runs after the [URL policy](https://platform.claude.com/docs/en/agents-and-tools/tool-use/browser-use-sdk#write-a-url-policy), the [file policy](https://platform.claude.com/docs/en/agents-and-tools/tool-use/browser-use-sdk#confine-uploads-and-downloads), and [`confirm`](https://platform.claude.com/docs/en/agents-and-tools/tool-use/browser-use-sdk#gate-consequential-members), and it can change the input. The SDK doesn’t check the changed input again. Code after the call receives the result, and it can change the result. Raise `ToolError` (throw it in TypeScript) to refuse the call.

Overriding `execute` changes which members Claude is offered. The SDK counts every member as implemented, so Claude is offered every member that’s on by default. The `MyBrowser` in the [advanced example](https://platform.claude.com/docs/en/agents-and-tools/tool-use/browser-use-sdk#quick-start) serves three members, so the following `TracedBrowser` offers Claude members it can’t serve. Turn those members off with `configs` before you use it.

<CodeGroup exclude="shell:cURL, shell:CLI, csharp, go, java, php, ruby">
  ```python Python
  import time


  class TracedBrowser(MyBrowser):
      def execute(self, context, name, input):
          started = time.monotonic()
          result = super().execute(context, name, input)
          elapsed_ms = (time.monotonic() - started) * 1000
          call_id = context.tool_use.id if context.tool_use else "-"
          log.info("%s %s %.0fms", call_id, name, elapsed_ms)
          return redact(result) if name == "get_page_text" else result
  ```

  ```typescript TypeScript
  import type { BetaToolsetCallContext } from "@anthropic-ai/sdk/helpers/beta/toolsets";
  import type {
    BetaBrowserMemberInput,
    BetaBrowserMemberName
  } from "@anthropic-ai/sdk/resources/beta";

  class TracedBrowser extends MyBrowser {
    protected override async execute(
      ctx: BetaToolsetCallContext,
      name: BetaBrowserMemberName,
      input: BetaBrowserMemberInput
    ) {
      const started = performance.now();
      const result = await super.execute(ctx, name, input);
      log.info(`${ctx.toolUse?.id ?? "-"} ${name} ${Math.round(performance.now() - started)}ms`);
      return name === "get_page_text" ? redact(result as string) : result;
    }
  }
  ```
</CodeGroup>

## Implement a driver

A driver is your subclass of `BetaAbstractBrowserToolset20260801`. In it, override the members your browser supports. A member you don’t implement is sent to the API as disabled. If Claude calls it anyway, the SDK returns an error, and the run continues. Overriding `execute` changes which members are sent as disabled ([Add before and after hooks](https://platform.claude.com/docs/en/agents-and-tools/tool-use/browser-use-sdk#add-before-and-after-hooks)). Each member receives the call context and the member’s input as a typed object, such as `BetaBrowserNavigateInput`. The input types come from `anthropic.types.beta` (typescript: `@anthropic-ai/sdk/resources/beta`). [Member tools](https://platform.claude.com/docs/en/agents-and-tools/tool-use/browser-use-tool#member-tools) lists each input’s fields.

In TypeScript, spell the `type` member `type_`, and write members as methods, not arrow-function fields, because the SDK finds them on the prototype.

### Return results

What a member returns determines what Claude reads. A successful result ends with a `browser_state` block built from your state report. An error result carries no block.

| Member | Returns | Claude reads |
| ----- | ----- | ----- |
| `screenshot`, `zoom` | `BetaScreenshotResult` | One image block |
| `navigate` | `BetaBrowserNavigateResult` | `Navigated to {url} — {title} (HTTP {status})` |
| `new_tab`, `switch_tab`, `list_tabs`, `close_tab` | A tab entry (`new_tab`, `switch_tab`), a list of tab entries (`list_tabs`), or nothing (`close_tab`) | The `browser_state` block alone |
| `read_page`, `get_page_text`, `find`, `read_console`, `read_network`, `javascript_exec` | A string | The string, or `(empty)` for an empty string |
| Every other member | Nothing, or one line of text | A short confirmation, such as `Clicked.`, then the returned line in a text block of its own |

### Report browser state

The SDK calls `_browser_state` (typescript: `browserState`) after each call that returns a result, including refused and failed calls. Return every open tab, and what changed since the last report:

* Opened tabs and download events
* A `BetaNavigationRefused` for each navigation your [request hook](https://platform.claude.com/docs/en/agents-and-tools/tool-use/browser-use-sdk#intercept-requests-in-the-driver) blocked
* A `BetaDialogDismissed` for each native dialog your driver dismissed

Put all of these in `state_changes`. A refused navigation is `anthropic.tools.browser.BetaNavigationRefused()` (typescript: `{ type: "navigation_refused" }`), and a dismissed dialog is `anthropic.tools.browser.BetaDialogDismissed(kind=..., message=...)` (typescript: `{ type: "dialog_dismissed", kind, message }`).

The last two aren’t API state changes. The SDK reports them to Claude as text outside the `browser_state` block: one line for all refused navigations, which doesn’t include a URL, and a line for each of the first three dismissed dialogs, then a count of any others.

When any tab is open, exactly one must be active. Every member that takes a `tab_id` must act on the tab it names. The API’s limits on the report are listed under [Track tabs with `browser_state`](https://platform.claude.com/docs/en/agents-and-tools/tool-use/browser-use-tool#track-tabs-and-page-state).

Claude reads each tab’s URL, each download’s URL, and the URL that your `navigate` returns, as your driver wrote them. The SDK doesn’t parse these URLs. It turns line breaks and other control characters into spaces, trims the ends, and cuts each URL at 4,096 characters. So a `data:` URL’s contents, a `file:` URL’s path, and a username or password in a URL all reach Claude.

### Handle errors

| Raised by a member or the SDK | Claude reads | The run |
| ----- | ----- | ----- |
| `ToolError` | Its message, as an error result | Continues |
| `ToolsetUsageError` | Nothing | Stops |
| Any other exception | `ClassName: message` (typescript: `Error: message`), as an error result | Continues |

The SDK raises `ToolsetUsageError` for a configuration error, a misuse of the SDK during a call, or a call after `close`. It also raises one when `_browser_state` (typescript: `browserState`) raises any exception, even a `ToolError`. The tool runner and `tool_result` (typescript: `toolResult`) don’t catch it, so it reaches their caller.

The SDK doesn’t hide local paths in a member’s error text, in the line an action such as `left_click` returns, in a failed download’s error, or in a dismissed dialog’s message.

A `ToolError` from your URL policy, file policy, or `confirm` callable reaches Claude as written, so leave local paths out of its text. Catch exceptions in your members, and raise `ToolError` (throw it in TypeScript) with your own text.

### Start calls while the response streams

By default, the tool runner runs a turn’s calls after Claude’s response ends. With early start, it can start a browser or computer call while the response is still streaming.

To turn it on, pass `stream=True` (typescript: `stream: true`) and `run_tools_eagerly=True` (typescript: `runToolsEagerly: true`) to the tool runner, as the [advanced example](https://platform.claude.com/docs/en/agents-and-tools/tool-use/browser-use-sdk#quick-start) does. With `stream`, each pass through your loop over the runner gives you a stream instead of a message.

Early start changes when a call can start, not how the toolset runs it:

* **The checks still run first:** The SDK calls your URL policy, your file policy, and `confirm` before a call runs. With early start, it can call `confirm` while the response is still streaming.
* **Calls still run one at a time:** A toolset runs its calls in the order Claude wrote them. A failed call still stops that toolset’s later calls in the turn.
* **A call that has started can’t be taken back:** If the response is then cut off, for example at `max_tokens`, or your loop stops early, the action still occurs, and Claude never reads its result.

### Run without the tool runner

Pass `browser` (typescript: `browser.toJSON()`) in `tools`, and answer each member call with `tool_result` (typescript: `toolResult`). The browser use tool requires you to stop at the first failed call ([Batch actions](https://platform.claude.com/docs/en/agents-and-tools/tool-use/browser-use-tool#batch-actions)).

This loop uses `MyBrowser` and the URL policy from the [advanced example](https://platform.claude.com/docs/en/agents-and-tools/tool-use/browser-use-sdk#quick-start). After a failed call, it answers the turn’s later calls without running them:

<CodeGroup exclude="shell:cURL, shell:CLI, csharp, go, java, php, ruby">
  ```python Python
  from anthropic.types.beta import BetaMessageParam, BetaToolResultBlockParam

  NOT_EXECUTED = "Not executed: an earlier action in this turn failed."
  MAX_TURNS = 10

  with MyBrowser(backend, url_policy=url_policy) as browser:
      messages: list[BetaMessageParam] = [{"role": "user", "content": "Open example.com"}]
      for _ in range(MAX_TURNS):
          response = client.beta.messages.create(
              model="claude-opus-5-6",
              max_tokens=1024,
              tools=[browser],
              messages=messages,
          )
          messages.append({"role": "assistant", "content": response.content})
          calls = [
              block
              for block in response.content
              if block.type == "tool_use" and block.toolset_name == browser.toolset_name
          ]
          if not calls:
              break
          results: list[BetaToolResultBlockParam] = []
          failed = False
          for call in calls:
              if failed:
                  # After a failed call, the rest of the turn is answered, not run.
                  results.append(
                      {
                          "type": "tool_result",
                          "tool_use_id": call.id,
                          "toolset_name": call.toolset_name,
                          "content": NOT_EXECUTED,
                          "is_error": True,
                      }
                  )
                  continue
              result = browser.tool_result(call)
              failed = bool(result.get("is_error"))
              results.append(result)
          messages.append({"role": "user", "content": results})
  ```

  ```typescript TypeScript
  const NOT_EXECUTED = "Not executed: an earlier action in this turn failed.";
  const MAX_TURNS = 10;

  const browser = new MyBrowser(backend, { urlPolicy });
  try {
    const messages: Anthropic.Beta.BetaMessageParam[] = [
      { role: "user", content: "Open example.com" }
    ];
    for (let turn = 0; turn < MAX_TURNS; turn++) {
      const response = await client.beta.messages.create({
        model: "claude-opus-5-6",
        max_tokens: 1024,
        tools: [browser.toJSON()],
        messages
      });
      messages.push({ role: "assistant", content: response.content });
      const calls = response.content.filter(
        (block): block is Anthropic.Beta.BetaToolUseBlock =>
          block.type === "tool_use" && block.toolset_name === browser.toolsetName
      );
      if (calls.length === 0) {
        break;
      }
      const results: Anthropic.Beta.BetaToolResultBlockParam[] = [];
      let failed = false;
      for (const call of calls) {
        if (failed) {
          // After a failed call, the rest of the turn is answered, not run.
          results.push({
            type: "tool_result",
            tool_use_id: call.id,
            toolset_name: call.toolset_name,
            content: NOT_EXECUTED,
            is_error: true
          });
          continue;
        }
        const result = await browser.toolResult(call);
        failed = result.is_error === true;
        results.push(result);
      }
      messages.push({ role: "user", content: results });
    }
  } finally {
    await browser.close();
  }
  ```
</CodeGroup>

Each answer to a skipped call carries `is_error`, the call’s `toolset_name`, and the exact text that [Batch actions](https://platform.claude.com/docs/en/agents-and-tools/tool-use/browser-use-tool#batch-actions) requires. The tool runner sends the same answer.

## Advanced example: write your own driver

This example puts the main parts of [Implement a driver](https://platform.claude.com/docs/en/agents-and-tools/tool-use/browser-use-sdk#implement-a-driver) into one driver, `MyBrowser`, and runs it with the tool runner and [early start](https://platform.claude.com/docs/en/agents-and-tools/tool-use/browser-use-sdk#start-calls-while-the-response-streams). `MyBrowser` implements `navigate`, `screenshot`, and `left_click`, plus `_browser_state` (typescript: `browserState`), the state report that every driver needs.

`backend` stands for your own wrapper around a browser automation library, such as Playwright. The URL policy is an example. [Write a URL policy](https://platform.claude.com/docs/en/agents-and-tools/tool-use/browser-use-sdk#write-a-url-policy) explains it.

<CodeGroup exclude="shell:cURL, shell:CLI, csharp, go, java, php, ruby">
  ```python Python
  import re
  from urllib.parse import urlsplit

  from anthropic import Anthropic
  from anthropic.tools import ToolError
  from anthropic.tools.browser import (
      BetaAbstractBrowserToolset20260801,
      BetaBrowserNavigateResult,
      BetaBrowserState,
      BetaScreenshotResult,
      BetaToolsetCallContext,
      BetaURLContext,
  )
  from anthropic.types.beta import (
      BetaBrowserLeftClickInput,
      BetaBrowserNavigateInput,
      BetaBrowserScreenshotInput,
      BetaBrowserStateTabEntryParam,
  )


  class MyBrowser(BetaAbstractBrowserToolset20260801):
      def __init__(self, backend, **options):
          super().__init__(**options)
          self.backend = backend

      def _browser_state(self, context: BetaToolsetCallContext) -> BetaBrowserState:
          return BetaBrowserState(
              tabs=[
                  BetaBrowserStateTabEntryParam(
                      tab_id=tab.id,
                      title=tab.title,
                      url=tab.url,
                      active=tab.id == self.backend.active,
                  )
                  for tab in self.backend.tabs()
              ],
              state_changes=self.backend.drain_changes(),
          )

      def navigate(
          self, context: BetaToolsetCallContext, input: BetaBrowserNavigateInput
      ) -> BetaBrowserNavigateResult:
          # input.url is "back", "forward", "reload", or a URL that your URL policy
          # allowed, as Claude wrote it. Like is_allowed, backend.goto adds https://
          # to a URL that doesn't start with a scheme.
          page = self.backend.goto(input.url, input.tab_id)
          return BetaBrowserNavigateResult(
              url=page.url, status=page.status, title=page.title
          )

      def screenshot(
          self, context: BetaToolsetCallContext, input: BetaBrowserScreenshotInput
      ) -> BetaScreenshotResult:
          data = self.backend.png_base64(input.tab_id)
          return BetaScreenshotResult(data=data, media_type="image/png")

      def left_click(
          self, context: BetaToolsetCallContext, input: BetaBrowserLeftClickInput
      ) -> None:
          # Nothing to return: Claude reads "Clicked."
          self.backend.click(input.target, input.tab_id)

      def close(self) -> None:
          super().close()  # first, so no call is still using the browser when it closes
          if not self.backend.closed:
              self.backend.close()


  ALLOWED_HOSTS = ("example.com", "iana.org")
  SCHEME_PREFIX = re.compile(r"[a-z][a-z0-9+.-]*:", re.IGNORECASE)


  def is_allowed(url: str) -> bool:
      # An example, not a production policy. See "Write a URL policy".
      if url.lower() == "about:blank":
          return True
      with_scheme = url if SCHEME_PREFIX.match(url) else f"https://{url}"
      # A browser reads "\" as "/" in a web URL.
      try:
          parts = urlsplit(with_scheme.replace("\\", "/"))
      except ValueError:
          return False
      host = parts.hostname or ""
      listed = any(host == name or host.endswith(f".{name}") for name in ALLOWED_HOSTS)
      return parts.scheme in ("http", "https") and listed


  def url_policy(context: BetaURLContext, url: str) -> None:
      if not is_allowed(url):
          raise ToolError(f"blocked: {url} is not on an allowed host")


  client = Anthropic()
  with MyBrowser(backend, url_policy=url_policy) as browser:
      runner = client.beta.messages.tool_runner(
          model="claude-opus-5-6",
          max_tokens=1024,
          tools=[browser],
          messages=[
              {
                  "role": "user",
                  "content": "Open example.com and tell me the page heading.",
              }
          ],
          stream=True,
          run_tools_eagerly=True,  # so a call can start before the response ends
      )
      for stream in runner:
          print(stream.get_final_message())
  ```

  ```typescript TypeScript
  import Anthropic from "@anthropic-ai/sdk";
  import {
    BetaAbstractBrowserToolset20260801,
    type BetaBrowserNavigateResult,
    type BetaBrowserToolsetOptions,
    type BetaScreenshotResult,
    type BetaToolsetCallContext,
    type BetaURLContext,
    ToolError
  } from "@anthropic-ai/sdk/helpers/beta/toolsets";
  import type {
    BetaBrowserLeftClickInput,
    BetaBrowserNavigateInput,
    BetaBrowserScreenshotInput
  } from "@anthropic-ai/sdk/resources/beta";

  class MyBrowser extends BetaAbstractBrowserToolset20260801 {
    constructor(
      private backend: Backend,
      options: Omit<BetaBrowserToolsetOptions, "browserState"> = {}
    ) {
      super({
        ...options,
        // Required: every open tab, and what changed since the last report.
        browserState: () => ({
          tabs: backend.tabs().map((tab) => ({
            tab_id: tab.id,
            title: tab.title,
            url: tab.url,
            active: tab.id === backend.active
          })),
          state_changes: backend.drainChanges()
        })
      });
    }

    protected override async navigate(
      ctx: BetaToolsetCallContext,
      input: BetaBrowserNavigateInput
    ): Promise<BetaBrowserNavigateResult> {
      // input.url is "back", "forward", "reload", or a URL that your URL policy
      // allowed, as Claude wrote it. Like isAllowed, backend.goto adds https:// to
      // a URL that doesn't start with a scheme.
      const page = await this.backend.goto(input.url, input.tab_id);
      return { url: page.url, status: page.status, title: page.title };
    }

    protected override async screenshot(
      ctx: BetaToolsetCallContext,
      input: BetaBrowserScreenshotInput
    ): Promise<BetaScreenshotResult> {
      return { data: await this.backend.pngBase64(input.tab_id), mediaType: "image/png" };
    }

    protected override async left_click(
      ctx: BetaToolsetCallContext,
      input: BetaBrowserLeftClickInput
    ): Promise<void> {
      // Nothing to return: Claude reads "Clicked."
      await this.backend.click(input.target, input.tab_id);
    }

    override async close(): Promise<void> {
      await super.close(); // first, so no call is still using the browser when it closes
      if (!this.backend.closed) {
        await this.backend.close();
      }
    }
  }

  const ALLOWED_HOSTS = ["example.com", "iana.org"];
  const SCHEME_PREFIX = /^[a-z][a-z0-9+.-]*:/i;

  // An example, not a production policy. See "Write a URL policy".
  function isAllowed(url: string): boolean {
    if (url.toLowerCase() === "about:blank") {
      return true;
    }
    const withScheme = SCHEME_PREFIX.test(url) ? url : `https://${url}`;
    // A browser reads "\" as "/" in a web URL.
    const parsed = URL.parse(withScheme.replaceAll("\\", "/"));
    const host = parsed?.hostname ?? "";
    const listed = ALLOWED_HOSTS.some((name) => host === name || host.endsWith(`.${name}`));
    return (parsed?.protocol === "http:" || parsed?.protocol === "https:") && listed;
  }

  function urlPolicy(ctx: BetaURLContext, url: string): void {
    if (!isAllowed(url)) {
      throw new ToolError(`blocked: ${url} is not on an allowed host`);
    }
  }

  const client = new Anthropic();
  const browser = new MyBrowser(backend, { urlPolicy });
  try {
    const runner = client.beta.messages.toolRunner({
      model: "claude-opus-5-6",
      max_tokens: 1024,
      tools: [browser],
      messages: [{ role: "user", content: "Open example.com and tell me the page heading." }],
      stream: true,
      runToolsEagerly: true // so a call can start before the response ends
    });
    for await (const stream of runner) {
      console.log(await stream.finalMessage());
    }
  } finally {
    await browser.close();
  }
  ```
</CodeGroup>

## Run the toolset safely

Claude’s next action depends on the pages it reads. A page, or text injected into one, can attempt to reach internal services or pull files off the host. It can also attempt to trigger actions with real effects. Before you run a driver against anything but a throwaway browser, take these six steps:

1. [Write a URL policy](https://platform.claude.com/docs/en/agents-and-tools/tool-use/browser-use-sdk#write-a-url-policy) that refuses every `navigate` URL the task doesn’t need.
2. [Intercept requests in the driver](https://platform.claude.com/docs/en/agents-and-tools/tool-use/browser-use-sdk#intercept-requests-in-the-driver), and check each request with the same rules.
3. [Put egress policy on the container](https://platform.claude.com/docs/en/agents-and-tools/tool-use/browser-use-sdk#put-egress-policy-on-the-container), so the network blocks what the driver can’t see.
4. [Confine uploads and downloads](https://platform.claude.com/docs/en/agents-and-tools/tool-use/browser-use-sdk#confine-uploads-and-downloads), or leave uploads off.
5. [Gate consequential members](https://platform.claude.com/docs/en/agents-and-tools/tool-use/browser-use-sdk#gate-consequential-members) with `confirm`.
6. [Isolate the browser host](https://platform.claude.com/docs/en/agents-and-tools/tool-use/browser-use-sdk#isolate-the-browser-host) in a dedicated container or VM for each session.

The SDK applies steps 1, 4, and 5 through the policies and the callable you pass. Steps 2, 3, and 6 are up to your driver and your deployment. The precautions under [Security considerations](https://platform.claude.com/docs/en/agents-and-tools/tool-use/browser-use-tool#security-considerations) apply as well.

### Write a URL policy

<Warning>
  Without a URL policy, the SDK checks no URL, and the API doesn’t filter the URLs Claude opens. Even with a policy, a link Claude clicks or a redirect can take the browser to loopback (`localhost`, `127.0.0.1`), to link-local addresses such as the cloud metadata address `169.254.169.254`, and to private network ranges. [Egress rules on the container](https://platform.claude.com/docs/en/agents-and-tools/tool-use/browser-use-sdk#put-egress-policy-on-the-container) can block the link-local and private addresses. Rules enforced outside the container can’t block loopback.

  The SDK doesn’t check a URL’s scheme, so your driver must refuse every scheme that you don’t intend it to open, such as `javascript:`, `view-source:`, `data:`, and `file:`. Most drivers need only `http` and `https`. The example policy later in this section allows only `http` and `https` URLs, plus `about:blank`.

  A `file:` URL lets Claude read files on the browser host. A `javascript:` URL runs script in the current page, even when `javascript_exec` is off. Egress rules don’t stop either one.
</Warning>

A URL policy is a function that you pass as `url_policy` (typescript: `urlPolicy`). You write the policy, and you’re responsible for making it ready for production. Before your `navigate` runs, the SDK calls the policy with the call’s context and the URL as Claude wrote it.

Return nothing to allow the URL. To refuse it, raise `ToolError` (throw it in TypeScript). Claude reads the error’s message, and `navigate` doesn’t run. The policy checks only the URL in each `navigate` call. It isn’t a network control.

This is the policy from the [advanced example](https://platform.claude.com/docs/en/agents-and-tools/tool-use/browser-use-sdk#quick-start). It allows `about:blank`, plus two sites and their subdomains over `http` and `https`:

<CodeGroup exclude="shell:cURL, shell:CLI, csharp, go, java, php, ruby">
  ```python Python
  import re
  from urllib.parse import urlsplit

  from anthropic.tools import ToolError
  from anthropic.tools.browser import BetaURLContext

  ALLOWED_HOSTS = ("example.com", "iana.org")
  SCHEME_PREFIX = re.compile(r"[a-z][a-z0-9+.-]*:", re.IGNORECASE)


  def is_allowed(url: str) -> bool:
      # An example, not a production policy.
      if url.lower() == "about:blank":
          return True
      with_scheme = url if SCHEME_PREFIX.match(url) else f"https://{url}"
      # A browser reads "\" as "/" in a web URL.
      try:
          parts = urlsplit(with_scheme.replace("\\", "/"))
      except ValueError:
          return False
      host = parts.hostname or ""
      listed = any(host == name or host.endswith(f".{name}") for name in ALLOWED_HOSTS)
      return parts.scheme in ("http", "https") and listed


  def url_policy(context: BetaURLContext, url: str) -> None:
      if not is_allowed(url):
          raise ToolError(f"blocked: {url} is not on an allowed host")


  browser = MyBrowser(backend, url_policy=url_policy)
  ```

  ```typescript TypeScript
  import { type BetaURLContext, ToolError } from "@anthropic-ai/sdk/helpers/beta/toolsets";

  const ALLOWED_HOSTS = ["example.com", "iana.org"];
  const SCHEME_PREFIX = /^[a-z][a-z0-9+.-]*:/i;

  // An example, not a production policy.
  function isAllowed(url: string): boolean {
    if (url.toLowerCase() === "about:blank") {
      return true;
    }
    const withScheme = SCHEME_PREFIX.test(url) ? url : `https://${url}`;
    // A browser reads "\" as "/" in a web URL.
    const parsed = URL.parse(withScheme.replaceAll("\\", "/"));
    const host = parsed?.hostname ?? "";
    const listed = ALLOWED_HOSTS.some((name) => host === name || host.endsWith(`.${name}`));
    return (parsed?.protocol === "http:" || parsed?.protocol === "https:") && listed;
  }

  function urlPolicy(ctx: BetaURLContext, url: string): void {
    if (!isAllowed(url)) {
      throw new ToolError(`blocked: ${url} is not on an allowed host`);
    }
  }

  const browser = new MyBrowser(backend, { urlPolicy });
  ```
</CodeGroup>

The SDK calls the policy only for `navigate`, and not for `"back"`, `"forward"`, or `"reload"`. Claude can leave out the scheme, as in `example.com`, so before it reads the host, the example adds `https://` to a URL that doesn’t start with a scheme. Your `navigate` gets the URL as Claude wrote it. Add the scheme there with the same test, so that the browser opens the URL your policy checked.

The example isn’t production grade. A production policy needs much more, in areas such as these:

* Links Claude clicks, forms it submits, redirects, and the requests a page makes on its own. Only your driver sees them. See [Intercept requests in the driver](https://platform.claude.com/docs/en/agents-and-tools/tool-use/browser-use-sdk#intercept-requests-in-the-driver).
* Hostnames and URLs that come from page content, which an attacker can choose.
* Parsing each URL the way the browser does, not finding the hostname with a plain string split.
* URL schemes. The SDK doesn’t check them, so refuse every scheme that you don’t intend your driver to open.
* Egress rules on the container, for what no URL check can see. See [Put egress policy on the container](https://platform.claude.com/docs/en/agents-and-tools/tool-use/browser-use-sdk#put-egress-policy-on-the-container).

If you pass `url_policy=None` (typescript: `urlPolicy: null`), the SDK refuses every `navigate` to a URL, so a `None` (typescript: `null`) read from your configuration can’t leave URLs unchecked by accident. In TypeScript, `undefined` leaves the option unset, the same as not passing it.

### Intercept requests in the driver

The URL policy checks only the URL in a `navigate` call. A link Claude clicks, a form it submits, a redirect, or an image or script on an allowed page can still reach a host the policy would refuse. Use [egress rules](https://platform.claude.com/docs/en/agents-and-tools/tool-use/browser-use-sdk#put-egress-policy-on-the-container) to block those hosts.

A driver with request interception can also check those requests in its request hook, the function your automation library calls before each request. Call the function that your policy uses, so that you write the rules once:

<CodeGroup exclude="shell:cURL, shell:CLI, csharp, go, java, php, ruby">
  ```python Python
  class MyBrowser(BetaAbstractBrowserToolset20260801):
      ...

      # Registered on a Playwright browser context with context.route("**/*", self._guard)
      def _guard(self, route):
          # is_allowed is the function from "Write a URL policy"
          if not is_allowed(route.request.url):
              return route.abort("blockedbyclient")
          route.continue_()
  ```

  ```typescript TypeScript
  // In the driver class, on a Playwright browser context.
  // isAllowed is the function from "Write a URL policy".
  await context.route("**/*", (route) =>
    isAllowed(route.request().url()) ? route.continue() : route.abort("blockedbyclient")
  );
  ```
</CodeGroup>

A request hook like this one doesn’t see WebSocket handshakes, service-worker requests, or redirect hops. Block service workers. Check WebSocket handshakes and redirect hops with a hook that sees them. The example policy refuses `ws://` and `wss://` URLs, so change `ws://` to `http://` and `wss://` to `https://` before you pass a WebSocket URL to `is_allowed()` (typescript: `isAllowed()`).

### Put egress policy on the container

Interception can’t see every request the browser makes, and the URL policy doesn’t see where a name resolves. An egress policy that the container’s network enforces covers both:

* Block link-local and private address ranges in IPv4 and IPv6. That includes the cloud metadata address `169.254.169.254`.
* Allow outbound connections only to the hosts the task needs. If your rules match IP addresses, resolve the hostnames you allow when the container starts.
* Allow DNS only to the container’s resolver.

Rules enforced outside the browser’s container, such as a Kubernetes NetworkPolicy or a cloud firewall, don’t see loopback inside it. With only those rules, a page can reach anything listening there, including a DevTools port, which shows a list of the browser’s open tabs and the address that controls each one.

### Confine uploads and downloads

`file_upload` is off by default. With no `file_policy` (typescript: `filePolicy`), the SDK refuses every upload that gives a path or a [document ID](https://platform.claude.com/docs/en/agents-and-tools/tool-use/browser-use-tool#upload-files). To enable uploads, pass a `BetaLocalFilePolicy` (typescript: `BetaNodeFilePolicy`) with one upload directory that holds only the task’s files:

<CodeGroup exclude="shell:cURL, shell:CLI, csharp, go, java, php, ruby">
  ```python Python
  from anthropic.tools.browser import BetaLocalFilePolicy

  # A MyBrowser that also implements file_upload
  browser = MyBrowser(
      backend,
      configs={"file_upload": {"enabled": True}},
      confirm=make_confirm(),  # required for file_upload; see Gate consequential members
      url_policy=url_policy,
      file_policy=BetaLocalFilePolicy(
          upload_roots=["/task/uploads"],
          download_dir="/task/downloads",
          expose_download_paths=False,
      ),
  )
  ```

  ```typescript TypeScript
  import { BetaNodeFilePolicy } from "@anthropic-ai/sdk/helpers/beta/toolsets/node";

  // A MyBrowser that also implements file_upload
  const browser = new MyBrowser(backend, {
    configs: { file_upload: { enabled: true } },
    confirm: makeConfirm(), // required for file_upload; see Gate consequential members
    urlPolicy,
    filePolicy: new BetaNodeFilePolicy({
      uploadRoots: ["/task/uploads"],
      downloadDir: "/task/downloads",
      exposeDownloadPaths: false
    })
  });
  ```
</CodeGroup>

The SDK resolves each upload path, following symlinks, and refuses any path outside the upload roots. The file policy raises a configuration error for a download directory that is an upload root, is inside one, or contains one. That check can miss a symlink, so don’t let one make the download directory the same as an upload root, or put one inside the other. The SDK includes a download’s `path` in the state report only when `expose_download_paths` (typescript: `exposeDownloadPaths`) is true and the file is inside the download directory.

The shipped file policy checks paths on the filesystem of the process that runs the SDK. It protects only a browser that shares that filesystem. For a remote browser, follow [Remote and hosted browsers](https://platform.claude.com/docs/en/agents-and-tools/tool-use/browser-use-sdk#remote-and-hosted-browsers) instead.

Set up downloads this way:

* Create the download directory yourself with mode `0700`, and mount it `noexec,nosuid,nodev`.
* Keep the directory out of reach of other tools that Claude can call, such as a shell or a file tool.
* In a `download_failed` state change, write `error` as a fixed phrase. An exception’s text can contain the path or the URL.
* Don’t read a downloaded file into the conversation, or run it, until a person decides to.

### Gate consequential members

`javascript_exec` and `file_upload` are off by default. If you enable either one without a `confirm` callable, the constructor raises a configuration error. With a `confirm` callable, the SDK calls it before every call that’s about to run. Without one, nothing is asked. In TypeScript, `confirm: null` doesn’t raise the configuration error, and the SDK refuses every call to any member.

Return `True` (typescript: `true`) to run the call, or `False` (typescript: `false`) to refuse it. When your callable asks a person, show them the member, the page’s URL, and the call’s input. First, escape every character outside printable ASCII in the URL and the input, because both can carry text from the page.

This example asks about the two gated members through your own `ask_user()` (typescript: `askUser()`) function, and approves the rest:

<CodeGroup exclude="shell:cURL, shell:CLI, csharp, go, java, php, ruby">
  ```python Python
  import json
  from collections.abc import Callable
  from urllib.parse import urlsplit

  from anthropic.tools.browser import BetaConfirmContext

  GATED = {"javascript_exec", "file_upload"}


  def shown(value: object) -> str:
      """A value as JSON, with every character outside printable ASCII escaped."""
      return json.dumps(value, ensure_ascii=True, indent=2)


  def make_confirm() -> Callable[[BetaConfirmContext], bool]:
      granted: set[tuple[str, str, str]] = set()

      def confirm(context: BetaConfirmContext) -> bool:
          name = context.member
          if name not in GATED:
              return True
          detail = shown(context.input.to_dict())
          page = context.tab_url
          where = shown(page) if page else "a tab with no URL"
          question = f"Allow {name} on {where}?\n{detail}"
          if page is None or urlsplit(page).scheme not in ("http", "https"):
              return ask_user(question)  # no web origin: ask every time
          # An approval covers only this exact input on this page.
          key = (name, page, detail)
          if key not in granted and ask_user(question):
              granted.add(key)
          return key in granted

      return confirm


  # A MyBrowser that also implements javascript_exec and file_upload
  # file_upload also needs the file_policy from "Confine uploads and downloads"
  browser = MyBrowser(
      backend,
      configs={"javascript_exec": {"enabled": True}, "file_upload": {"enabled": True}},
      confirm=make_confirm(),
      url_policy=url_policy,
  )
  ```

  ```typescript TypeScript
  import type { BetaConfirmContext } from "@anthropic-ai/sdk/helpers/beta/toolsets";

  const GATED = new Set(["javascript_exec", "file_upload"]);

  /** A value as JSON, with every character outside printable ASCII escaped. */
  const shown = (value: unknown): string =>
    JSON.stringify(value, null, 2).replace(
      /[^\n\x20-\x7e]/g,
      (match) => `\\u${match.charCodeAt(0).toString(16).padStart(4, "0")}`
    );

  const makeConfirm = () => {
    const granted = new Set<string>();
    return async (ctx: BetaConfirmContext): Promise<boolean> => {
      const name = ctx.member;
      if (!GATED.has(name)) {
        return true;
      }
      const detail = shown(ctx.input);
      const page = ctx.tabURL;
      const where = page ? shown(page) : "a tab with no URL";
      const question = `Allow ${name} on ${where}?\n${detail}`;
      const scheme = page === undefined ? undefined : URL.parse(page)?.protocol;
      if (scheme !== "http:" && scheme !== "https:") {
        return askUser(question); // no web origin: ask every time
      }
      // An approval covers only this exact input on this page.
      const key = `${name} ${page} ${detail}`;
      if (!granted.has(key) && (await askUser(question))) {
        granted.add(key);
      }
      return granted.has(key);
    };
  };

  // A MyBrowser that also implements javascript_exec and file_upload
  // file_upload also needs the filePolicy from "Confine uploads and downloads"
  const browser = new MyBrowser(backend, {
    configs: { javascript_exec: { enabled: true }, file_upload: { enabled: true } },
    confirm: makeConfirm(),
    urlPolicy
  });
  ```
</CodeGroup>

Each call to `make_confirm()` (typescript: `makeConfirm()`) returns a callable with no approvals. Call it once for each toolset, and give each user their own toolset.

An approval covers the page as the last state report showed it, and the page can change before the call runs. Purchases, sent messages, and accepted terms go through ordinary members such as `left_click` and `type`, so `confirm` can’t pick them out by name. To have a person approve them, ask about those members too.

Don’t enable `javascript_exec` unless [egress rules](https://platform.claude.com/docs/en/agents-and-tools/tool-use/browser-use-sdk#put-egress-policy-on-the-container) limit the browser’s outbound connections to the hosts the task needs. A script can send the page’s content to any address that the browser can reach.

A `javascript:` URL in a `navigate` call also runs script in the current page, even when `javascript_exec` is off. `confirm` sees that call as a `navigate`, so the example’s `confirm` callable would approve it. Your driver must refuse `javascript:` URLs. In the example, the [URL policy](https://platform.claude.com/docs/en/agents-and-tools/tool-use/browser-use-sdk#write-a-url-policy) refuses them before `confirm` runs.

### Isolate the browser host

Run the browser in a dedicated, minimal-privilege container or VM for each session:

* Run as a non-root user, with a read-only root filesystem where the browser allows it.
* Mount nothing from the host beyond the upload and download directories you configured, if any.
* Keep credentials out of the environment, and start from a fresh browser profile.
* Share no filesystem with other tools Claude can call.

<Warning>
  The browser profile must not be signed in to any account whose data or actions you wouldn’t hand to Claude. `javascript_exec` runs with the page’s own authority: its cookies, its storage, and its signed-in sessions.
</Warning>

Run the code that calls the API outside the browser’s container, because that code holds your API key and the conversation. The tool runner and `tool_result` (typescript: `toolResult`) both run the toolset in that code’s process, so the browser doesn’t share the toolset’s filesystem. Treat the browser as remote: [Remote and hosted browsers](https://platform.claude.com/docs/en/agents-and-tools/tool-use/browser-use-sdk#remote-and-hosted-browsers) applies.

Treat everything a page returns as untrusted, including page text, screenshots, console and network entries, tab titles, and download names.

### Remote and hosted browsers

Some browsers don’t share a filesystem with the process that runs the SDK. Examples are a browser in another container, one you reach at a DevTools URL, and one from a hosted browser service. With these, the URL policy, request interception, and `confirm` still run in your process.

With a hosted browser, the provider controls egress and host isolation. Your own egress policy doesn’t apply there, so the driver’s request hook is your only check on the browser’s requests. Find out what the browser’s network can reach.

The shipped path checks don’t protect a remote browser. `BetaLocalFilePolicy` (typescript: `BetaNodeFilePolicy`) checks paths on the filesystem of the process that runs the SDK, and the browser reads and writes its own filesystem.

The SDK can’t detect that a browser is remote. So for a remote browser, keep `file_upload` off unless your driver checks upload paths where the browser runs, with a `BetaFilePolicy` of its own. A `BetaFilePolicy` vets each upload’s paths and document IDs, and determines whether Claude sees a download’s path.

Have a remote browser refuse downloads, unless its own host has the download setup from [Confine uploads and downloads](https://platform.claude.com/docs/en/agents-and-tools/tool-use/browser-use-sdk#confine-uploads-and-downloads).

Keep the provider’s API key and the session’s connection URL, which can contain a key, out of logs, tool results, and error text. If the provider records sessions, the recording is another copy of everything Claude saw and typed, and the provider’s retention terms apply to it.

## Computer toolset

`BetaAbstractComputerToolset20260801` is the class for the [computer use tool](https://platform.claude.com/docs/en/agents-and-tools/tool-use/computer-use-tool). A driver is a subclass with one method for each tool, such as `screenshot` or `left_click`. Start from a partner’s driver under [Partner integrations](https://platform.claude.com/docs/en/agents-and-tools/tool-use/browser-use-sdk#partner-integrations). To write your own, the claude-quickstarts repository has a [minimal VNC example](https://github.com/anthropics/claude-quickstarts/tree/main/computer-toolset) in Python and TypeScript. It controls a desktop over VNC, and it isn’t production code.

The class takes `configs`, `confirm`, and `tool_configs` (typescript: `toolConfigs`), and you pass them as you do for the browser class. [Customize a driver](https://platform.claude.com/docs/en/agents-and-tools/tool-use/browser-use-sdk#customize-a-driver), [Handle errors](https://platform.claude.com/docs/en/agents-and-tools/tool-use/browser-use-sdk#handle-errors), [Start calls while the response streams](https://platform.claude.com/docs/en/agents-and-tools/tool-use/browser-use-sdk#start-calls-while-the-response-streams), and [Run without the tool runner](https://platform.claude.com/docs/en/agents-and-tools/tool-use/browser-use-sdk#run-without-the-tool-runner) apply to it too, with these differences:

* **Browser-only options:** The class has no [URL policy](https://platform.claude.com/docs/en/agents-and-tools/tool-use/browser-use-sdk#write-a-url-policy), no [file policy](https://platform.claude.com/docs/en/agents-and-tools/tool-use/browser-use-sdk#confine-uploads-and-downloads), and no [state report](https://platform.claude.com/docs/en/agents-and-tools/tool-use/browser-use-sdk#report-browser-state).
* **`configs`:** Every tool you implement is on by default. The per-tool settings are listed under [Tool parameters](https://platform.claude.com/docs/en/agents-and-tools/tool-use/computer-use-tool#tool-parameters).
* **`confirm`:** If your class implements `type`, `key`, or `hold_key`, the constructor raises a configuration error unless you pass a `confirm` callable or turn those tools off with `configs`. A class that overrides `execute` counts as implementing all three.
* **Skipped calls:** After a failed computer call, the tool runner answers the turn’s later computer calls with `Not executed: an earlier computer action in this turn failed.` Browser calls get a different text. In a loop you write, answer the skipped computer calls with that exact text ([Batch actions in the computer use tool](https://platform.claude.com/docs/en/agents-and-tools/tool-use/computer-use-tool#batch-actions)).
* **`execute`:** In TypeScript, an `execute` override types `name` as `BetaComputerMemberName` and `input` as `BetaComputerMemberInput`. Both come from `@anthropic-ai/sdk/resources/beta`.
* **Error text:** The SDK doesn’t hide local paths in a computer tool’s error text or in the text a tool returns. Claude reads both, cut at 4,096 characters. Catch exceptions in your tools, and raise `ToolError` (throw it in TypeScript) with your own text.

### Write a desktop driver

This driver implements five of the 17 tools listed under [Available actions](https://platform.claude.com/docs/en/agents-and-tools/tool-use/computer-use-tool#available-actions). A tool you don’t implement is sent to the API as disabled, as [Implement a driver](https://platform.claude.com/docs/en/agents-and-tools/tool-use/browser-use-sdk#implement-a-driver) explains. In the example, `display` stands for your own wrapper around whatever controls the desktop, such as a VNC client or `xdotool`, and `ask_user()` (typescript: `askUser()`) stands for your own function that asks a person.

<CodeGroup exclude="shell:cURL, shell:CLI, csharp, go, java, php, ruby">
  ```python Python
  from anthropic import Anthropic
  from anthropic.tools.computer import (
      BetaAbstractComputerToolset20260801,
      BetaComputerCursorPositionResult,
      BetaScreenshotResult,
      BetaToolsetCallContext,
  )
  from anthropic.types.beta import (
      BetaComputerCursorPositionInput,
      BetaComputerKeyInput,
      BetaComputerLeftClickInput,
      BetaComputerScreenshotInput,
      BetaComputerTypeInput,
  )


  class MyDesktop(BetaAbstractComputerToolset20260801):
      def __init__(self, display, **options):
          super().__init__(**options)
          self.display = display

      def screenshot(
          self, context: BetaToolsetCallContext, input: BetaComputerScreenshotInput
      ) -> BetaScreenshotResult:
          # Claude's coordinates are pixel positions in this image.
          data = self.display.png_base64()
          return BetaScreenshotResult(data=data, media_type="image/png")

      def cursor_position(
          self, context: BetaToolsetCallContext, input: BetaComputerCursorPositionInput
      ) -> BetaComputerCursorPositionResult:
          x, y = self.display.cursor()
          return BetaComputerCursorPositionResult(x=x, y=y)

      def left_click(
          self, context: BetaToolsetCallContext, input: BetaComputerLeftClickInput
      ) -> None:
          # input.coordinate is [x, y], or None to click at the cursor. input.text is a
          # modifier to hold, such as "shift". Nothing to return: Claude reads "Clicked."
          self.display.click(input.coordinate, input.text)

      def type(
          self, context: BetaToolsetCallContext, input: BetaComputerTypeInput
      ) -> None:
          self.display.type(input.text)

      def key(self, context: BetaToolsetCallContext, input: BetaComputerKeyInput) -> None:
          self.display.press(input.text, input.repeat or 1)

      def close(self) -> None:
          super().close()  # first, so no call is still using the desktop when it closes
          self.display.close()


  client = Anthropic()
  with MyDesktop(
      display,
      # required for type and key; see Run the computer toolset safely
      confirm=lambda context: ask_user(f'Allow the "{context.member}" tool?'),
  ) as desktop:
      runner = client.beta.messages.tool_runner(
          model="claude-opus-5-6",
          max_tokens=1024,
          tools=[desktop],
          messages=[
              {"role": "user", "content": "Open the calculator and compute 17 * 23."}
          ],
      )
      for message in runner:
          print(message)
  ```

  ```typescript TypeScript
  import Anthropic from "@anthropic-ai/sdk";
  import {
    BetaAbstractComputerToolset20260801,
    type BetaComputerCursorPositionResult,
    type BetaComputerToolsetOptions,
    type BetaScreenshotResult,
    type BetaToolsetCallContext
  } from "@anthropic-ai/sdk/helpers/beta/toolsets";
  import type {
    BetaComputerCursorPositionInput,
    BetaComputerKeyInput,
    BetaComputerLeftClickInput,
    BetaComputerScreenshotInput,
    BetaComputerTypeInput
  } from "@anthropic-ai/sdk/resources/beta";

  class MyDesktop extends BetaAbstractComputerToolset20260801 {
    constructor(
      private display: Display,
      options: BetaComputerToolsetOptions = {}
    ) {
      super(options);
    }

    protected override async screenshot(
      ctx: BetaToolsetCallContext,
      input: BetaComputerScreenshotInput
    ): Promise<BetaScreenshotResult> {
      // Claude's coordinates are pixel positions in this image.
      return { data: await this.display.pngBase64(), mediaType: "image/png" };
    }

    protected override async cursor_position(
      ctx: BetaToolsetCallContext,
      input: BetaComputerCursorPositionInput
    ): Promise<BetaComputerCursorPositionResult> {
      const { x, y } = await this.display.cursor();
      return { x, y };
    }

    protected override async left_click(
      ctx: BetaToolsetCallContext,
      input: BetaComputerLeftClickInput
    ): Promise<void> {
      // input.coordinate is [x, y], or null or undefined to click at the cursor. input.text
      // is a modifier to hold, such as "shift". Nothing to return: Claude reads "Clicked."
      await this.display.click(input.coordinate, input.text);
    }

    // The type tool is spelled type_ in TypeScript.
    protected override async type_(
      ctx: BetaToolsetCallContext,
      input: BetaComputerTypeInput
    ): Promise<void> {
      await this.display.type(input.text);
    }

    protected override async key(
      ctx: BetaToolsetCallContext,
      input: BetaComputerKeyInput
    ): Promise<void> {
      await this.display.press(input.text, input.repeat ?? 1);
    }

    override async close(): Promise<void> {
      await super.close(); // first, so no call is still using the desktop when it closes
      await this.display.close();
    }
  }

  const client = new Anthropic();
  const desktop = new MyDesktop(display, {
    // required for type and key; see Run the computer toolset safely
    confirm: (ctx) => askUser(`Allow the "${ctx.member}" tool?`)
  });
  try {
    const runner = client.beta.messages.toolRunner({
      model: "claude-opus-5-6",
      max_tokens: 1024,
      tools: [desktop],
      messages: [{ role: "user", content: "Open the calculator and compute 17 * 23." }]
    });
    for await (const message of runner) {
      console.log(message);
    }
  } finally {
    await desktop.close();
  }
  ```
</CodeGroup>

<Warning>
  The `confirm` in this example asks a person before every call the driver runs. Before you run the driver against anything but a throwaway machine, read [Run the computer toolset safely](https://platform.claude.com/docs/en/agents-and-tools/tool-use/browser-use-sdk#run-the-computer-toolset-safely).
</Warning>

Four tools have no input fields: `screenshot`, `cursor_position`, `left_mouse_down`, and `left_mouse_up`. Every input type, including theirs, comes from `anthropic.types.beta` (typescript: `@anthropic-ai/sdk/resources/beta`).

In TypeScript, write tools as methods, not arrow-function fields. [Implement a driver](https://platform.claude.com/docs/en/agents-and-tools/tool-use/browser-use-sdk#implement-a-driver) gives the reason.

### Scale coordinates and size images

Every point Claude sends is a pixel position in the screenshots you return: each `coordinate` and `start_coordinate`, and both corners of a `zoom` `region`. The SDK passes them to your tools unchanged.

If your screenshots are a different size from the display, convert in both directions in your driver: Claude’s points to display pixels, and the cursor position you report to screenshot pixels. Keep the screenshot size the same for the whole session, and give it the display’s aspect ratio:

<CodeGroup exclude="shell:cURL, shell:CLI, csharp, go, java, php, ruby">
  ```python Python
  from anthropic.tools import ToolError

  SCREENSHOT_SIZE = (1280, 720)  # the size of every full screenshot the driver returns
  DISPLAY_SIZE = (2560, 1440)


  def to_display(coordinate: list[int]) -> tuple[int, int]:
      x, y = coordinate
      width, height = SCREENSHOT_SIZE
      if not (0 <= x < width and 0 <= y < height):
          # Refuse the point. Moving it into range would click where Claude didn't choose.
          raise ToolError(f"[{x}, {y}] is outside the {width}x{height} screenshot")
      return x * DISPLAY_SIZE[0] // width, y * DISPLAY_SIZE[1] // height


  def to_screenshot(x: int, y: int) -> tuple[int, int]:
      width, height = DISPLAY_SIZE
      return x * SCREENSHOT_SIZE[0] // width, y * SCREENSHOT_SIZE[1] // height


  to_display([640, 360])  # (1280, 720)
  ```

  ```typescript TypeScript
  import { ToolError } from "@anthropic-ai/sdk/helpers/beta/toolsets";

  const SCREENSHOT_SIZE = { width: 1280, height: 720 }; // the size of every full screenshot
  const DISPLAY_SIZE = { width: 2560, height: 1440 };

  function toDisplay(coordinate: number[]): [number, number] {
    const [x, y] = coordinate;
    const { width, height } = SCREENSHOT_SIZE;
    if (x < 0 || x >= width || y < 0 || y >= height) {
      // Refuse the point. Moving it into range would click where Claude didn't choose.
      throw new ToolError(`[${x}, ${y}] is outside the ${width}x${height} screenshot`);
    }
    return [
      Math.floor((x * DISPLAY_SIZE.width) / width),
      Math.floor((y * DISPLAY_SIZE.height) / height)
    ];
  }

  function toScreenshot(x: number, y: number): [number, number] {
    return [
      Math.floor((x * SCREENSHOT_SIZE.width) / DISPLAY_SIZE.width),
      Math.floor((y * SCREENSHOT_SIZE.height) / DISPLAY_SIZE.height)
    ];
  }

  toDisplay([640, 360]); // [1280, 720]
  ```
</CodeGroup>

Call `to_display()` (typescript: `toDisplay()`) on each `coordinate` and `start_coordinate` before you act on it, and `to_screenshot()` (typescript: `toScreenshot()`) on the position that `cursor_position` reports. A click or scroll with no `coordinate` acts at the cursor, so it has nothing to convert. Scale a `zoom` `region` by the same factor. A `zoom` image doesn’t change this: the next points Claude sends are still pixel positions in the full screenshot.

The SDK never reads or resizes an image. The API rejects an image over the model’s limits, which ends the run. Scale each screenshot and `zoom` image in the driver. See [Size screenshots to fit image limits](https://platform.claude.com/docs/en/agents-and-tools/tool-use/computer-use-tool#handle-coordinate-scaling-for-higher-resolutions). On a long run, one request can hold more than 20 images, and the API then holds each one to a stricter limit. See [Manage screenshot history](https://platform.claude.com/docs/en/agents-and-tools/tool-use/computer-use-tool#manage-screenshot-history).

### Input checks and results

Don’t rely on the SDK to check a call’s input. Have your driver check the fields it uses and refuse a call it can’t run: raise `ToolError` (throw it in TypeScript). Claude reads the message and can send a corrected call.

The SDK doesn’t limit a `duration`, a `repeat` count, or a `scroll_amount`. Step 4 under [Run the computer toolset safely](https://platform.claude.com/docs/en/agents-and-tools/tool-use/browser-use-sdk#run-the-computer-toolset-safely) covers them.

What a tool returns determines what Claude reads:

| Tool | Returns | Claude reads |
| ----- | ----- | ----- |
| `screenshot`, `zoom` | `BetaScreenshotResult` | One image block |
| `cursor_position` | `BetaComputerCursorPositionResult` | `X={x},Y={y}` |
| Every other tool | Nothing, or one line of text | A short confirmation, such as `Clicked.`, then the returned line in a text block of its own |

### Run the computer toolset safely

What’s on the screen steers Claude’s next action. A page or a notification can attempt to make Claude type into the wrong window, or trigger an action with real effects.

<Warning>
  A driver that implements `type`, `key`, or `hold_key` needs a `confirm` callable. Without one, the constructor raises a configuration error, unless `configs` turns those tools off. The SDK itself asks no one: it runs every call that your `confirm` approves, and with no `confirm` it runs every call, including every click. Every computer tool you implement is on by default.
</Warning>

Before you run a driver against anything but a throwaway machine, take these five steps:

1. Isolate the desktop. Run it in a dedicated, minimal-privilege container or VM for each session, with no credentials and no host mounts. Install only the applications the task needs. Run the code that calls the API outside it.
2. Gate actions that have real effects with `confirm`. A purchase or a sent message is an ordinary `left_click`, `type`, or `key`, and `confirm` receives the tool and its input, not the screen. So choose which tools need approval based on the applications Claude can reach on the desktop.
3. Keep terminals, run dialogs, and launchers off the desktop unless the task needs one. When one has keyboard focus, `type`, `key`, and `hold_key` run whatever Claude types, and a click can start a program. If the task needs one, ask a person before keyboard input and clicks, and isolate the desktop so that a command can reach no further than the task needs.
4. Refuse input your desktop shouldn’t honor, such as a point outside the screenshot, a `wait` of several minutes, or a very large `repeat` or `scroll_amount`. Raise `ToolError` (throw it in TypeScript) instead of moving the value into range.
5. Treat everything on the screen as untrusted, including window titles and clipboard text. Don’t run it or pass it on unchecked.

The SDK applies step 2 through the callable you pass. The other steps are up to your driver and your deployment. The precautions under [Security considerations for the computer use tool](https://platform.claude.com/docs/en/agents-and-tools/tool-use/computer-use-tool#security-considerations) apply as well.

The following `confirm` asks a person before any keyboard input, through your own `ask_user()` (typescript: `askUser()`) function, and approves every other call. `context.member` (typescript: `ctx.member`) is the tool’s name. To have a person approve clicks too, set `ASK_FIRST` to `KEYBOARD | CLICKS` (typescript: `new Set([...KEYBOARD, ...CLICKS])`).

<CodeGroup exclude="shell:cURL, shell:CLI, csharp, go, java, php, ruby">
  ```python Python
  from anthropic.tools.computer import BetaComputerConfirmContext

  KEYBOARD = {"type", "key", "hold_key"}
  CLICKS = {
      "left_click",
      "right_click",
      "middle_click",
      "double_click",
      "triple_click",
      "left_click_drag",
      "left_mouse_down",
      "left_mouse_up",
  }
  ASK_FIRST = KEYBOARD


  def confirm(context: BetaComputerConfirmContext) -> bool:
      if context.member not in ASK_FIRST:
          return True
      # shown is the function from "Gate consequential members".
      detail = shown(context.input.to_dict())
      return ask_user(f'Allow the "{context.member}" tool with this input?\n{detail}')


  desktop = MyDesktop(display, confirm=confirm)
  ```

  ```typescript TypeScript
  import type { BetaComputerConfirmContext } from "@anthropic-ai/sdk/helpers/beta/toolsets";

  const KEYBOARD = ["type", "key", "hold_key"];
  const CLICKS = [
    "left_click",
    "right_click",
    "middle_click",
    "double_click",
    "triple_click",
    "left_click_drag",
    "left_mouse_down",
    "left_mouse_up"
  ];
  const ASK_FIRST = new Set(KEYBOARD);

  async function confirm(ctx: BetaComputerConfirmContext): Promise<boolean> {
    if (!ASK_FIRST.has(ctx.member)) {
      return true;
    }
    // shown is the function from "Gate consequential members".
    return askUser(`Allow the "${ctx.member}" tool with this input?\n${shown(ctx.input)}`);
  }

  const desktop = new MyDesktop(display, { confirm });
  ```
</CodeGroup>

A refused call gets an error result, and the run continues. For a refused `type` call, Claude reads `The user did not grant permission to run 'type'. Do not retry it unless the user asks you to.`

This `confirm` approves every tool that isn’t in `ASK_FIRST`, including any tool you add later. To fail closed, approve only the tools with no effect on the desktop (`screenshot`, `zoom`, `cursor_position`, and `wait`) and ask about every other tool.

### Use both toolsets in one request

Pass both instances in `tools`. Each call carries its `toolset_name`, `browser` or `computer`, and the tool runner sends the call to the matching instance. After a failed call, the tool runner skips only the turn’s later calls to the same toolset, so a failed computer call doesn’t skip the turn’s browser calls.

<CodeGroup exclude="shell:cURL, shell:CLI, csharp, go, java, php, ruby">
  ```python Python
  # MyBrowser, backend, and url_policy are from the advanced example.
  # confirm is the function from "Run the computer toolset safely".
  with (
      MyBrowser(backend, url_policy=url_policy) as browser,
      MyDesktop(display, confirm=confirm) as desktop,
  ):
      runner = client.beta.messages.tool_runner(
          model="claude-opus-5-6",
          max_tokens=1024,
          tools=[browser, desktop],
          messages=[
              {
                  "role": "user",
                  "content": "Copy the heading on example.com into the open text editor.",
              }
          ],
          stream=True,
          run_tools_eagerly=True,  # so a call can start before the response ends
      )
      for stream in runner:
          print(stream.get_final_message())
  ```

  ```typescript TypeScript
  // MyBrowser, backend, and urlPolicy are from the advanced example.
  // confirm is the function from "Run the computer toolset safely".
  const browser = new MyBrowser(backend, { urlPolicy });
  const desktop = new MyDesktop(display, { confirm });
  try {
    const runner = client.beta.messages.toolRunner({
      model: "claude-opus-5-6",
      max_tokens: 1024,
      tools: [browser, desktop],
      messages: [
        { role: "user", content: "Copy the heading on example.com into the open text editor." }
      ],
      stream: true,
      runToolsEagerly: true // so a call can start before the response ends
    });
    for await (const stream of runner) {
      console.log(await stream.finalMessage());
    }
  } finally {
    await Promise.all([browser.close(), desktop.close()]);
  }
  ```
</CodeGroup>

In a loop you write, answer each call with `tool_result` (typescript: `toolResult`) on the instance whose `toolset_name` (typescript: `toolsetName`) matches the call’s `toolset_name`. In each turn, track failed calls for each toolset separately, and answer a skipped call with that toolset’s own text. [Run without the tool runner](https://platform.claude.com/docs/en/agents-and-tools/tool-use/browser-use-sdk#run-without-the-tool-runner) has the browser’s text, and the Skipped calls bullet at the top of this section has the computer’s.

## Reference

The constructor options have the same meaning in both SDKs:

| Python | TypeScript | Sets |
| ----- | ----- | ----- |
| `configs` | `configs` | Which members are enabled |
| `confirm` | `confirm` | The callable that approves or refuses each call |
| `url_policy` | `urlPolicy` | Your URL policy, which the SDK calls before each `navigate` to a URL |
| `file_policy` | `filePolicy` | Upload roots and download path exposure |
| `tool_configs` | `toolConfigs` | Fields for the `tools` entry, such as `cache_control` |
| The `_browser_state` method | `browserState` | The state report |

The browser class takes every option in the table. The computer class takes `configs`, `confirm`, and `tool_configs` (typescript: `toolConfigs`).

You can’t change an option after construction. The [Python browser toolset guide](https://github.com/anthropics/anthropic-sdk-python/blob/main/browser-toolset.md), the [TypeScript browser toolset guide](https://github.com/anthropics/anthropic-sdk-typescript/blob/main/browser-toolset.md), the [Python computer toolset guide](https://github.com/anthropics/anthropic-sdk-python/blob/main/computer-toolset.md), and the [TypeScript computer toolset guide](https://github.com/anthropics/anthropic-sdk-typescript/blob/main/computer-toolset.md) describe each option. The Python guides also cover the async classes, `BetaAsyncAbstractBrowserToolset20260801` and `BetaAsyncAbstractComputerToolset20260801`.

## Limitations

* **The SDK doesn’t include a browser, a desktop, a ready-made driver, or a URL policy:** You supply them. See [Partner integrations](https://platform.claude.com/docs/en/agents-and-tools/tool-use/browser-use-sdk#partner-integrations), [Implement a driver](https://platform.claude.com/docs/en/agents-and-tools/tool-use/browser-use-sdk#implement-a-driver), and [Write a URL policy](https://platform.claude.com/docs/en/agents-and-tools/tool-use/browser-use-sdk#write-a-url-policy).
* **The URL policy sees only `navigate` calls:** It doesn’t see the requests a page makes, or pages that open any other way, such as from a link Claude clicks or a redirect. See [Intercept requests in the driver](https://platform.claude.com/docs/en/agents-and-tools/tool-use/browser-use-sdk#intercept-requests-in-the-driver).
* **An approval is based on the last state report:** The page can change after that report. The SDK doesn’t check the page again before the call runs.
* **Calls on one toolset run one at a time:** You can’t turn this off.
* **The SDK doesn’t check that tab IDs are unique or how many tabs there are, and doesn’t always check that one tab is active:** The API rejects a report that breaks those rules.
* **For a computer call, `confirm` receives the tool and its input, not the screen:** You can’t tell from them what a click at a given point does.
* **The SDK doesn’t resize a computer toolset’s images:** The API rejects an image over the model’s limits. See [Scale coordinates and size images](https://platform.claude.com/docs/en/agents-and-tools/tool-use/browser-use-sdk#scale-coordinates-and-size-images).

## Next steps

<CardGroup cols={2}>
  <Card title="Browser use tool" icon="browser" href="https://platform.claude.com/docs/en/agents-and-tools/tool-use/browser-use-tool">
    The member tools, the `browser_state` block, and the tool’s security considerations.
  </Card>

  <Card title="Computer use tool" icon="computer" href="https://platform.claude.com/docs/en/agents-and-tools/tool-use/computer-use-tool">
    The 17 tools, coordinates and image limits, and the tool’s security considerations.
  </Card>

  <Card title="Tool runner (SDK)" icon="arrows-clockwise" href="https://platform.claude.com/docs/en/agents-and-tools/tool-use/tool-runner">
    How the SDK runs the loop, and how to change the messages it sends.
  </Card>

  <Card title="Mitigate jailbreaks and prompt injections" icon="shield" href="https://platform.claude.com/docs/en/test-and-evaluate/strengthen-guardrails/mitigate-jailbreaks">
    Guardrails for any application that reads untrusted content.
  </Card>
</CardGroup>

## Availability

Browser and computer use SDK toolsets are in beta on select models.

### API support

* **[Managed Agents](https://platform.claude.com/docs/en/managed-agents/overview)**: Not available.

#### Claude API, [Claude Models on Google Cloud (Anthropic managed)](https://platform.claude.com/docs/en/build-with-claude/claude-models-on-google-cloud/anthropic-managed), [Claude Models on Google Cloud (Google managed)](https://platform.claude.com/docs/en/build-with-claude/claude-models-on-google-cloud/google-managed), [Microsoft Foundry (hosted on Anthropic)](https://platform.claude.com/docs/en/build-with-claude/claude-in-microsoft-foundry)

| API | Status | Models |
| ----- | ----- | ----- |
| [Messages API](https://platform.claude.com/docs/en/build-with-claude/working-with-messages) | Beta | [Claude Fable 5.2](https://platform.claude.com/docs/en/models/fable-5-2/overview), [Claude Mythos 5.2](https://platform.claude.com/docs/en/models/mythos-5-2/overview), [Claude Fable 5.1](https://platform.claude.com/docs/en/models/fable-5-1/overview), [Claude Mythos 5.1](https://platform.claude.com/docs/en/models/mythos-5-1/overview), [Claude Fable 5](https://platform.claude.com/docs/en/models/fable-5/overview), [Claude Mythos 5](https://platform.claude.com/docs/en/models/mythos-5/overview), [Claude Opus 5.6](https://platform.claude.com/docs/en/models/opus-5-6/overview), [Claude Opus 5.5](https://platform.claude.com/docs/en/models/opus-5-5/overview), [Claude Opus 5](https://platform.claude.com/docs/en/models/opus-5/overview), [Claude Opus 4.8](https://platform.claude.com/docs/en/models/opus-4-8/overview), [Claude Sonnet 5.6](https://platform.claude.com/docs/en/models/sonnet-5-6/overview), [Claude Sonnet 5.5](https://platform.claude.com/docs/en/models/sonnet-5-5/overview), [Claude Sonnet 5](https://platform.claude.com/docs/en/models/sonnet-5/overview), [Claude Haiku 5.5](https://platform.claude.com/docs/en/models/haiku-5-5/overview) |

#### [Amazon Bedrock](https://platform.claude.com/docs/en/build-with-claude/claude-in-amazon-bedrock)

| API | Status | Models |
| ----- | ----- | ----- |
| [Messages API](https://platform.claude.com/docs/en/build-with-claude/working-with-messages) | Beta | Claude Fable 5.1, Claude Mythos 5.1, Claude Fable 5, Claude Mythos 5, Claude Opus 5.5, Claude Opus 5, Claude Opus 4.8, Claude Sonnet 5.5, Claude Sonnet 5, Claude Haiku 5.5 |

#### [Claude Platform on AWS](https://platform.claude.com/docs/en/build-with-claude/claude-platform-on-aws)

| API | Status | Models |
| ----- | ----- | ----- |
| [Messages API](https://platform.claude.com/docs/en/build-with-claude/working-with-messages) | Beta | Claude Fable 5.2, Claude Fable 5.1, Claude Fable 5, Claude Opus 5.6, Claude Opus 5.5, Claude Opus 5, Claude Opus 4.8, Claude Sonnet 5.6, Claude Sonnet 5.5, Claude Sonnet 5, Claude Haiku 5.5 |

#### [Microsoft Foundry (hosted on Azure)](https://platform.claude.com/docs/en/build-with-claude/claude-in-microsoft-foundry)

| API | Status | Models |
| ----- | ----- | ----- |
| [Messages API](https://platform.claude.com/docs/en/build-with-claude/working-with-messages) | Beta | Claude Opus 5.5, Claude Opus 5, Claude Opus 4.8, Claude Sonnet 5.6, Claude Sonnet 5.5, Claude Sonnet 5, Claude Haiku 5.5 |