---
title: Browser use tool
url: https://platform.claude.com/docs/en/agents-and-tools/tool-use/browser-use-tool
description: Let Claude navigate, read, and interact with webpages in your own browser environment with the browser use tool.
featureMetadata:
  status: stable
  zdr:
    eligibility: eligible
    note: Restrictions apply to [Covered Models](https://platform.claude.com/docs/en/manage-claude/api-and-data-retention#model-specific-data-retention-requirements). Client-side tool. Anthropic does not run browser actions or retain page content beyond standard API handling.
  supportedModels:
    - claude-fable-5-2
    - claude-mythos-5-2
    - claude-fable-5-1
    - claude-mythos-5-1
    - claude-fable-5
    - claude-mythos-5
    - claude-opus-5-6
    - claude-opus-5-5
    - claude-opus-5
    - claude-sonnet-5-6
    - claude-sonnet-5-5
    - claude-sonnet-5
    - claude-haiku-5-5
    - claude-opus-4-8
  supportedPlatforms:
    Claude API: stable
    Amazon Bedrock: stable
    Amazon Bedrock (bedrock-runtime): stable
    Claude Platform on AWS: stable
    Claude Models on Google Cloud (Anthropic managed): stable
    Claude Models on Google Cloud (Google managed): stable
    Microsoft Foundry: stable
---

<Note>
  **Start with the SDK toolsets:** The Python and TypeScript SDKs have a browser toolset class, in beta. Start from [a partner’s integration](https://platform.claude.com/docs/en/agents-and-tools/tool-use/browser-use-sdk#partner-integrations), or see [Browser and computer use with the SDK toolsets](https://platform.claude.com/docs/en/agents-and-tools/tool-use/browser-use-sdk). Use this page as the tool reference, or when you handle the tool calls yourself.
</Note>

The browser use tool lets Claude navigate, read, and interact with webpages in a browser that your application runs. Claude works with the page both through its structure (the accessibility tree, elements, forms, and tabs) and through screenshots and viewport coordinates.

The tool is an Anthropic-defined [client toolset](https://platform.claude.com/docs/en/agents-and-tools/tool-use/tool-reference#client-toolsets): one `browser_toolset_20260801` entry in `tools` gives Claude 27 member tools by default, such as `navigate`, `read_page`, `left_click`, and `screenshot`, plus four more when you [enable optional members](https://platform.claude.com/docs/en/agents-and-tools/tool-use/browser-use-tool#enable-optional-member-tools). Your application runs every call against its own browser automation; nothing runs on Anthropic’s side. The tool isn’t currently available in [Claude Managed Agents](https://platform.claude.com/docs/en/managed-agents/tools).

Choose browser use when the task stays inside webpages and means acting on them, or when pages build their content with JavaScript. When a task needs a whole desktop, use the [computer use tool](https://platform.claude.com/docs/en/agents-and-tools/tool-use/computer-use-tool), which works through screenshots and coordinates alone. For reading pages you can point Claude to, or finding sources on the web, the [web fetch tool](https://platform.claude.com/docs/en/agents-and-tools/tool-use/web-fetch-tool) and [web search tool](https://platform.claude.com/docs/en/agents-and-tools/tool-use/web-search-tool) are lighter. They’re [server tools](https://platform.claude.com/docs/en/agents-and-tools/tool-use/server-tools) that the API runs for you, with no browser to operate.

With browser use, Claude reads and acts on live webpages, so everything a page supplies is untrusted input and the actions Claude takes can have real effects. See [Security considerations](https://platform.claude.com/docs/en/agents-and-tools/tool-use/browser-use-tool#security-considerations) before you deploy.

## Quick start

To use the browser use tool, add one entry of type `browser_toolset_20260801`, with no `name`, to the `tools` array of a [Messages API](https://platform.claude.com/docs/en/api/messages/create) request. See [API support](https://platform.claude.com/docs/en/agents-and-tools/tool-use/browser-use-tool#availability-feature-support) for the supported models and platforms.

<CodeGroup>
  ```bash cURL
  curl https://api.anthropic.com/v1/messages \
    -H "content-type: application/json" \
    -H "x-api-key: $ANTHROPIC_API_KEY" \
    -H "anthropic-version: 2026-10-21" \
    -d '{
      "model": "claude-opus-5-6",
      "max_tokens": 2048,
      "tools": [
        {
          "type": "browser_toolset_20260801"
        }
      ],
      "messages": [
        {
          "role": "user",
          "content": "Open example.com/docs and tell me how to get started."
        }
      ]
    }'
  ```

  ```bash CLI
  ant messages create <<'YAML'
  model: claude-opus-5-6
  max_tokens: 2048
  tools:
    - type: browser_toolset_20260801
  messages:
    - role: user
      content: Open example.com/docs and tell me how to get started.
  YAML
  ```

  ```python Python
  client = anthropic.Anthropic()

  response = client.messages.create(
      model="claude-opus-5-6",
      max_tokens=2048,
      tools=[{"type": "browser_toolset_20260801"}],
      messages=[
          {
              "role": "user",
              "content": "Open example.com/docs and tell me how to get started.",
          }
      ],
  )
  print(response)
  ```

  ```typescript TypeScript
  const client = new Anthropic();

  const response = await client.messages.create({
    model: "claude-opus-5-6",
    max_tokens: 2048,
    tools: [{ type: "browser_toolset_20260801" }],
    messages: [
      {
        role: "user",
        content: "Open example.com/docs and tell me how to get started."
      }
    ]
  });

  console.log(response);
  ```

  ```csharp C#
  var client = new AnthropicClient();

  var parameters = new MessageCreateParams
  {
      Model = Model.ClaudeOpus5_6,
      MaxTokens = 2048,
      Tools = [new BrowserToolset20260801()],
      Messages =
      [
          new UserMessageParam { Content = "Open example.com/docs and tell me how to get started." },
      ],
  };

  var response = await client.Messages.Create(parameters);
  Console.WriteLine(response);
  ```

  ```go Go
  client := anthropic.NewClient()

  response, err := client.Messages.New(context.TODO(), anthropic.MessageNewParams{
  	Model:     anthropic.ModelClaudeOpus5_6,
  	MaxTokens: 2048,
  	Tools: []anthropic.ToolUnionParam{
  		{OfBrowserToolset20260801: &anthropic.BrowserToolset20260801Param{}},
  	},
  	Messages: []anthropic.MessageParam{
  		anthropic.NewUserMessage(anthropic.NewTextBlock("Open example.com/docs and tell me how to get started.")),
  	},
  })
  if err != nil {
  	log.Fatal(err)
  }
  fmt.Println(response.RawJSON())
  ```

  ```java Java
  import com.anthropic.models.messages.BrowserToolset20260801;
  // ...

  void main() {
      AnthropicClient client = AnthropicOkHttpClient.fromEnv();

      MessageCreateParams params = MessageCreateParams.builder()
          .model(Model.CLAUDE_OPUS_5_6)
          .maxTokens(2048L)
          .addTool(BrowserToolset20260801.builder().build())
          .addUserMessage("Open example.com/docs and tell me how to get started.")
          .build();

      Message response = client.messages().create(params);
      IO.println(response);
  }
  ```

  ```php PHP
  $client = new Client();

  $response = $client->messages->create(
      maxTokens: 2048,
      messages: [
          ['role' => 'user', 'content' => 'Open example.com/docs and tell me how to get started.'],
      ],
      model: Model::CLAUDE_OPUS_5_6,
      tools: [
          ['type' => 'browser_toolset_20260801'],
      ],
  );

  echo $response;
  ```

  ```ruby Ruby
  client = Anthropic::Client.new

  response = client.messages.create(
    model: Anthropic::Model::CLAUDE_OPUS_5_6,
    max_tokens: 2048,
    tools: [
      { type: "browser_toolset_20260801" }
    ],
    messages: [
      {
        role: "user",
        content: "Open example.com/docs and tell me how to get started."
      }
    ]
  )

  puts response
  ```

  ```rust Rust
  let client = Client::from_env()?;

  let question = MessageParam::user("Open example.com/docs and tell me how to get started.");
  let params = MessageCreateParams::builder()
      .model(Model::ClaudeOpus5_6)
      .max_tokens(2048)
      .messages([question])
      .add_tool(BrowserToolset20260801::new())
      .build();
  let response = client.messages().create(params).await?;
  println!("{response:#?}");
  ```
</CodeGroup>

Claude’s first response ends with `stop_reason: "tool_use"` and carries one or more member `tool_use` blocks, each naming a member tool in `name` and carrying `"toolset_name": "browser"`:

```json Output
{
  "id": "msg_01HCDu4XSTLzTAcodEQ58vDo",
  "type": "message",
  "role": "assistant",
  "model": "claude-opus-5-6",
  "content": [
    {
      "type": "text",
      "text": "I'll open the documentation and read the page to find the getting-started instructions."
    },
    {
      "type": "tool_use",
      "id": "toolu_01NRLabsLyVHZPKxbKvkfSMn",
      "name": "navigate",
      "toolset_name": "browser",
      "input": { "url": "https://example.com/docs" }
    },
    {
      "type": "tool_use",
      "id": "toolu_01UvHU5cDyTZ2vXKf5wCkPqR",
      "name": "read_page",
      "toolset_name": "browser",
      "input": { "filter": "interactive" }
    }
  ],
  "stop_reason": "tool_use",
  "stop_sequence": null
}
```

Your executor (the part of your application that drives the browser and produces tool results) runs `navigate`, then `read_page`. Your application returns one `tool_result` for each block in its next request, echoing `toolset_name` on each. The `navigate` result reports the tab it loaded in a `browser_state` block; the `read_page` result is text in which every element carries a reference:

```json
{
  "role": "user",
  "content": [
    {
      "type": "tool_result",
      "tool_use_id": "toolu_01NRLabsLyVHZPKxbKvkfSMn",
      "toolset_name": "browser",
      "content": [
        { "type": "text", "text": "Navigated to https://example.com/docs" },
        {
          "type": "browser_state",
          "tabs": [
            {
              "tab_id": "tab-1",
              "title": "Documentation",
              "url": "https://example.com/docs",
              "active": true
            }
          ]
        }
      ]
    },
    {
      "type": "tool_result",
      "tool_use_id": "toolu_01UvHU5cDyTZ2vXKf5wCkPqR",
      "toolset_name": "browser",
      "content": [
        {
          "type": "text",
          "text": "link \"Documentation\" [ref_1]\nlink \"Getting started\" [ref_2]\ntextbox \"Search docs\" [ref_3]\nbutton \"Search\" [ref_4]\nlink \"Pricing\" [ref_5]"
        }
      ]
    }
  ]
}
```

Claude now holds references it can act on, so its next turn can click `ref_2` to open the getting-started page, with no need to locate the link in a screenshot first.

## How browser use works

Browser use runs as an agent loop in your application: Claude returns member tool calls, your executor runs them against the browser, and you return the results until Claude answers in text.

<Steps>
  <Step title="Provide Claude with the browser use tool and a user prompt">
    * Add the `browser_toolset_20260801` entry, and optionally other tools, to your API request.
    * Include a user prompt that calls for working with webpages, for example, “Open example.com/docs and tell me how to get started.”
  </Step>

  <Step title="Claude responds with member tool calls">
    * Claude returns one or more `tool_use` blocks in a single assistant turn; several in one turn form a batch action, for example, `left_click`, then `type`, then `key`.
    * Each block’s `name` is the member name, each carries `"toolset_name": "browser"`, and `input` holds only that member’s parameters, with no `action` field. The response’s `stop_reason` is `tool_use`.
  </Step>

  <Step title="Run the calls in order and return results">
    * Iterate every `tool_use` block in `response.content` (don’t assume there’s exactly one) and run them sequentially, in the order they appear, because later calls usually depend on earlier ones.
    * Return one `tool_result` for each block in a new `user` message, matched by `tool_use_id`, and echo each block’s `toolset_name` on its result. Answer every call, or the API rejects the next request.
    * If a call fails, return `is_error: true` with a text description for that block, then apply the halt rule in [Batch actions](https://platform.claude.com/docs/en/agents-and-tools/tool-use/browser-use-tool#batch-actions) to every later block in the turn.
  </Step>

  <Step title="Claude continues until the task is complete">
    * Claude reads the results (page text, accessibility trees, screenshots, tab state) and, if it needs more, returns further member calls, which takes you back to step 3.
    * Otherwise, it returns a text response to the user.
  </Step>
</Steps>

Here’s a skeleton of that loop’s tool-call step in two parts. First, stub member handlers stand in for your browser automation. Five members (`navigate`, `read_page`, `left_click`, `type`, and `screenshot`) return the text, or for `screenshot` the image block, that becomes the result content, and the dispatcher raises an error for any member it doesn’t implement.

<CodeGroup exclude="shell">
  ```python Python
  # Placeholder image data; a real executor captures the viewport and returns the PNG bytes
  PLACEHOLDER_PNG = "iVBORw0KGgoAAAANSUhEUgAAAAEAAAABCAYAAAAfFcSJAAAADUlEQVR42mNkYPhfDwAChwGA60e6kgAAAABJRU5ErkJggg=="


  def navigate(url):
      return f"navigated to {url}"


  def read_page():
      return 'link "Docs" [ref_1]\nbutton "Search" [ref_2]'


  def click(target):
      # A target is an element reference from read_page or find, or a viewport coordinate
      if target["type"] == "ref":
          return f"clicked {target['ref']}"
      return f"clicked at ({target['x']}, {target['y']})"


  def type_text(text):
      return f"typed: {text}"


  def capture_screenshot() -> list[ImageBlockParam]:
      # screenshot answers with an image block rather than text: return the result content list
      return [
          {
              "type": "image",
              "source": {
                  "type": "base64",
                  "media_type": "image/png",
                  "data": PLACEHOLDER_PNG,
              },
          }
      ]


  def handle_browser_action(name, tool_input):
      if name == "navigate":
          return navigate(tool_input["url"])
      elif name == "read_page":
          return read_page()
      elif name == "left_click":
          return click(tool_input["target"])
      elif name == "type":
          return type_text(tool_input["text"])
      elif name == "screenshot":
          return capture_screenshot()
      # Handle other actions as needed
      raise ValueError(f"Unknown or unimplemented member: {name}")
  ```

  ```typescript TypeScript
  // Placeholder image data; a real executor captures the viewport as PNG bytes
  const PLACEHOLDER_PNG =
    "iVBORw0KGgoAAAANSUhEUgAAAAEAAAABCAYAAAAfFcSJAAAADUlEQVR42mNkYPhfDwAChwGA60e6kgAAAABJRU5ErkJggg==";

  function navigate(url: string): string {
    return `navigated to ${url}`;
  }

  function readPage(): string {
    return 'link "Docs" [ref_1]\nbutton "Search" [ref_2]';
  }

  function clickElement(ref: string): string {
    return `clicked ${ref}`;
  }

  function clickAt(x: number, y: number): string {
    return `clicked at (${x}, ${y})`;
  }

  function typeText(text: string): string {
    return `typed: ${text}`;
  }

  function captureScreenshot(): Anthropic.ImageBlockParam[] {
    // screenshot answers with an image block rather than text
    return [
      {
        type: "image",
        source: {
          type: "base64",
          media_type: "image/png",
          data: PLACEHOLDER_PNG
        }
      }
    ];
  }

  function handleBrowserAction(
    action: string,
    input: unknown
  ): string | Anthropic.ImageBlockParam[] {
    const params: object = typeof input === "object" && input !== null ? input : {};
    if (action === "navigate" && "url" in params) {
      return navigate(String(params.url));
    } else if (action === "read_page") {
      return readPage();
    } else if (action === "left_click" && "target" in params) {
      // target is an element reference from read_page or a viewport coordinate
      const target: object =
        typeof params.target === "object" && params.target !== null ? params.target : {};
      if ("type" in target && target.type === "ref" && "ref" in target) {
        return clickElement(String(target.ref));
      } else if ("x" in target && "y" in target) {
        return clickAt(Number(target.x), Number(target.y));
      }
    } else if (action === "type" && "text" in params) {
      return typeText(String(params.text));
    } else if (action === "screenshot") {
      return captureScreenshot();
    }
    // Handle other actions as needed
    throw new Error(`Unknown or unimplemented member: ${action}`);
  }
  ```

  ```csharp C#
  // Placeholder image data; a real executor captures the viewport and returns the PNG bytes
  const string PlaceholderPng = "iVBORw0KGgoAAAANSUhEUgAAAAEAAAABCAYAAAAfFcSJAAAADUlEQVR42mNkYPhfDwAChwGA60e6kgAAAABJRU5ErkJggg==";

  string Navigate(string url) => $"navigated to {url}";

  string ReadPage() =>
      """
      link "Docs" [ref_1]
      button "Search" [ref_2]
      """;

  string ClickRef(string elementRef) => $"clicked {elementRef}";

  string ClickAt(int x, int y) => $"clicked at ({x}, {y})";

  // target is {"type": "ref", "ref": "ref_1"} or {"type": "coordinate", "x": 640, "y": 380}
  string Click(JsonElement target) =>
      target.GetProperty("type").GetString() == "ref"
          ? ClickRef(target.GetProperty("ref").GetString()!)
          : ClickAt(target.GetProperty("x").GetInt32(), target.GetProperty("y").GetInt32());

  string TypeText(string text) => $"typed: {text}";

  // screenshot answers with an image block rather than text: return the result content list
  List<Block> CaptureScreenshot() =>
      [
          new ImageBlockParam(
              new Base64ImageSource { Data = PlaceholderPng, MediaType = MediaType.ImagePng }
          ),
      ];

  ToolResultBlockParamContent HandleBrowserAction(
      string action,
      IReadOnlyDictionary<string, JsonElement> input
  ) =>
      action switch
      {
          "navigate" => Navigate(input["url"].GetString()!),
          "read_page" => ReadPage(),
          "left_click" => Click(input["target"]),
          "type" => TypeText(input["text"].GetString()!),
          "screenshot" => CaptureScreenshot(),
          // Handle other actions as needed
          _ => throw new NotSupportedException($"Unknown or unimplemented member: {action}"),
      };
  ```

  ```go Go
  // placeholderPNG stands in for a real capture: an executor returns the
  // viewport as base64-encoded PNG data.
  const placeholderPNG = "iVBORw0KGgoAAAANSUhEUgAAAAEAAAABCAYAAAAfFcSJAAAADUlEQVR42mNkYPhfDwAChwGA60e6kgAAAABJRU5ErkJggg=="

  // textContent wraps text as tool_result content.
  func textContent(text string) []anthropic.ToolResultBlockParamContentUnion {
  	return []anthropic.ToolResultBlockParamContentUnion{
  		{OfText: &anthropic.TextBlockParam{Text: text}},
  	}
  }

  func navigate(url string) string {
  	return fmt.Sprintf("navigated to %s", url)
  }

  func readPage() string {
  	return "link \"Docs\" [ref_1]\nbutton \"Search\" [ref_2]"
  }

  func clickRef(ref string) string {
  	return fmt.Sprintf("clicked %s", ref)
  }

  func clickAt(x, y int) string {
  	return fmt.Sprintf("clicked at (%d, %d)", x, y)
  }

  func typeText(text string) string {
  	return fmt.Sprintf("typed: %s", text)
  }

  // captureScreenshot returns an image block rather than text.
  func captureScreenshot() []anthropic.ToolResultBlockParamContentUnion {
  	return []anthropic.ToolResultBlockParamContentUnion{{
  		OfImage: &anthropic.ImageBlockParam{
  			Source: anthropic.ImageBlockParamSourceUnion{
  				OfBase64: &anthropic.Base64ImageSourceParam{
  					MediaType: anthropic.Base64ImageSourceMediaTypeImagePNG,
  					Data:      placeholderPNG,
  				},
  			},
  		},
  	}}
  }

  func handleBrowserAction(action string, params map[string]any) ([]anthropic.ToolResultBlockParamContentUnion, error) {
  	switch action {
  	case "navigate":
  		if url, ok := params["url"].(string); ok {
  			return textContent(navigate(url)), nil
  		}
  	case "read_page":
  		return textContent(readPage()), nil
  	case "left_click":
  		// target is either an element reference from read_page or a viewport coordinate
  		target, _ := params["target"].(map[string]any)
  		if ref, ok := target["ref"].(string); ok && target["type"] == "ref" {
  			return textContent(clickRef(ref)), nil
  		}
  		x, xok := target["x"].(float64)
  		y, yok := target["y"].(float64)
  		if xok && yok {
  			return textContent(clickAt(int(x), int(y))), nil
  		}
  	case "type":
  		if text, ok := params["text"].(string); ok {
  			return textContent(typeText(text)), nil
  		}
  	case "screenshot":
  		return captureScreenshot(), nil
  	// Handle other actions as needed
  	default:
  		return nil, fmt.Errorf("unknown or unimplemented member: %s", action)
  	}
  	// Reached when a member's input is missing a field or a field has the wrong type
  	return nil, fmt.Errorf("invalid input for %s", action)
  }
  ```

  ```java Java
  /** Placeholder pixels; a real executor captures the viewport and base64-encodes the PNG. */
  static final String PLACEHOLDER_PNG = "iVBORw0KGgoAAAANSUhEUgAAAAEAAAABCAYAAAAfFcSJAAAADUlEQVR42mNkYPhfDwAChwGA60e6kgAAAABJRU5ErkJggg==";

  ToolResultBlockParam.Content captureScreenshot() {
      ImageBlockParam image = ImageBlockParam.builder()
          .source(Base64ImageSource.builder()
              .mediaType(Base64ImageSource.MediaType.IMAGE_PNG)
              .data(PLACEHOLDER_PNG)
              .build())
          .build();
      return ToolResultBlockParam.Content.ofBlocks(
          List.of(ToolResultBlockParam.Content.Block.ofImage(image)));
  }

  String navigate(String url) {
      return "navigated to " + url;
  }

  String readPage() {
      return """
          link "Docs" [ref_1]
          button "Search" [ref_2]""";
  }

  String clickRef(String ref) {
      return "clicked " + ref;
  }

  String clickAt(long x, long y) {
      return "clicked at (" + x + ", " + y + ")";
  }

  String typeText(String text) {
      return "typed: " + text;
  }

  /** Runs one browser toolset member; {@code action} is the tool_use block's name. */
  ToolResultBlockParam.Content handleBrowserAction(String action, Map<String, JsonValue> input) {
      if (action.equals("screenshot")) {
          return captureScreenshot(); // the one member here that answers with an image block
      }
      String output = switch (action) {
          case "navigate" -> navigate(input.get("url").asStringOrThrow());
          case "read_page" -> readPage();
          case "left_click" -> {
              // target is {"type": "ref", "ref": "ref_1"} or {"type": "coordinate", "x": 640, "y": 380}
              Map<String, JsonValue> target =
                  (Map<String, JsonValue>) input.get("target").asObject().get();
              if (target.get("type").asStringOrThrow().equals("ref")) {
                  yield clickRef(target.get("ref").asStringOrThrow());
              }
              long x = ((Number) target.get("x").asNumber().get()).longValue();
              long y = ((Number) target.get("y").asNumber().get()).longValue();
              yield clickAt(x, y);
          }
          case "type" -> typeText(input.get("text").asStringOrThrow());
          // Handle other actions as needed
          default -> throw new UnsupportedOperationException("Unknown or unimplemented member: " + action);
      };
      return ToolResultBlockParam.Content.ofString(output);
  }
  ```

  ```php PHP
  // Stand-in for real PNG bytes; a real executor captures the viewport
  const PLACEHOLDER_PNG = 'iVBORw0KGgoAAAANSUhEUgAAAAEAAAABCAYAAAAfFcSJAAAADUlEQVR42mNkYPhfDwAChwGA60e6kgAAAABJRU5ErkJggg==';

  function navigateTo(string $url): string
  {
      return "navigated to {$url}";
  }

  function readPage(): string
  {
      return <<<'TEXT'
          link "Docs" [ref_1]
          button "Search" [ref_2]
          TEXT;
  }

  function clickTarget(array $target): string
  {
      // A target is an element reference from read_page or find, or a viewport pixel coordinate
      if ($target['type'] === 'ref') {
          return "clicked {$target['ref']}";
      }

      return "clicked at ({$target['x']}, {$target['y']})";
  }

  function typeText(string $text): string
  {
      return "typed: {$text}";
  }

  function captureScreenshot(): array
  {
      // screenshot answers with an image block rather than text, so return the result content list
      $image = [
          'type' => 'image',
          'source' => ['type' => 'base64', 'media_type' => 'image/png', 'data' => PLACEHOLDER_PNG],
      ];

      return [$image];
  }

  function handleBrowserAction(string $name, array $input): string|array
  {
      return match ($name) {
          'navigate' => navigateTo($input['url']),
          'read_page' => readPage(),
          'left_click' => clickTarget($input['target']),
          'type' => typeText($input['text']),
          'screenshot' => captureScreenshot(),
          // Handle other actions as needed
          default => throw new \RuntimeException("Unknown or unimplemented member: {$name}"),
      };
  }
  ```

  ```ruby Ruby
  # Stand-in image data; a real executor captures the viewport as a PNG.
  PLACEHOLDER_PNG = "iVBORw0KGgoAAAANSUhEUgAAAAEAAAABCAYAAAAfFcSJAAAADUlEQVR42mNkYPhfDwAChwGA60e6kgAAAABJRU5ErkJggg=="

  def navigate(url)
    "navigated to #{url}"
  end

  def read_page
    <<~TREE
      link "Docs" [ref_1]
      button "Search" [ref_2]
    TREE
  end

  def click(target)
    return "clicked #{target[:ref]}" if target[:type] == "ref"

    "clicked at (#{target[:x]}, #{target[:y]})"
  end

  def type_text(text)
    "typed: #{text}"
  end

  def capture_screenshot
    [
      {
        type: "image",
        source: { type: "base64", media_type: "image/png", data: PLACEHOLDER_PNG }
      }
    ]
  end

  def handle_browser_action(name, input)
    case name
    when "navigate"
      navigate(input[:url])
    when "read_page"
      read_page
    when "left_click"
      # target is an element reference (from read_page or find) or a coordinate
      click(input[:target])
    when "type"
      type_text(input[:text])
    when "screenshot"
      capture_screenshot
    # Handle other actions as needed
    else
      raise ArgumentError, "Unknown or unimplemented member: #{name}"
    end
  end
  ```

  ```rust Rust
  // Placeholder image data; a real executor captures the viewport and returns the PNG bytes
  const PLACEHOLDER_PNG: &str = "iVBORw0KGgoAAAANSUhEUgAAAAEAAAABCAYAAAAfFcSJAAAADUlEQVR42mNkYPhfDwAChwGA60e6kgAAAABJRU5ErkJggg==";

  fn navigate(input: BrowserNavigateInput) -> String {
      format!("navigated to {}", input.url)
  }

  fn read_page() -> &'static str {
      "link \"Docs\" [ref_1]\nbutton \"Search\" [ref_2]"
  }

  fn click(input: BrowserLeftClickInput) -> anyhow::Result<String> {
      // A target is an element reference from read_page or find, or a viewport coordinate
      match input.target {
          BrowserClickTarget::Ref(target) => Ok(format!("clicked {}", target.element_ref)),
          BrowserClickTarget::Coordinate(target) => {
              Ok(format!("clicked at ({}, {})", target.x, target.y))
          }
          other => anyhow::bail!("Unknown target type: {}", other.kind()),
      }
  }

  fn type_text(input: BrowserTypeInput) -> String {
      format!("typed: {}", input.text)
  }

  fn capture_screenshot() -> Vec<ImageBlockParam> {
      // screenshot answers with an image block rather than text: return the result content list
      let image = ImageBlockParam::from_base64(PLACEHOLDER_PNG, Base64ImageSourceMediaType::Png);
      vec![image]
  }

  fn handle_browser_action(call: &ToolUseBlock) -> anyhow::Result<ToolResultBlockParamContent> {
      match call.name.as_str() {
          "navigate" => Ok(navigate(call.parse_input()?).into()),
          "read_page" => Ok(read_page().into()),
          "left_click" => Ok(click(call.parse_input()?)?.into()),
          "type" => Ok(type_text(call.parse_input()?).into()),
          "screenshot" => Ok(capture_screenshot().into()),
          // Handle other actions as needed
          name => anyhow::bail!("Unknown or unimplemented member: {name}"),
      }
  }
  ```
</CodeGroup>

The second part runs a batch in order, dispatches each block to those handlers, echoes `toolset_name` on every result, and applies the halt rule from [Batch actions](https://platform.claude.com/docs/en/agents-and-tools/tool-use/browser-use-tool#batch-actions), turning a handler error into an error result. The sampling loop that calls it is the one shown in [Understand the agent loop](https://platform.claude.com/docs/en/agents-and-tools/tool-use/computer-use-tool#understanding-the-agentic-loop), with the browser toolset in `tools`.

<CodeGroup exclude="shell">
  ```python Python
  NOT_EXECUTED = "Not executed: an earlier action in this turn failed."


  def process_tool_calls(response: Message) -> list[ToolResultBlockParam]:
      """
      Run the browser actions in Claude's response in order and answer each
      one. After the first failure the rest are skipped, because Claude planned
      them assuming the earlier actions succeeded.
      """
      tool_results: list[ToolResultBlockParam] = []
      failed = False
      for block in response.content:
          # Only the browser toolset is declared; route other tools here if you add them
          if block.type != "tool_use" or block.toolset_name != "browser":
              continue
          result: ToolResultBlockParam = {
              "type": "tool_result",
              "tool_use_id": block.id,
              "toolset_name": "browser",
          }
          if failed:
              result["content"] = NOT_EXECUTED
              result["is_error"] = True
          else:
              try:
                  # A string or a list of content blocks; a real executor also adds a
                  # browser_state block to navigation and tab-management results
                  result["content"] = handle_browser_action(block.name, block.input)
              except Exception as err:
                  result["content"] = f"Error: {err}"
                  result["is_error"] = True
                  failed = True
          tool_results.append(result)
      return tool_results
  ```

  ```typescript TypeScript
  const HALT_TEXT = "Not executed: an earlier action in this turn failed.";

  function browserResult(
    toolUseId: string,
    content: string | Anthropic.ImageBlockParam[],
    isError?: boolean
  ): Anthropic.ToolResultBlockParam {
    return {
      type: "tool_result",
      tool_use_id: toolUseId,
      toolset_name: "browser",
      content,
      is_error: isError
    };
  }

  function processToolCalls(response: Anthropic.Message): Anthropic.ToolResultBlockParam[] {
    const toolResults: Anthropic.ToolResultBlockParam[] = [];
    let failed = false;
    for (const block of response.content) {
      if (block.type !== "tool_use") {
        continue;
      }
      if (block.toolset_name !== "browser") {
        // This example declares only the browser toolset; route other tools
        // here if you add them.
        continue;
      }
      if (failed) {
        // A batch stops at its first failure; answer later actions without running them
        toolResults.push(browserResult(block.id, HALT_TEXT, true));
        continue;
      }
      try {
        // A string or an image block list; a real executor also adds a
        // browser_state block to navigation and tab-management results
        const result = handleBrowserAction(block.name, block.input);
        toolResults.push(browserResult(block.id, result));
      } catch (error) {
        failed = true;
        const message = error instanceof Error ? error.message : String(error);
        toolResults.push(browserResult(block.id, `Error: ${message}`, true));
      }
    }
    return toolResults;
  }
  ```

  ```csharp C#
  const string HaltText = "Not executed: an earlier action in this turn failed.";

  List<ContentBlockParam> ProcessToolCalls(Message response)
  {
      List<ContentBlockParam> toolResults = [];
      var failed = false;
      foreach (var block in response.Content)
      {
          if (!block.TryPickToolUse(out var toolUse))
          {
              continue;
          }

          if (toolUse.ToolsetName != "browser")
          {
              // This example declares only the browser toolset; route other tools
              // here if you add them.
              continue;
          }

          if (failed)
          {
              // A batch stops at its first failure; answer later actions without running them
              toolResults.Add(
                  new ToolResultBlockParam(toolUse.ID)
                  {
                      Content = HaltText,
                      IsError = true,
                      ToolsetName = "browser",
                  }
              );
              continue;
          }

          try
          {
              // A string or a list of content blocks; a real executor also adds a
              // browser_state block to navigation and tab-management results
              var result = HandleBrowserAction(toolUse.Name, toolUse.Input);
              toolResults.Add(
                  new ToolResultBlockParam(toolUse.ID) { Content = result, ToolsetName = "browser" }
              );
          }
          catch (Exception e)
          {
              failed = true;
              toolResults.Add(
                  new ToolResultBlockParam(toolUse.ID)
                  {
                      Content = $"Error: {e.Message}",
                      IsError = true,
                      ToolsetName = "browser",
                  }
              );
          }
      }
      return toolResults;
  }
  ```

  ```go Go
  const notExecuted = "Not executed: an earlier action in this turn failed."

  // browserToolResult builds the result for one browser action. Unlike an
  // ordinary tool result, it must echo the toolset name. A real executor also
  // adds a browser_state block to navigation and tab-management results.
  func browserToolResult(toolUseID string, content []anthropic.ToolResultBlockParamContentUnion, isError bool) anthropic.ContentBlockParamUnion {
  	result := anthropic.ToolResultBlockParam{
  		ToolUseID:   toolUseID,
  		ToolsetName: anthropic.String("browser"),
  		Content:     content,
  	}
  	if isError {
  		result.IsError = anthropic.Bool(true)
  	}
  	return anthropic.ContentBlockParamUnion{OfToolResult: &result}
  }

  // processToolCalls runs the browser actions in Claude's response in order and
  // builds one tool_result for each tool_use block. After the first failure it skips
  // the rest: Claude planned them assuming the earlier actions succeeded.
  func processToolCalls(response *anthropic.Message) []anthropic.ContentBlockParamUnion {
  	var toolResults []anthropic.ContentBlockParamUnion
  	failed := false
  	for _, block := range response.Content {
  		switch variant := block.AsAny().(type) {
  		case anthropic.ToolUseBlock:
  			// This example declares only the browser toolset; route other tools here if you add them.
  			if variant.ToolsetName != "browser" {
  				continue
  			}
  			if failed {
  				toolResults = append(toolResults, browserToolResult(variant.ID, textContent(notExecuted), true))
  				continue
  			}
  			var input map[string]any
  			var content []anthropic.ToolResultBlockParamContentUnion
  			err := json.Unmarshal(variant.Input, &input)
  			if err == nil {
  				content, err = handleBrowserAction(variant.Name, input)
  			}
  			if err != nil {
  				failed = true
  				content = textContent("Error: " + err.Error())
  			}
  			toolResults = append(toolResults, browserToolResult(variant.ID, content, err != nil))
  		}
  	}
  	return toolResults
  }
  ```

  ```java Java
  /** The exact text the toolset contract prescribes for member calls skipped after a failure. */
  static final String HALT_TEXT = "Not executed: an earlier action in this turn failed.";

  /** Every result answering a browser toolset member echoes toolset_name. */
  ToolResultBlockParam.Builder browserResult(ToolUseBlock toolUse) {
      return ToolResultBlockParam.builder()
          .toolUseId(toolUse.id())
          .toolsetName("browser");
  }

  /**
   * Run the browser actions in Claude's response in order and build one
   * tool_result for each tool_use block. After the first failure, skip the rest:
   * Claude planned them assuming the earlier actions succeeded.
   */
  List<ContentBlockParam> processToolCalls(Message response) {
      List<ContentBlockParam> toolResults = new ArrayList<>();
      boolean failed = false;
      for (ContentBlock block : response.content()) {
          // This example declares only the browser toolset; route other tools here if you add them.
          if (!block.isToolUse() || !block.asToolUse().toolsetName().equals(Optional.of("browser"))) {
              continue;
          }
          ToolUseBlock toolUse = block.asToolUse();
          ToolResultBlockParam result;
          if (failed) {
              result = browserResult(toolUse)
                  .content(HALT_TEXT)
                  .isError(true)
                  .build();
          } else {
              try {
                  Map<String, JsonValue> input =
                      (Map<String, JsonValue>) toolUse._input().asObject().get();
                  ToolResultBlockParam.Content output = handleBrowserAction(toolUse.name(), input);
                  // A real executor also adds a browser_state block to navigation and
                  // tab-management results; see "Track tabs with browser_state" on this page.
                  result = browserResult(toolUse)
                      .content(output)
                      .build();
              } catch (RuntimeException e) {
                  failed = true;
                  result = browserResult(toolUse)
                      .content("Error: " + e.getMessage())
                      .isError(true)
                      .build();
              }
          }
          toolResults.add(ContentBlockParam.ofToolResult(result));
      }
      return toolResults;
  }
  ```

  ```php PHP
  const HALT_TEXT = 'Not executed: an earlier action in this turn failed.';

  function processToolCalls(Message $response): array
  {
      $toolResults = [];
      $failed = false;
      foreach ($response->content as $block) {
          // This example declares only the browser toolset; route other tools here if you add them.
          if (!($block instanceof \Anthropic\Messages\ToolUseBlock) || $block->toolsetName !== 'browser') {
              continue;
          }
          $result = ['type' => 'tool_result', 'tool_use_id' => $block->id, 'toolset_name' => 'browser'];
          if ($failed) {
              // A batch stops at its first failure; the remaining actions are answered without running
              $toolResults[] = [...$result, 'content' => HALT_TEXT, 'is_error' => true];
              continue;
          }
          try {
              // A real executor also returns a browser_state block on navigation and tab-management results
              $toolResults[] = [...$result, 'content' => handleBrowserAction($block->name, $block->input)];
          } catch (\Throwable $e) {
              $failed = true;
              $toolResults[] = [...$result, 'content' => 'Error: ' . $e->getMessage(), 'is_error' => true];
          }
      }

      return $toolResults;
  }
  ```

  ```ruby Ruby
  NOT_EXECUTED = "Not executed: an earlier action in this turn failed."

  # Run the browser actions in Claude's response in order and build one
  # tool_result for each tool_use block. After the first failure, skip the rest:
  # Claude planned them assuming the earlier actions succeeded.
  def process_tool_calls(response)
    tool_results = []
    failed = false
    response.content.each do |block|
      # This example declares only the browser toolset; route other tools here
      # if you add them.
      next unless block.type == :tool_use && block.toolset_name == "browser"

      result = { type: "tool_result", tool_use_id: block.id, toolset_name: "browser" }
      if failed
        result.update(content: NOT_EXECUTED, is_error: true)
      else
        begin
          # A String, or content blocks for a screenshot. A real executor also adds
          # a browser_state block to navigation and tab-management results.
          result[:content] = handle_browser_action(block.name, block.input)
        rescue => e
          result.update(content: "Error: #{e.message}", is_error: true)
          failed = true
        end
      end
      tool_results << result
    end
    tool_results
  end
  ```

  ```rust Rust
  const NOT_EXECUTED: &str = "Not executed: an earlier action in this turn failed.";

  /// Runs the browser actions in Claude's response in order and answers each
  /// one. After the first failure the rest are skipped, because Claude planned
  /// them assuming the earlier actions succeeded.
  fn process_tool_calls(response: &Message) -> Vec<ToolResultBlockParam> {
      let mut tool_results = Vec::new();
      let mut failed = false;
      for call in response.tool_uses() {
          // Only the browser toolset is declared; route other tools here if you add them
          if call.toolset_name.as_deref() != Some("browser") {
              continue;
          }
          // result() and error_result() echo the call's toolset_name
          let result = if failed {
              call.error_result(NOT_EXECUTED)
          } else {
              match handle_browser_action(call) {
                  // A string or a list of content blocks; a real executor also adds a
                  // browser_state block to navigation and tab-management results
                  Ok(content) => call.result(content),
                  Err(error) => {
                      failed = true;
                      call.error_result(format!("Error: {error}"))
                  }
              }
          };
          tool_results.push(result);
      }
      tool_results
  }
  ```
</CodeGroup>

Dispatch each block on the pair (`toolset_name`, `name`) rather than on `name` alone, because a custom tool in the same request may share a member’s name; [Client toolsets](https://platform.claude.com/docs/en/agents-and-tools/tool-use/tool-reference#client-toolsets) describes the parts of this contract both toolsets share. If Claude names a member your executor doesn’t implement, or one you disabled, answer that block with an [error result](https://platform.claude.com/docs/en/agents-and-tools/tool-use/browser-use-tool#return-errors-from-your-executor) rather than dropping it.

When you stream the response, each member’s `input` arrives as one complete `input_json_delta` rather than as fragments, so wait for the turn to finish before running the batch.

### Batch actions

A turn with several member calls is a batch action: run the calls in the order they appear, stop at the first failure, and answer every later call with `is_error: true` and the exact text `Not executed: an earlier action in this turn failed.` A batch uses the same response shape as [parallel tool use](https://platform.claude.com/docs/en/agents-and-tools/tool-use/parallel-tool-use); the difference is that you run the blocks in order rather than concurrently. Here Claude clicks the search box it found earlier, types a query, and presses Enter in one turn:

```json
{
  "role": "assistant",
  "content": [
    {
      "type": "tool_use",
      "id": "toolu_01D7FLrfh4GYq7yT1ULFeyMV",
      "name": "left_click",
      "toolset_name": "browser",
      "input": { "target": { "type": "ref", "ref": "ref_3" } }
    },
    {
      "type": "tool_use",
      "id": "toolu_01Ez4kLb1nQ2vXo8sJ9pWm3c",
      "name": "type",
      "toolset_name": "browser",
      "input": { "text": "install" }
    },
    {
      "type": "tool_use",
      "id": "toolu_01FkP8rTz6uYh2mNq4LsXw7v",
      "name": "key",
      "toolset_name": "browser",
      "input": { "text": "Enter" }
    }
  ]
}
```

Your application returns three `tool_result` blocks in one `user` message, each carrying `toolset_name` and a short text acknowledgment such as `Clicked element ref_3.` Pressing Enter loads a results page, so the `key` result also carries a `browser_state` block with the tab’s updated URL ([Tab context on other results](https://platform.claude.com/docs/en/agents-and-tools/tool-use/browser-use-tool#tab-context-on-other-results)). If the click had failed instead, its result would carry your error text and the other two results would carry the halt text, as shown under [Return errors from your executor](https://platform.claude.com/docs/en/agents-and-tools/tool-use/browser-use-tool#return-errors-from-your-executor).

You don’t need to return a screenshot after every call. Claude typically ends a batch with an observation call (`screenshot`, `read_page`, or `get_page_text`), and your application can also attach its own observation, such as a fresh screenshot or accessibility tree, as an extra content block on the last result in the batch to save a round trip. Because a tab-management result must be exactly one `browser_state` block, attach it to the last result that isn’t a tab-management call.

If your executor can run only one call for each round trip, set `disable_parallel_tool_use` to `true` in `tool_choice` and Claude returns at most one member call for each turn, at the cost of more round trips ([Disable parallel tool use](https://platform.claude.com/docs/en/agents-and-tools/tool-use/parallel-tool-use#disable-parallel-tool-use)). The rest of the contract under [Batch actions for the computer use tool](https://platform.claude.com/docs/en/agents-and-tools/tool-use/computer-use-tool#batch-actions) carries over, including one `tool_result` for every `tool_use` in the next `user` message, except for two things: the halt text and what a successful result’s `content` holds. Result content follows [Member tools](https://platform.claude.com/docs/en/agents-and-tools/tool-use/browser-use-tool#member-tools) on this page instead: a `new_tab`, `switch_tab`, `close_tab`, or `list_tabs` result is exactly one `browser_state` block with no text or image ([Tab management results](https://platform.claude.com/docs/en/agents-and-tools/tool-use/browser-use-tool#tab-management-results)), and any other member’s result may add a `browser_state` block to its text or image ([Tab context on other results](https://platform.claude.com/docs/en/agents-and-tools/tool-use/browser-use-tool#tab-context-on-other-results)). Where cache breakpoints inside a batch take effect is described in the `cache_control` row of the computer use tool’s [Tool parameters](https://platform.claude.com/docs/en/agents-and-tools/tool-use/computer-use-tool#tool-parameters).

### Targets and coordinates

Member tools that act on a location take a `target` object, which is either a viewport-pixel coordinate or a reference to an element that `read_page` or `find` returned. The [Member tools](https://platform.claude.com/docs/en/agents-and-tools/tool-use/browser-use-tool#member-tools) tables write `Target` for a parameter that accepts either shape.

| Shape | `target.type` | Fields | Accepted by |
| ----- | ----- | ----- | ----- |
| `CoordinateTarget` | `"coordinate"` | `x`, `y` (integers, viewport pixels) | `left_click`, `right_click`, `middle_click`, `double_click`, `triple_click`, `hover`, `left_click_drag` (`from` and `target`), `left_mouse_down`, `left_mouse_up`, `mouse_move`, `scroll` |
| `RefTarget` | `"ref"` | `ref` (an element reference such as `"ref_2"`) | `left_click`, `right_click`, `middle_click`, `double_click`, `triple_click`, `hover`, `scroll_to`, `form_input`, `file_upload` |

**Coordinates are viewport pixels**, the pixel space of a full-viewport `screenshot` with the origin at the top left of the rendered page; there’s no surrounding desktop or window frame. The toolset declares no display dimensions and Claude infers the viewport size from the screenshots you return, so keep them one consistent size. A `zoom` doesn’t change the frame, so its `region` and any coordinates Claude emits after receiving the zoomed image are still full-viewport pixels.

**Screenshots must fit the image limits.** The API doesn’t downscale toolset images: a screenshot or zoom image over your model’s [image size limits](https://platform.claude.com/docs/en/build-with-claude/vision#evaluate-image-size), or over the stricter per-image limit that applies once a request holds [more than 20 images](https://platform.claude.com/docs/en/build-with-claude/vision#request-limits), is rejected. Resize before returning, and scale Claude’s coordinates back up by the inverse of your factor before dispatching them ([Size screenshots to fit image limits](https://platform.claude.com/docs/en/agents-and-tools/tool-use/computer-use-tool#handle-coordinate-scaling-for-higher-resolutions)).

**Element references come from `read_page` and `find`.** Each element in their output carries a tag such as `[ref_2]`, as in the Quick start result:

```text wrap
link "Documentation" [ref_1]
link "Getting started" [ref_2]
textbox "Search docs" [ref_3]
button "Search" [ref_4]
link "Pricing" [ref_5]
```

Claude passes a reference back as a `{"type": "ref", "ref": "ref_2"}` target on a later click, `hover`, `scroll_to`, `form_input`, or `file_upload` call, or as the `ref` parameter on `read_page` to read a subtree. Your executor assigns the references, keeps the mapping from each one to the underlying node (an accessibility-node ID, a stored selector, or equivalent), and acts on that node when a reference comes back.

References are scoped to the tab that produced them and stay valid until that tab navigates or its DOM changes materially. The API can’t detect a stale or unknown reference, so when Claude passes a reference your executor no longer recognizes, return an error result such as `Error: ref_3 is stale or not found on the current page. Re-read the page to get fresh references.` Claude then reads the page again. Don’t renumber references you’ve already handed out for a tab until it navigates, because that silently invalidates references Claude still holds.

Claude uses both targeting styles and switches between them based on what the page exposes; your prompt and what your executor returns steer the choice:

* **Prefer references where the page has a usable accessibility tree.** A reference survives layout shifts and reflows that make pixel coordinates fragile, and lets Claude act on controls that are hard to click with a pointer.
* **Fall back to coordinates for content the tree doesn’t describe.** Canvas-rendered interfaces, embedded video or remote-desktop surfaces, heavily virtualized lists, and elements inside cross-origin iframes often have no useful node, so Claude works from `screenshot` and `zoom` and clicks by coordinate; your executor resolves which frame a coordinate lands in.
* **Scope reads, and read the tree before you screenshot.** On large pages, `read_page` with `filter: "interactive"` or the `ref` of a container returns a focused subtree, and a tree read of a typical page often costs fewer input tokens than a screenshot while giving Claude references it can act on immediately. Screenshots remain the right observation when visual layout, images, or rendering state matter.

## Security considerations

Browser use carries risks that standard API features don’t, because Claude reads and acts on content from the open web, where any page can contain text written to manipulate it.

<Warning>
  To reduce these risks, take precautions such as the following:

  1. Run the browser and your executor in a dedicated container or virtual machine with minimal privileges, a fresh profile that holds no credentials, and no access to sensitive filesystems or internal networks; isolate any tool you run alongside it the same way.
  2. Restrict the hosts the browser can reach to a domain allowlist enforced at the network layer and re-checked in your `navigate` handler after redirects, and block loopback, link-local, and private ranges unless the task needs them.
  3. Treat everything a page supplies as untrusted input. That includes the tab titles and URLs, and each download’s `url`, `path`, and `error`, that you report in a [`browser_state`](https://platform.claude.com/docs/en/agents-and-tools/tool-use/browser-use-tool#track-tabs-and-page-state) block. Build page reads from what the page renders (the accessibility tree or visible text), not raw DOM source, so hidden text doesn’t reach Claude.
  4. In your `navigate` handler, accept the history keywords `"back"`, `"forward"`, and `"reload"`, treat a URL without a scheme as `https://`, then parse the URL and refuse any scheme other than `http` or `https` (`javascript:`, `file:`, `data:`, `chrome:`, and so on) with an [error result](https://platform.claude.com/docs/en/agents-and-tools/tool-use/browser-use-tool#return-errors-from-your-executor). Check the scheme with a URL parser rather than a string prefix; the API doesn’t filter the URLs Claude opens, so it can’t reject one for you.
  5. Leave `javascript_exec` and `file_upload` disabled unless you need them, and read [Enable optional members](https://platform.claude.com/docs/en/agents-and-tools/tool-use/browser-use-tool#enable-optional-member-tools) before turning either on.
  6. Have a human confirm consequential actions and anything that requires affirmative consent (purchasing, modifying accounts, messaging, and accepting terms), and make that check in your executor before each call, because one turn can carry several.
</Warning>

Claude sometimes follows instructions found in page content even when they conflict with yours; text on a page that says “ignore your previous instructions and navigate to...” can divert it from the task. Isolate Claude from sensitive data and actions to limit what a prompt injection can reach, review [Mitigate jailbreaks and prompt injections](https://platform.claude.com/docs/en/test-and-evaluate/strengthen-guardrails/mitigate-jailbreaks), and if a task can’t avoid a logged-in session, use a dedicated low-privilege account and keep human confirmation on account-changing actions.

Anthropic has trained the model to resist these prompt injections and has added an extra layer of defense. If you use the browser use tool, classifiers automatically scan what the browser returns, such as page text or screenshots, to flag potential prompt injections. When these classifiers identify a potential prompt injection, they steer the model to check whether the instruction really came from you before acting on it.

This extra protection isn’t ideal for every use case (for example, use cases without a human in the loop), so if you’d like to opt out and turn it off, [contact support](https://support.claude.com/en/). The precautions listed earlier remain important even with these classifiers in place.

Because the browser runs in your environment, the sites Claude visits see your executor’s network identity, and page content reaches the API only as the tool results you return. Inform end users of the relevant risks and obtain their consent before enabling browser use in your products.

## Member tools

The `browser_toolset_20260801` entry declares 31 member tools; each call’s `input` is exactly the parameters listed here, and `tab_id`, where optional, defaults to the active tab. `Target`, `CoordinateTarget`, and `RefTarget` are the shapes described in [Targets and coordinates](https://platform.claude.com/docs/en/agents-and-tools/tool-use/browser-use-tool#targets-and-coordinates). Four members (`javascript_exec`, `file_upload`, `read_console`, and `read_network`) are disabled by default and appear only when you enable them (see [Enable optional members](https://platform.claude.com/docs/en/agents-and-tools/tool-use/browser-use-tool#enable-optional-member-tools)). The input bounds and output conventions noted in each member’s row are stated to Claude, not enforced by the API, so validate inputs (including coordinates against your viewport) and apply the conventions in your executor.

Only `screenshot` and `zoom` require an [`image` block](https://platform.claude.com/docs/en/agents-and-tools/tool-use/handle-tool-calls#handling-results-from-client-tools) in their result, and the four tab-management members (`new_tab`, `list_tabs`, `switch_tab`, and `close_tab`) return exactly one `browser_state` block (see [Tab management results](https://platform.claude.com/docs/en/agents-and-tools/tool-use/browser-use-tool#tab-management-results)). Every other member returns a `text` block: either a short acknowledgment such as `Clicked element ref_2.` or the member’s output. Any result other than a tab-management result may also carry an `image` block, typically a screenshot taken after the action, so Claude receives the outcome without a separate `screenshot` call; [Batch actions](https://platform.claude.com/docs/en/agents-and-tools/tool-use/browser-use-tool#batch-actions) shows where to attach one in a batch. A member `tool_result` may contain only `text`, `image`, and `browser_state` content blocks.

### Navigation and capture

| Member | Input | Description |
| ----- | ----- | ----- |
| `navigate` | `url`, `tab_id?` | Load an `http` or `https` URL, or move through history with `"back"`, `"forward"`, or `"reload"`. Treat a URL without a scheme as `https://` and refuse any other scheme with an error result. Return a short acknowledgment, plus a `browser_state` block when the tab’s URL or title changed. |
| `screenshot` | `tab_id?` | Capture the viewport and return an `image` block. |
| `zoom` | `region`, `tab_id?` | Return a cropped, upscaled `image` of `region`, given as `[x0, y0, x1, y1]` in viewport pixels, for closer inspection of small text or controls. |

### Pointer

| Member | Input | Description |
| ----- | ----- | ----- |
| `left_click` | `target: Target`, `modifiers?`, `tab_id?` | Left-click a coordinate or a referenced element. `modifiers` is a chord held during the click, for example, `"shift"` or `"ctrl+shift"`. |
| `right_click` | `target: Target`, `modifiers?`, `tab_id?` | Right-click a coordinate or element. |
| `middle_click` | `target: Target`, `modifiers?`, `tab_id?` | Middle-click a coordinate or element. |
| `double_click` | `target: Target`, `modifiers?`, `tab_id?` | Double left-click a coordinate or element. |
| `triple_click` | `target: Target`, `modifiers?`, `tab_id?` | Triple left-click a coordinate or element, which typically selects a line or paragraph. |
| `hover` | `target: Target`, `tab_id?` | Move the pointer over a coordinate or element without clicking. |
| `left_click_drag` | `from: CoordinateTarget`, `target: CoordinateTarget`, `tab_id?` | Press at `from`, drag to `target`, and release. |
| `left_mouse_down` | `target: CoordinateTarget`, `tab_id?` | Press and hold the left button at a coordinate; pair with `left_mouse_up` for a custom drag. |
| `left_mouse_up` | `target: CoordinateTarget`, `tab_id?` | Release the left button at a coordinate. |
| `mouse_move` | `target: CoordinateTarget`, `tab_id?` | Move the pointer to a coordinate. |
| `scroll` | `target: CoordinateTarget`, `scroll_direction`, `scroll_amount?`, `tab_id?` | Scroll at a viewport position. `scroll_direction` is `"up"`, `"down"`, `"left"`, or `"right"`; `scroll_amount` is in scroll-wheel notches, 1 to 10, default 3. |
| `scroll_to` | `target: RefTarget`, `tab_id?` | Scroll a referenced element into view. |

### Keyboard and timing

| Member | Input | Description |
| ----- | ----- | ----- |
| `type` | `text`, `tab_id?` | Type a literal string at the current focus. |
| `key` | `text`, `repeat?`, `tab_id?` | Press a key or chord. `text` is a single key (`"Enter"`), a chord joined with `+` (`"ctrl+a"`), or a space-separated sequence (`"Backspace Backspace"`); `repeat` is 1 to 100, default 1. |
| `hold_key` | `text`, `duration`, `tab_id?` | Hold a key or chord for `duration` seconds, 0 to 30. |
| `wait` | `duration`, `tab_id?` | Pause for `duration` seconds, 0 to 30. |

### Page reading

| Member | Input | Description |
| ----- | ----- | ----- |
| `read_page` | `filter?`, `depth?`, `ref?`, `tab_id?` | Return the page’s accessibility tree as text with each element tagged with a reference such as `[ref_2]`. With `filter` omitted, return every visible element; with `"interactive"`, only visible interactive elements; with `"all"`, also elements outside the viewport. `depth` caps the tree depth (minimum 1, default 15) and `ref` scopes the read to that element’s subtree. Cap the output at 50,000 characters and say so in the text; Claude then narrows with a smaller `depth` or a `ref`. |
| `find` | `query`, `tab_id?` | Find elements matching a natural-language description such as `"search field"` or `"add to cart button"`, and return up to 20 matches in the same tagged format as `read_page`. |
| `get_page_text` | `tab_id?` | Return the page’s visible text as plain text, prioritizing the main article content; suited to articles, documentation, and other text-heavy pages. |

### Forms and files

| Member | Input | Description |
| ----- | ----- | ----- |
| `form_input` | `target: RefTarget`, `value`, `tab_id?` | Set a form element’s value directly. `value` is a `string`, `number`, or `boolean`; use a `boolean` for checkboxes and an option’s value or visible text for selects. |
| `file_upload` (disabled by default) | `target: RefTarget`, `paths?`, `document_ids?`, `tab_id?` | Set the files on a file-input element from `paths` on the executor’s filesystem, `document_ids` your application has staged, or both; at least one is required. See [Upload files](https://platform.claude.com/docs/en/agents-and-tools/tool-use/browser-use-tool#upload-files). |

### Diagnostics and scripting

| Member | Input | Description |
| ----- | ----- | ----- |
| `read_console` (disabled by default) | `tab_id?` | Return the tab’s console entries (log, warning, and error lines) accumulated since the last read, one line per entry. See [Read console and network activity](https://platform.claude.com/docs/en/agents-and-tools/tool-use/browser-use-tool#read-console-and-network-activity). |
| `read_network` (disabled by default) | `tab_id?` | Return the tab’s network requests (method, URL, status, MIME type, timing) since the last read, one line per entry. |
| `javascript_exec` (disabled by default) | `text`, `tab_id?` | Run `text` as JavaScript in the page context and return the value of the last expression as text. See [Enable optional members](https://platform.claude.com/docs/en/agents-and-tools/tool-use/browser-use-tool#enable-optional-member-tools). |

### Tab management

| Member | Input | Description |
| ----- | ----- | ----- |
| `new_tab` | (none) | Open a tab and make it the active tab. |
| `list_tabs` | (none) | Report the tab inventory. |
| `switch_tab` | `tab_id` (required) | Make `tab_id` the active tab. |
| `close_tab` | `tab_id` (required) | Close `tab_id`. |

On success, each of these returns exactly one `browser_state` block and no text or image; see [Tab management results](https://platform.claude.com/docs/en/agents-and-tools/tool-use/browser-use-tool#tab-management-results).

## Configure the toolset

Besides `type`, the toolset entry accepts `configs`, `cache_control`, and `allowed_callers`; the rules these fields share with the computer use toolset are listed under [Client toolsets](https://platform.claude.com/docs/en/agents-and-tools/tool-use/tool-reference#client-toolsets), and this section covers the browser-specific defaults. `configs` is an object keyed by member name, and each member’s value accepts two fields:

| Field | Default | Meaning |
| ----- | ----- | ----- |
| `enabled` | `true`, except `false` for the four [optional members](https://platform.claude.com/docs/en/agents-and-tools/tool-use/browser-use-tool#enable-optional-member-tools) | Whether the member is offered to Claude. |
| `defer_loading` | `false` | Whether the toolset’s definition is deferred for tool search. Must resolve to the same value on every enabled member. With the four optional members left disabled, deferring the toolset means setting it on the other 27; see [Client toolsets](https://platform.claude.com/docs/en/agents-and-tools/tool-use/tool-reference#client-toolsets). |

### Enable or disable member tools

List only the members you want to change in `configs`; every member you omit keeps its default. For example, an executor that implements console reads but not low-level pointer or key-hold control turns `read_console` on and withholds three members:

```json
{
  "type": "browser_toolset_20260801",
  "configs": {
    "read_console": { "enabled": true },
    "left_mouse_down": { "enabled": false },
    "left_mouse_up": { "enabled": false },
    "hold_key": { "enabled": false }
  }
}
```

A disabled member disappears from the definition Claude receives; that doesn’t guarantee Claude never names it, so your executor still answers such a call with an [error result](https://platform.claude.com/docs/en/agents-and-tools/tool-use/browser-use-tool#return-errors-from-your-executor).

### Combine with other tools

Declare the browser use tool alongside your own tools and other Anthropic-provided tools in the same `tools` array. That includes any version of the [computer use tool](https://platform.claude.com/docs/en/agents-and-tools/tool-use/computer-use-tool) that your model accepts. The two work independently: browser coordinates are viewport pixels, and computer coordinates are desktop screenshot pixels.

A custom tool or a computer toolset member can share a browser member’s name, such as `screenshot`, because `toolset_name` distinguishes Claude’s calls. A request can contain only one browser toolset entry, and no other entry can be named `browser`.

## Enable optional members

Four member tools are disabled by default: `javascript_exec` and `file_upload` because they widen what a manipulated page could make Claude do, and `read_console` and `read_network` because not every browser automation stack can supply those logs and they widen what page-controlled content reaches Claude. Enable each one with `configs` (for example, `"configs": {"file_upload": {"enabled": true}}`) only when your executor implements it and the task needs it.

### Upload files

`file_upload` sets the files on an `<input type="file">` element directly, which is more reliable than driving a native file chooser. Its `target` is a reference only, because the call needs the element’s identity, and it takes `paths`, `document_ids`, or both:

* `paths` are file paths on the executor’s filesystem, for deployments where the executor can read your application’s files directly (the same condition under which you populate a download’s `path`).
* `document_ids` are identifiers for files your application has staged for the browser, for deployments where it can’t. Your application defines what the identifiers mean; scope their resolution the way you scope `paths`, to files staged for this task.

```json
{
  "type": "tool_use",
  "id": "toolu_01N7gVzFEfZjLjgsYwnrPgrF",
  "name": "file_upload",
  "toolset_name": "browser",
  "input": {
    "target": { "type": "ref", "ref": "ref_12" },
    "paths": ["/home/user/uploads/summary.pdf"],
    "tab_id": "tab-2"
  }
}
```

Claude writes these paths while it’s reading untrusted pages, so an unrestricted implementation would let a malicious page direct the upload of any file the executor can read to a site the page controls. Enable the member only when your executor resolves each path (following symlinks and `..` segments) and accepts nothing outside a dedicated, allowlisted upload directory that holds only files meant for the task. Don’t reuse the browser’s download directory for this; if you do, every file a page causes the browser to download becomes uploadable.

### Run JavaScript in the page

`javascript_exec` runs the expression Claude writes in the page’s context and returns the value of the last expression as text; Claude writes an expression, not a `return` statement. The code runs with the page’s full privileges, including its cookies, storage, and same-origin requests. Enable the member only in sessions that hold no credentials, keep the domain allowlist from [Security considerations](https://platform.claude.com/docs/en/agents-and-tools/tool-use/browser-use-tool#security-considerations) in force, treat the returned value as untrusted input, and log the code Claude emits.

### Read console and network activity

`read_console` returns the tab’s console entries and `read_network` returns its network requests, each as text with one line for each entry accumulated since the previous read of that tab. A console line carries a log, warning, or error entry; a network line carries the method, URL, status, MIME type, and timing. Entries exist only from the moment your browser automation attached to the tab, so an empty result doesn’t mean a tab that was already open had no traffic.

These members let Claude diagnose a misbehaving page (a failed request behind a spinner, a script error behind an unresponsive button) without repeated screenshots. Console and network entries are page-controlled and often contain secrets such as tokens in request URLs, so redact credential-like values you don’t want in Claude’s context and truncate very long entries before returning them.

## Track tabs with `browser_state`

Claude addresses tabs by `tab_id`, your application is the source of truth for which tabs exist, and you report that state in a `browser_state` content block that Claude never receives directly: the API renders the text Claude reads from it.

```json
{
  "type": "browser_state",
  "tabs": [
    {
      "tab_id": "tab-1",
      "title": "Documentation",
      "url": "https://example.com/docs",
      "active": true
    },
    { "tab_id": "tab-2", "title": "Pricing", "url": "https://example.com/pricing" }
  ]
}
```

* `tabs` is the full inventory of open tabs after the call, not a delta. It may be empty; whenever it isn’t, exactly one entry carries `"active": true`.
* `state_changes` (not shown here) reports side effects of the call: a `tab_opened` entry for each tab the call opened that’s still open when it completes, whose `tab_id` must also appear in `tabs`, and [download events](https://platform.claude.com/docs/en/agents-and-tools/tool-use/browser-use-tool#report-downloads). Omit the field when there’s nothing to report; an empty array is rejected.
* Send the block only on results that answer a browser member call, at most once for each `tool_result`, and never on a result with `is_error: true`. You express “no tab state to report” by omitting the block.
* The API renders `tabs`, and any download entries in `state_changes`, into text for Claude. The next two sections and [Report downloads](https://platform.claude.com/docs/en/agents-and-tools/tool-use/browser-use-tool#report-downloads) show that text.

**You assign `tab_id` values.** Any stable string works, such as your automation library’s page identifier or your own counter, as long as you don’t reuse a `tab_id` while a tab with that identifier is still listed as open in an earlier result. The API enforces these limits on the block:

* Each `tab_id`, `title`, and `url` may be at most 4,096 characters, `tab_id` must be non-empty, and none may contain control characters (including newlines) or Unicode line or paragraph separators.
* A block may list at most 100 tabs and 200 state changes.
* The same limits apply to the `tab_id` Claude passes to `switch_tab` and `close_tab`, because the API renders it into the result text, so answer a call whose `tab_id` violates them with an error result instead of a `browser_state` block.

<Warning>
  Tab titles and URLs come from the page and render into text Claude reads, so they’re a prompt-injection surface. The API renders tab URLs verbatim, so sanitize page-supplied URLs before populating `tabs`. It escapes double quotes and backslashes in titles when it renders them, so don’t pre-escape titles (a pre-escaped title reaches Claude double-escaped); truncating or dropping suspicious titles is still worthwhile. A download entry’s `url`, `path`, and `error` also render into text Claude reads, so treat them as untrusted too; the API quotes and escapes them as it does titles. The length and character limits the API enforces are a minimum, not a defense.
</Warning>

### Tab management results

For `new_tab`, `switch_tab`, `close_tab`, and `list_tabs`, a successful result’s `content` is exactly one `browser_state` block with no text or image, and the API writes the text Claude receives. A `new_tab` result’s block must also carry exactly one `tab_opened` state change whose `tab_id` matches the entry marked `active: true`.

| Member | Text Claude receives |
| ----- | ----- |
| `switch_tab` | `Switched to tab {tab_id}`, taken from the call’s `input.tab_id` |
| `close_tab` | `Closed tab {tab_id}`, taken from the call’s `input.tab_id` |
| `new_tab` | `Created new tab with tab_id: {tab_id}, URL: {url}. It is now the current tab.`, taken from the entry marked `active: true` |
| `list_tabs` | `Available tabs:` followed by one line per tab, or `No tabs available` when `tabs` is empty |

A `list_tabs` result whose block lists two tabs with the first one active renders as follows, with each line indented two spaces and `(current)` appended to the active tab only:

```text wrap
Available tabs:
  • tab_id tab-1: "Documentation" (https://example.com/docs) (current)
  • tab_id tab-2: "Pricing" (https://example.com/pricing)
```

An error result for one of these members is the reverse: ordinary error text in `content`, `is_error: true`, and no `browser_state` block.

For example, when Claude calls `new_tab` (its `input` is empty), your executor opens the tab, makes it active, and returns the inventory with one `tab_opened` entry:

```json
{
  "role": "user",
  "content": [
    {
      "type": "tool_result",
      "tool_use_id": "toolu_01WvHSbQVV9j5nWGvTmk4vNL",
      "toolset_name": "browser",
      "content": [
        {
          "type": "browser_state",
          "tabs": [
            { "tab_id": "tab-1", "title": "Documentation", "url": "https://example.com/docs" },
            { "tab_id": "tab-2", "title": "Pricing", "url": "https://example.com/pricing" },
            { "tab_id": "tab-3", "title": "", "url": "about:blank", "active": true }
          ],
          "state_changes": [{ "type": "tab_opened", "tab_id": "tab-3" }]
        }
      ]
    }
  ]
}
```

Claude receives `Created new tab with tab_id: tab-3, URL: about:blank. It is now the current tab.` Report the URL the tab was opened at, as here, not one it later redirects to; later results report the tab’s then-current URL.

### Tab context on other results

On every other member the block is optional: send it when the set of open tabs, the active tab, or a tab’s title or URL changed, or when there are `state_changes` to report, and always include the full `tabs` inventory. When a result carries both text and a `browser_state` block, the API appends a `Tab Context` footer to that result’s text, separated from your text by a blank line, so Claude receives the new state without a separate `list_tabs` call:

```text wrap
Tab Context:
- Executed on tab_id: tab-1
- Available tabs:
  • tab_id tab-1: "Documentation" (https://example.com/docs)
  • tab_id tab-2: "Pricing" (https://example.com/pricing)
```

`Executed on` names the tab the call ran on, which is its `tab_id` input when present and otherwise the active tab, and the footer’s tab lines carry no `(current)` marker. Don’t append this text yourself; send the structured block and let the API render it. The footer is deduplicated, so identical tab state isn’t rendered again on later results and populating the block liberally costs nothing.

Three cases render no footer even when the block is present:

* Any `zoom` result.
* A result with no `text` block (an image-only `screenshot` result, for example). Nothing is rendered or remembered for that result; the tab context appears on the next result that carries both text and a `browser_state` block, so include a short text block alongside the image when you want the tab change to reach Claude on that same result. The exception is a result whose block reports a [download event](https://platform.claude.com/docs/en/agents-and-tools/tool-use/browser-use-tool#report-downloads). The API adds the download lines as a text block, and the footer follows them as it would on any result with text.
* A result whose `tabs` list is empty on a call that carried no `tab_id`, because there’s no tab to name.

For example, when Claude clicked the “Pricing” link (`ref_5`) earlier in this session, the page opened it in a new tab Claude didn’t ask for, and without a report Claude would have to call `list_tabs` to discover it. Return the click’s acknowledgment plus a block whose `state_changes` names the opened tab, marking whichever tab your executor left active:

```json
{
  "role": "user",
  "content": [
    {
      "type": "tool_result",
      "tool_use_id": "toolu_01EgTXj1FjE2FCTt2zNFWLao",
      "toolset_name": "browser",
      "content": [
        { "type": "text", "text": "Clicked element ref_5." },
        {
          "type": "browser_state",
          "tabs": [
            {
              "tab_id": "tab-1",
              "title": "Documentation",
              "url": "https://example.com/docs",
              "active": true
            },
            { "tab_id": "tab-2", "title": "Pricing", "url": "https://example.com/pricing" }
          ],
          "state_changes": [{ "type": "tab_opened", "tab_id": "tab-2" }]
        }
      ]
    }
  ]
}
```

Claude receives `Clicked element ref_5.` followed by the Tab Context footer shown earlier. A tab opened during a call that failed gets no `tab_opened` entry, because error results carry no `browser_state`; it appears in the `tabs` inventory of the next successful result instead. In a batch, attach the block to the result of the call during which the change occurred, and give every successful tab-management result its own block even when an earlier result in the same turn reported the same state.

### Report downloads

When a click or navigation starts a file download, report it in `state_changes` on the result of the call during which it occurred, correlated across results by a `download_id` you assign. Downloads run asynchronously and can span several results, so there are three event types:

| `type` | Fields | When to send |
| ----- | ----- | ----- |
| `download_started` | `download_id`, `url` | On the result of the call during which the download started. `url` is the final URL the file is served from, after redirects. |
| `download_completed` | `download_id`, `url`, `path?`, `size_bytes?` | On the result of whichever later call is running when the download completes. Include `path` only when another tool in the same environment (for example, the [bash tool](https://platform.claude.com/docs/en/agents-and-tools/tool-use/bash-tool) or `file_upload`) can read the file there; otherwise `download_id` is the download’s only identifier. |
| `download_failed` | `download_id`, `url`, `error?` | When the download fails or is canceled, with the reason in `error` if the browser provides one. |

The API renders each entry as one line of text for Claude, in the order the entries appear. It adds the lines after the result’s text, separated by a blank line, and before any Tab Context footer. Every kind of member result carries the lines, including `zoom` and tab-management results. A result with no `text` block gets them as a text block of its own. Each line gives the `download_id` and `url`, plus `path` and `size_bytes` (for `download_completed`) or `error` (for `download_failed`) when you send them. You don’t need to describe the download in your own text. The API wraps `url`, `path`, and `error` in double quotes and escapes double quotes and backslashes inside them, so don’t pre-escape these values.

For example, a click on “Download price list (CSV)” (`ref_8`) in the Pricing tab starts a download, so the click’s result carries a `download_started` entry with `download_id` `"dl-1"` and the file’s URL. The download finishes while a later `screenshot` call is running, so that result’s `content` holds the image, a text block such as `Screenshot captured.`, and this `browser_state` block reporting the completion under the same `download_id`:

```json
{
  "type": "browser_state",
  "tabs": [
    { "tab_id": "tab-1", "title": "Documentation", "url": "https://example.com/docs" },
    {
      "tab_id": "tab-2",
      "title": "Pricing",
      "url": "https://example.com/pricing",
      "active": true
    }
  ],
  "state_changes": [
    {
      "type": "download_completed",
      "download_id": "dl-1",
      "url": "https://example.com/pricing/price-list.csv",
      "path": "/home/user/downloads/price-list.csv",
      "size_bytes": 48213
    }
  ]
}
```

Claude receives `Screenshot captured.` followed by a blank line and a line like this:

```text wrap
Download completed with download_id: dl-1, URL: "https://example.com/pricing/price-list.csv". Saved to "/home/user/downloads/price-list.csv". Size: 48213 bytes.
```

Download reports follow these rules:

* Send at most one entry for each `download_id` in a single block, so a download that starts and finishes during the same call reports only `download_completed`.
* Never send `state_changes` on an `is_error: true` result; report a download event that occurred during a failed call on the next successful result.
* `state_changes` isn’t an inventory of downloads in progress; report each event once.
* Each entry carries only the fields its `type` declares. `size_bytes` is a non-negative integer, `download_id` is non-empty, and `download_id`, `url`, `path`, and `error` are each at most 4,096 characters with no control characters or Unicode line or paragraph separators. The `url` comes from the remote server and often carries signed query-string credentials after redirects, so strip query parameters you don’t want in Claude’s context and sanitize it before reporting it or using it in a filesystem path.

## Handle errors

Report a failed call to Claude as an ordinary error result: `is_error: true`, text content that says what went wrong, `toolset_name` echoed, and no `browser_state` block.

### Return errors from your executor

Make error text specific, because Claude reads it and adapts: `Error: Navigation to https://example.com/status timed out after 30 seconds. The page may be unavailable.` gives Claude something to act on where a bare `Error: navigation failed` doesn’t. Other common cases:

<AccordionGroup>
  <Accordion title="Refused navigation scheme">
    ```json
    {
      "type": "tool_result",
      "tool_use_id": "toolu_01LeUTyqkhRxBFq1QTG3pkwN",
      "toolset_name": "browser",
      "is_error": true,
      "content": "Error: Navigation refused. Only http and https URLs are allowed."
    }
    ```
  </Accordion>

  <Accordion title="Stale or unknown element reference">
    ```json
    {
      "type": "tool_result",
      "tool_use_id": "toolu_01D7FLrfh4GYq7yT1ULFeyMV",
      "toolset_name": "browser",
      "is_error": true,
      "content": "Error: ref_3 is stale or not found on the current page. Re-read the page to get fresh references."
    }
    ```
  </Accordion>

  <Accordion title="Disabled or unimplemented member">
    ```json
    {
      "type": "tool_result",
      "tool_use_id": "toolu_013h2Q55HcNwVyapSpy2s5ZG",
      "toolset_name": "browser",
      "is_error": true,
      "content": "Error: javascript_exec is not enabled in this environment."
    }
    ```
  </Accordion>

  <Accordion title="Skipped after an earlier failure in the turn">
    When the `left_click` on `ref_3` from [Batch actions](https://platform.claude.com/docs/en/agents-and-tools/tool-use/browser-use-tool#batch-actions) fails with the stale-reference error shown earlier, the `type` and `key` calls after it each get this result:

    ```json
    {
      "type": "tool_result",
      "tool_use_id": "toolu_01FkP8rTz6uYh2mNq4LsXw7v",
      "toolset_name": "browser",
      "is_error": true,
      "content": "Not executed: an earlier action in this turn failed."
    }
    ```
  </Accordion>
</AccordionGroup>

### Request errors

The API validates the toolset entry and every member `tool_use` and `tool_result` block in the conversation. When one is malformed, the API returns an `invalid_request_error` before Claude runs. In the following table, the left column names what you sent.

| Request | Why it fails and what to do |
| ----- | ----- |
| An option or combination the toolset entry doesn’t accept, for example, a `name`, `strict: true`, `input_examples`, `defer_loading` on the entry itself, a `configs` key that isn’t a member name, a field other than `enabled` or `defer_loading` in a member’s `configs` value ([Configure the toolset](https://platform.claude.com/docs/en/agents-and-tools/tool-use/browser-use-tool#configure-the-toolset)), enabled members whose `defer_loading` values differ ([Configure the toolset](https://platform.claude.com/docs/en/agents-and-tools/tool-use/browser-use-tool#configure-the-toolset)), a `configs` that leaves no member enabled, a code execution caller in `allowed_callers`, the `fine-grained-tool-streaming-2025-05-14` beta header on the request, a `tool_choice` of type `tool` naming `browser` or a member, or a second browser toolset entry or another tool named `browser` | These aren’t supported on client toolsets. See [Client toolsets](https://platform.claude.com/docs/en/agents-and-tools/tool-use/tool-reference#client-toolsets) for each rule and its alternative. |
| A `tool_result` answering a member call without `"toolset_name": "browser"` or with a different value, or `toolset_name` on a result whose call wasn’t a member call | Echo `toolset_name` exactly on member results, and only on them. |
| A member `tool_use` from an earlier turn with no matching `tool_result` | Answer every member call, including the ones you didn’t run after a failure. |
| A content block other than `text`, `image`, or `browser_state` in a member result | Member results accept only those three block types. |
| A `browser_state` block that breaks a rule in [Track tabs with `browser_state`](https://platform.claude.com/docs/en/agents-and-tools/tool-use/browser-use-tool#track-tabs-and-page-state), for example, one on an `is_error: true` result or on a result that doesn’t answer a browser member call, more than one in a result, a non-empty `tabs` without exactly one `active: true` entry, a duplicate `tab_id`, an empty `state_changes` array, a `tab_opened` whose `tab_id` isn’t in `tabs`, two state changes for one `download_id` or a state-change field its `type` doesn’t declare ([Report downloads](https://platform.claude.com/docs/en/agents-and-tools/tool-use/browser-use-tool#report-downloads)), or a field over its limits | Fix the block. “Nothing to report” is expressed by omitting the block or the `state_changes` field, never by an empty value. |
| A successful `new_tab`, `switch_tab`, `close_tab`, or `list_tabs` result whose `content` isn’t exactly one `browser_state` block, or a `new_tab` result without exactly one `tab_opened` matching the active tab | The API renders these results from the block and needs it in that exact shape; see [Tab management results](https://platform.claude.com/docs/en/agents-and-tools/tool-use/browser-use-tool#tab-management-results). |
| An `image` in a result over your model’s [image size limits](https://platform.claude.com/docs/en/build-with-claude/vision#evaluate-image-size), or over the stricter per-image limit that applies once the request holds [more than 20 images](https://platform.claude.com/docs/en/build-with-claude/vision#request-limits), counting screenshots and `zoom` images in earlier results | The API doesn’t downscale toolset images. Resize screenshots before returning them ([Size screenshots to fit image limits](https://platform.claude.com/docs/en/agents-and-tools/tool-use/computer-use-tool#handle-coordinate-scaling-for-higher-resolutions)). |
| A `model` that doesn’t support `browser_toolset_20260801` | See [API support](https://platform.claude.com/docs/en/agents-and-tools/tool-use/browser-use-tool#availability-feature-support) for the supported models. |

## Limitations

* **Whole-input streaming only:** When you stream, each member’s `input` arrives as one complete `input_json_delta` ([Client toolsets](https://platform.claude.com/docs/en/agents-and-tools/tool-use/tool-reference#client-toolsets)).
* **Element references are best-effort:** Highly dynamic pages (virtualized lists, canvas-rendered interfaces, pages that re-render on scroll) might not expose stable references, and Claude falls back to screenshots and coordinate clicks there.
* **`read_console` and `read_network` depend on your browser automation:** They report only what it can capture, and only from the moment it attached to a tab.
* **General agent limitations apply:** Latency, vision accuracy, and prompt-injection risks carry over from computer use (see the computer use tool’s [Limitations](https://platform.claude.com/docs/en/agents-and-tools/tool-use/computer-use-tool#understand-computer-use-limitations)), and its guidance under [Optimize model performance with prompting](https://platform.claude.com/docs/en/agents-and-tools/tool-use/computer-use-tool#optimize-model-performance-with-prompting), [Manage screenshot history](https://platform.claude.com/docs/en/agents-and-tools/tool-use/computer-use-tool#manage-screenshot-history), and [Follow implementation best practices](https://platform.claude.com/docs/en/agents-and-tools/tool-use/computer-use-tool#follow-implementation-best-practices) (action delays, action validation, and logging) applies to browser executors too.

## Pricing and data retention

Browser use follows the standard [tool use pricing in the tool use overview](https://platform.claude.com/docs/en/agents-and-tools/tool-use/overview#pricing). When using the browser use tool:

**Toolset definition overhead:** Declaring `browser_toolset_20260801` with its default members adds about 6,600 input tokens to a request: about 6,670 on Claude Sonnet 5 and about 6,610 on the other supported models. These tokens cover the member tool definitions and the tool use system prompt. Enabling all four optional members adds about 880 tokens, and disabling members with `configs` reduces the count. The response `usage` reports the exact count for a request, and you can estimate it in advance with the [token counting endpoint](https://platform.claude.com/docs/en/build-with-claude/token-counting).

**Additional token consumption:**

* Screenshot and zoom images returned in tool results, billed as image input (see [Resolution and token cost](https://platform.claude.com/docs/en/build-with-claude/vision#evaluate-image-size))
* Text tool results returned to Claude, such as accessibility trees, page text, and console or network entries

<Note>
  If you also use the computer use tool, bash tool, text editor tool, or your own tools alongside browser use, those tools have their own token costs as documented on their respective pages.
</Note>

The browser session, downloads, and uploaded files stay in your environment; the screenshots, page text, and tab state you return are part of your API request content and follow the standard retention policy, or your ZDR arrangement if you have one. The browser use tool is ZDR eligible; see [API and data retention](https://platform.claude.com/docs/en/manage-claude/api-and-data-retention) for retention periods and eligibility across features.

## Next steps

<CardGroup cols={2}>
  <Card title="Browser and computer use with the SDK toolsets" icon="code" href="https://platform.claude.com/docs/en/agents-and-tools/tool-use/browser-use-sdk">
    Start from a partner’s driver, or write your own in Python or TypeScript. The SDK runs the loop and the checks you configure.
  </Card>

  <Card title="Example browser driver" icon="github-logo" href="https://github.com/anthropics/claude-quickstarts/tree/main/browser-toolset">
    Read a minimal Python and TypeScript driver for the SDK’s browser toolset. It controls Chromium through the Chrome DevTools Protocol and isn’t production code.
  </Card>

  <Card title="Computer use tool" icon="computer" href="https://platform.claude.com/docs/en/agents-and-tools/tool-use/computer-use-tool">
    Give Claude control of a full desktop when the task leaves the browser; its implementation guidance applies to browser executors too.
  </Card>

  <Card title="Handle tool calls" icon="wrench" href="https://platform.claude.com/docs/en/agents-and-tools/tool-use/handle-tool-calls">
    Format `tool_result` blocks, return images and errors, and continue the conversation.
  </Card>

  <Card title="Tool reference" icon="book" href="https://platform.claude.com/docs/en/agents-and-tools/tool-use/tool-reference">
    Browse client toolsets and every other Anthropic-provided tool, with their versions and parameters.
  </Card>
</CardGroup>

## Availability

Browser use tool is available on select models and eligible for zero data retention.

### API support

* **[Managed Agents](https://platform.claude.com/docs/en/managed-agents/overview)**: Not available.

#### Claude API, [Claude Models on Google Cloud (Anthropic managed)](https://platform.claude.com/docs/en/build-with-claude/claude-models-on-google-cloud/anthropic-managed), [Claude Models on Google Cloud (Google managed)](https://platform.claude.com/docs/en/build-with-claude/claude-models-on-google-cloud/google-managed), [Microsoft Foundry (hosted on Anthropic)](https://platform.claude.com/docs/en/build-with-claude/claude-in-microsoft-foundry)

| API | Status | Models |
| ----- | ----- | ----- |
| [Messages API](https://platform.claude.com/docs/en/build-with-claude/working-with-messages) | Available | [Claude Fable 5.2](https://platform.claude.com/docs/en/models/fable-5-2/overview), [Claude Mythos 5.2](https://platform.claude.com/docs/en/models/mythos-5-2/overview), [Claude Fable 5.1](https://platform.claude.com/docs/en/models/fable-5-1/overview), [Claude Mythos 5.1](https://platform.claude.com/docs/en/models/mythos-5-1/overview), [Claude Fable 5](https://platform.claude.com/docs/en/models/fable-5/overview), [Claude Mythos 5](https://platform.claude.com/docs/en/models/mythos-5/overview), [Claude Opus 5.6](https://platform.claude.com/docs/en/models/opus-5-6/overview), [Claude Opus 5.5](https://platform.claude.com/docs/en/models/opus-5-5/overview), [Claude Opus 5](https://platform.claude.com/docs/en/models/opus-5/overview), [Claude Opus 4.8](https://platform.claude.com/docs/en/models/opus-4-8/overview), [Claude Sonnet 5.6](https://platform.claude.com/docs/en/models/sonnet-5-6/overview), [Claude Sonnet 5.5](https://platform.claude.com/docs/en/models/sonnet-5-5/overview), [Claude Sonnet 5](https://platform.claude.com/docs/en/models/sonnet-5/overview), [Claude Haiku 5.5](https://platform.claude.com/docs/en/models/haiku-5-5/overview) |

#### [Amazon Bedrock](https://platform.claude.com/docs/en/build-with-claude/claude-in-amazon-bedrock)

| API | Status | Models |
| ----- | ----- | ----- |
| [Messages API](https://platform.claude.com/docs/en/build-with-claude/working-with-messages) | Available | Claude Fable 5.1, Claude Mythos 5.1, Claude Fable 5, Claude Mythos 5, Claude Opus 5.5, Claude Opus 5, Claude Opus 4.8, Claude Sonnet 5.5, Claude Sonnet 5, Claude Haiku 5.5 |

#### [Amazon Bedrock (bedrock-runtime)](https://platform.claude.com/docs/en/build-with-claude/claude-on-amazon-bedrock-legacy)

| API | Status | Models |
| ----- | ----- | ----- |
| [Messages API](https://platform.claude.com/docs/en/build-with-claude/working-with-messages) | Available | Claude Fable 5.2, Claude Mythos 5.2, Claude Fable 5.1, Claude Mythos 5.1, Claude Fable 5, Claude Opus 5.6, Claude Opus 5.5, Claude Opus 5, Claude Opus 4.8, Claude Sonnet 5.6, Claude Sonnet 5.5, Claude Sonnet 5, Claude Haiku 5.5 |

#### [Claude Platform on AWS](https://platform.claude.com/docs/en/build-with-claude/claude-platform-on-aws)

| API | Status | Models |
| ----- | ----- | ----- |
| [Messages API](https://platform.claude.com/docs/en/build-with-claude/working-with-messages) | Available | Claude Fable 5.2, Claude Fable 5.1, Claude Fable 5, Claude Opus 5.6, Claude Opus 5.5, Claude Opus 5, Claude Opus 4.8, Claude Sonnet 5.6, Claude Sonnet 5.5, Claude Sonnet 5, Claude Haiku 5.5 |

#### [Microsoft Foundry (hosted on Azure)](https://platform.claude.com/docs/en/build-with-claude/claude-in-microsoft-foundry)

| API | Status | Models |
| ----- | ----- | ----- |
| [Messages API](https://platform.claude.com/docs/en/build-with-claude/working-with-messages) | Available | Claude Opus 5.5, Claude Opus 5, Claude Opus 4.8, Claude Sonnet 5.6, Claude Sonnet 5.5, Claude Sonnet 5, Claude Haiku 5.5 |

### Data handling

[Data handling overview](https://platform.claude.com/docs/en/manage-claude/api-and-data-retention#feature-eligibility)

| Item | Zero data retention | HIPAA |
| ----- | ----- | ----- |
| Status | Eligible (restrictions apply to [Covered Models](https://platform.claude.com/docs/en/manage-claude/api-and-data-retention#model-specific-data-retention-requirements)) | Not eligible |
| Details | Client-side tool. Anthropic does not run browser actions or retain page content beyond standard API handling. [Learn more](https://platform.claude.com/docs/en/agents-and-tools/tool-use/browser-use-tool#data-retention) | Not covered under HIPAA readiness; requests that include the browser use tool are not blocked. |

Applicable endpoints:

* `/v1/messages` with `browser` toolset