---
title: Code execution tool
url: https://platform.claude.com/docs/en/agents-and-tools/tool-use/code-execution-tool
description: Run Python and Bash code in a sandboxed container to analyze data, generate files, and iterate on solutions.
featureMetadata:
  status: stable
  zdr:
    eligibility: not-eligible
    note: Container data retained up to 30 days.
  supportedModels:
    - claude-fable-5-2
    - claude-mythos-5-2
    - claude-fable-5-1
    - claude-mythos-5-1
    - claude-fable-5
    - claude-mythos-5
    - claude-mythos-preview
    - claude-opus-5-6
    - claude-opus-5-5
    - claude-opus-5
    - claude-sonnet-5-6
    - claude-sonnet-5-5
    - claude-sonnet-5
    - claude-haiku-5-5
    - claude-haiku-4-5-20251001
    - claude-opus-4-8
    - claude-opus-4-7
    - claude-opus-4-6
    - claude-sonnet-4-6
    - claude-opus-4-5-20251101
  supportedPlatforms:
    Claude API: stable
    Claude Platform on AWS: stable
    Claude Models on Google Cloud (Anthropic managed): stable
    Microsoft Foundry (hosted on Anthropic): stable
  details:
    - Every supported model accepts all three [tool versions](https://platform.claude.com/docs/en/agents-and-tools/tool-use/code-execution-tool#tool-versions). On Claude Haiku 4.5, programmatic tool calling and REPL state persistence aren't available, so the newer versions behave like `code_execution_20250825` there.
---

Claude can analyze data, create visualizations, perform complex calculations, run system commands, create and edit files, and process uploaded files directly within the API conversation. The code execution tool allows Claude to run Bash commands and manipulate files, including writing code, in a secure, sandboxed environment.

**Code execution is free when used with web search or web fetch (`web_search_20260209`, `web_fetch_20260209`, or later).** When one of those tools is in your request, there are no additional charges for code execution in that request beyond standard token costs. This covers both the code execution behind dynamic filtering and any code Claude runs directly. Standard code execution pricing applies when they are not included.

Code execution also powers dynamic filtering in the [web search](https://platform.claude.com/docs/en/agents-and-tools/tool-use/web-search-tool) and [web fetch](https://platform.claude.com/docs/en/agents-and-tools/tool-use/web-fetch-tool) tools: Claude filters results inside the code execution environment before they reach the context window. When dynamic filtering runs, the API provisions the code execution it needs for the request automatically, so you don’t add the code execution tool to your request for it.

<Note>
  Use the [feedback form](https://forms.gle/LTAU6Xn2puCJMi1n6) to share your feedback on this feature.
</Note>

## Tool versions

The code execution tool has three current versions, and every [supported model](https://platform.claude.com/docs/en/agents-and-tools/tool-use/code-execution-tool#availability-feature-support) accepts all three. Each version builds on the previous one:

* `code_execution_20250825` supports Bash commands and file operations.
* `code_execution_20260120` adds REPL state persistence and [programmatic tool calling](https://platform.claude.com/docs/en/agents-and-tools/tool-use/programmatic-tool-calling) from within the sandbox. Claude Haiku 4.5 accepts the `code_execution_20260120` and `code_execution_20260521` tool types, but programmatic tool calling and the REPL state persistence that depends on it aren’t available on it, so the newer versions behave like `code_execution_20250825` there.
* `code_execution_20260521` is the same runtime as `code_execution_20260120`. The difference is that the tool description tells Claude about the 90-second wall-clock limit on each Python cell in programmatic tool calling, so Claude can budget long-running cells. A cell that exceeds the limit returns a normal code execution result with a non-zero `return_code` and a `detection_timeout` status message in its output. This is separate from the `execution_time_exceeded` [error code](https://platform.claude.com/docs/en/agents-and-tools/tool-use/code-execution-tool#errors), which the API returns when a whole tool call exceeds the maximum execution time.

For [Claude Mythos Preview](https://anthropic.com/glasswing), code execution is supported on the Claude API and Microsoft Foundry.

None of the three tool versions requires an `anthropic-beta` header. The legacy code execution beta headers remain valid opt-ins.

The examples on this page use `code_execution_20250825`, which covers the Bash and file operations they demonstrate and behaves the same way on every supported model; use `code_execution_20260120` or later when you need programmatic tool calling or REPL state persistence. The current [web search](https://platform.claude.com/docs/en/agents-and-tools/tool-use/web-search-tool) and [web fetch](https://platform.claude.com/docs/en/agents-and-tools/tool-use/web-fetch-tool) tools (`web_search_20260209`, `web_fetch_20260209`, and later) require `code_execution_20260120` or later as their code execution version.

Older tool versions aren’t guaranteed to stay compatible with newer models. When you adopt a new model, check [Tool versions](https://platform.claude.com/docs/en/agents-and-tools/tool-use/code-execution-tool#tool-versions) and [API support](https://platform.claude.com/docs/en/agents-and-tools/tool-use/code-execution-tool#availability-feature-support), and prefer the newest tool version your integration supports.

To check whether a model accepts the code execution tool before you send a request, read its `capabilities.server_tools.code_execution.supported` value from the Models API. Don’t use the top-level `capabilities.code_execution` value for this. It reports whether code running in this tool can call your request’s other tools, as in programmatic tool calling. [Using the Models API](https://platform.claude.com/docs/en/models/overview#using-the-models-api) describes both fields.

<Note>
  If you’re using `code_execution_20250522` (Python only), see [Upgrade to latest tool version](https://platform.claude.com/docs/en/agents-and-tools/tool-use/code-execution-tool#upgrade-to-latest-tool-version) to migrate from it.
</Note>

## Quick start

Here’s an example that asks Claude to perform a calculation:

<CodeGroup>
  ```bash cURL
  curl --fail-with-body -sS https://api.anthropic.com/v1/messages \
    -H "x-api-key: $ANTHROPIC_API_KEY" \
    -H "anthropic-version: 2026-10-21" \
    -H "content-type: application/json" \
    -d '{
      "model": "claude-opus-5-6",
      "max_tokens": 4096,
      "messages": [
        {
          "role": "user",
          "content": "Use the code execution tool to calculate the mean and standard deviation of [1, 2, 3, 4, 5, 6, 7, 8, 9, 10]"
        }
      ],
      "tools": [
        {
          "type": "code_execution_20250825",
          "name": "code_execution"
        }
      ]
    }'
  ```

  ```bash CLI
  ant messages create \
    --model claude-opus-5-6 \
    --max-tokens 4096 \
    --message '{
      role: user,
      content: "Use the code execution tool to calculate the mean and standard
        deviation of [1, 2, 3, 4, 5, 6, 7, 8, 9, 10]"
    }' \
    --tool '{type: code_execution_20250825, name: code_execution}'
  ```

  ```python Python
  client = anthropic.Anthropic()

  response = client.messages.create(
      model="claude-opus-5-6",
      max_tokens=4096,
      messages=[
          {
              "role": "user",
              "content": "Use the code execution tool to calculate the mean and standard deviation of [1, 2, 3, 4, 5, 6, 7, 8, 9, 10]",
          }
      ],
      tools=[{"type": "code_execution_20250825", "name": "code_execution"}],
  )

  print(response.to_json())
  ```

  ```typescript TypeScript
  const client = new Anthropic();

  const response = await client.messages.create({
    model: "claude-opus-5-6",
    max_tokens: 4096,
    messages: [
      {
        role: "user",
        content:
          "Use the code execution tool to calculate the mean and standard deviation of [1, 2, 3, 4, 5, 6, 7, 8, 9, 10]"
      }
    ],
    tools: [{ type: "code_execution_20250825", name: "code_execution" }]
  });

  console.log(JSON.stringify(response));
  ```

  ```csharp C#
  AnthropicClient client = new();

  var message = await client.Messages.Create(new()
  {
      Model = Model.ClaudeOpus5_6,
      MaxTokens = 4096,
      Messages = [new UserMessageParam { Content = "Use the code execution tool to calculate the mean and standard deviation of [1, 2, 3, 4, 5, 6, 7, 8, 9, 10]" }],
      Tools = [new CodeExecutionTool20250825()]
  });

  Console.WriteLine(message);
  ```

  ```go Go
  client := anthropic.NewClient()

  response, err := client.Messages.New(context.Background(), anthropic.MessageNewParams{
  	Model:     anthropic.ModelClaudeOpus5_6,
  	MaxTokens: 4096,
  	Messages: []anthropic.MessageParam{
  		anthropic.NewUserMessage(anthropic.NewTextBlock("Use the code execution tool to calculate the mean and standard deviation of [1, 2, 3, 4, 5, 6, 7, 8, 9, 10]")),
  	},
  	Tools: []anthropic.ToolUnionParam{
  		{OfCodeExecutionTool20250825: &anthropic.CodeExecutionTool20250825Param{}},
  	},
  })
  if err != nil {
  	log.Fatal(err)
  }
  fmt.Println(response.RawJSON())
  ```

  ```java Java
  AnthropicClient client = AnthropicOkHttpClient.fromEnv();

  MessageCreateParams params = MessageCreateParams.builder()
      .model(Model.CLAUDE_OPUS_5_6)
      .maxTokens(4096L)
      .addUserMessage("Use the code execution tool to calculate the mean and standard deviation of [1, 2, 3, 4, 5, 6, 7, 8, 9, 10]")
      .addTool(CodeExecutionTool20250825.builder().build())
      .build();

  Message response = client.messages().create(params);
  IO.println(ObjectMappers.jsonMapper().valueToTree(response));
  ```

  ```php PHP
  $client = new Client();

  $message = $client->messages->create(
      maxTokens: 4096,
      messages: [
          [
              'role' => 'user',
              'content' => 'Use the code execution tool to calculate the mean and standard deviation of [1, 2, 3, 4, 5, 6, 7, 8, 9, 10]',
          ],
      ],
      model: Model::CLAUDE_OPUS_5_6,
      tools: [new CodeExecutionTool20250825()],
  );

  echo json_encode($message, JSON_PRETTY_PRINT), PHP_EOL;
  ```

  ```ruby Ruby
  client = Anthropic::Client.new

  message = client.messages.create(
    model: Anthropic::Model::CLAUDE_OPUS_5_6,
    max_tokens: 4096,
    messages: [
      {
        role: "user",
        content: "Use the code execution tool to calculate the mean and standard deviation of [1, 2, 3, 4, 5, 6, 7, 8, 9, 10]"
      }
    ],
    tools: [Anthropic::CodeExecutionTool20250825.new]
  )

  puts message.to_json
  ```

  ```rust Rust
  let client = Client::from_env()?;

  let prompt = "Use the code execution tool to calculate the mean and standard deviation of \
      [1, 2, 3, 4, 5, 6, 7, 8, 9, 10]";
  let question = MessageParam::user(prompt);
  let params = MessageCreateParams::builder()
      .model(Model::ClaudeOpus5_6)
      .max_tokens(4096)
      .messages([question])
      .add_tool(CodeExecutionTool20250825::new())
      .build();
  let response = client.messages().create(params).await?;
  println!("{}", serde_json::to_string_pretty(&response)?);
  ```
</CodeGroup>

The response interleaves `server_tool_use` blocks (the commands Claude ran) with their tool result blocks, followed by Claude’s text. The top level also includes a `container` object whose `id` you can [reuse across requests](https://platform.claude.com/docs/en/agents-and-tools/tool-use/code-execution-tool#container-reuse). See [Response format](https://platform.claude.com/docs/en/agents-and-tools/tool-use/code-execution-tool#response-format) for the block shapes.

## How code execution works

When you add the code execution tool to your API request:

1. Claude evaluates whether code execution would help answer your question.

2. The tool automatically provides Claude with the following capabilities:

   * **Bash commands:** Run shell commands for system operations
   * **File operations:** Create, view, and edit files directly, including writing code

3. Claude can use any combination of these capabilities in a single request.

4. All operations run in a secure, sandboxed container. The container has no internet access, so Claude can’t download packages at runtime: only the [pre-installed libraries](https://platform.claude.com/docs/en/agents-and-tools/tool-use/code-execution-tool#pre-installed-libraries) are available.

5. The API runs every command server-side and returns the results to Claude within the same request, so you never run code or send back `tool_result` blocks yourself. One exception is when Claude calls one of your client tools alongside code execution: the API returns the code execution call without its result. The result arrives in a later response, after you send back the `tool_result` blocks for your client tools.

6. Each request runs in a new container unless you pass an earlier response’s container ID back (see [Container reuse](https://platform.claude.com/docs/en/agents-and-tools/tool-use/code-execution-tool#container-reuse)).

7. Claude provides results with any generated charts, calculations, or analysis.

The container has Python pre-installed. Claude writes Python with the file operations sub-tool and runs it with a Bash command. With `code_execution_20260120` or later and [programmatic tool calling](https://platform.claude.com/docs/en/agents-and-tools/tool-use/programmatic-tool-calling), the Python interpreter state (such as variable bindings) also persists across requests that reuse the container.

### When Claude runs code

Claude runs code when the request benefits from computation or file handling:

* Non-trivial math (large numbers, many steps, precision-sensitive results)
* Data analysis, file parsing, or visualization
* Algorithm execution or simulation
* Explicit requests to “run,” “compute,” or “execute”

Claude answers directly without running code for:

* Simple arithmetic and well-known math facts
* Factual, conversational, or creative requests
* Simple unit conversions or translations

If you want Claude to run code for a borderline request, ask explicitly (for example, “run code to verify this”).

## Work with files

### Upload and analyze your own files

To analyze your own data files (such as CSV, Excel, or images), upload them through the Files API and reference them in your request.

The Python environment can process various file types uploaded through the Files API, including:

* CSV
* Excel (.xlsx, .xls)
* JSON
* XML
* Images (JPEG, PNG, GIF, WebP)
* Text files (.txt, .md, .py, and others)

#### Upload and analyze files

1. **Upload your file** using the [Files API](https://platform.claude.com/docs/en/build-with-claude/files).
2. **Reference the file** in your message using a `container_upload` content block.
3. **Include the code execution tool** in your API request.

<CodeGroup>
  ```bash cURL
  # First, upload a file
  curl --fail-with-body -sS https://api.anthropic.com/v1/files \
    -H "x-api-key: $ANTHROPIC_API_KEY" \
    -H "anthropic-version: 2026-10-21" \
    -F "file=@data.csv"

  # Then use the file with code execution: FILE_ID is the ID from the upload response
  curl --fail-with-body -sS https://api.anthropic.com/v1/messages \
    -H "x-api-key: $ANTHROPIC_API_KEY" \
    -H "anthropic-version: 2026-10-21" \
    -H "content-type: application/json" \
    -d '{
      "model": "claude-opus-5-6",
      "max_tokens": 4096,
      "messages": [{
        "role": "user",
        "content": [
          {"type": "text", "text": "Analyze this CSV data"},
          {"type": "container_upload", "file_id": "'"$FILE_ID"'"}
        ]
      }],
      "tools": [{
        "type": "code_execution_20250825",
        "name": "code_execution"
      }]
    }'
  ```

  ```bash CLI
  # First, upload a file
  ant files upload --file ./data.csv

  # Then use the file with code execution: FILE_ID is the ID from the upload response
  ant messages create <<YAML
  model: claude-opus-5-6
  max_tokens: 4096
  messages:
    - role: user
      content:
        - type: text
          text: Analyze this CSV data
        - type: container_upload
          file_id: $FILE_ID
  tools:
    - type: code_execution_20250825
      name: code_execution
  YAML
  ```

  ```python Python
  client = anthropic.Anthropic()

  # Upload a file
  file_object = client.files.upload(file=Path("data.csv"))

  # Use the file_id with code execution
  response = client.messages.create(
      model="claude-opus-5-6",
      max_tokens=4096,
      messages=[
          {
              "role": "user",
              "content": [
                  {"type": "text", "text": "Analyze this CSV data"},
                  {"type": "container_upload", "file_id": file_object.id},
              ],
          }
      ],
      tools=[{"type": "code_execution_20250825", "name": "code_execution"}],
  )

  print(response.to_json())
  ```

  ```typescript TypeScript
  import { createReadStream } from "node:fs";
  // ...
  const client = new Anthropic();

  // Upload a file
  const fileObject = await client.files.upload({
    file: createReadStream("data.csv")
  });

  // Use the file_id with code execution
  const response = await client.messages.create({
    model: "claude-opus-5-6",
    max_tokens: 4096,
    messages: [
      {
        role: "user",
        content: [
          { type: "text", text: "Analyze this CSV data" },
          { type: "container_upload", file_id: fileObject.id }
        ]
      }
    ],
    tools: [
      {
        type: "code_execution_20250825",
        name: "code_execution"
      }
    ]
  });

  console.log(JSON.stringify(response));
  ```

  ```csharp C#
  AnthropicClient client = new();

  // Upload a file
  var fileObject = await client.Files.Upload(new FileUploadParams
  {
      File = File.OpenRead("data.csv")
  });

  // Use the file_id with code execution
  var parameters = new MessageCreateParams
  {
      Model = Model.ClaudeOpus5_6,
      MaxTokens = 4096,
      Messages = [
          new UserMessageParam
          {
              Content = new([
                  new TextBlockParam { Text = "Analyze this CSV data" },
                  new ContainerUploadBlockParam { FileID = fileObject.ID }
              ])
          }
      ],
      Tools = [new CodeExecutionTool20250825()]
  };

  var response = await client.Messages.Create(parameters);
  Console.WriteLine(response);
  ```

  ```go Go
  ctx := context.Background()
  client := anthropic.NewClient()

  // Upload a file
  file, err := os.Open("data.csv")
  if err != nil {
  	log.Fatal(err)
  }
  defer file.Close()

  fileObject, err := client.Files.Upload(ctx, anthropic.FileUploadParams{
  	File: file,
  })
  if err != nil {
  	log.Fatal(err)
  }

  // Use the file_id with code execution
  response, err := client.Messages.New(ctx, anthropic.MessageNewParams{
  	Model:     anthropic.ModelClaudeOpus5_6,
  	MaxTokens: 4096,
  	Messages: []anthropic.MessageParam{
  		anthropic.NewUserMessage(
  			anthropic.NewTextBlock("Analyze this CSV data"),
  			anthropic.NewContainerUploadBlock(fileObject.ID),
  		),
  	},
  	Tools: []anthropic.ToolUnionParam{
  		{OfCodeExecutionTool20250825: &anthropic.CodeExecutionTool20250825Param{}},
  	},
  })
  if err != nil {
  	log.Fatal(err)
  }

  fmt.Println(response.RawJSON())
  ```

  ```java Java
  AnthropicClient client = AnthropicOkHttpClient.fromEnv();

  // Upload a file
  FileMetadata fileObject = client.files().upload(
      FileUploadParams.builder()
          .file(Path.of("data.csv"))
          .build()
  );

  // Use the file_id with code execution
  Message response = client.messages().create(
      MessageCreateParams.builder()
          .model(Model.CLAUDE_OPUS_5_6)
          .maxTokens(4096L)
          .addUserMessageOfContentBlockParams(List.of(
              ContentBlockParam.ofText(TextBlockParam.builder()
                  .text("Analyze this CSV data")
                  .build()),
              ContentBlockParam.ofContainerUpload(ContainerUploadBlockParam.builder()
                  .fileId(fileObject.id())
                  .build())
          ))
          .addTool(CodeExecutionTool20250825.builder().build())
          .build()
  );

  IO.println(ObjectMappers.jsonMapper().valueToTree(response));
  ```

  ```php PHP
  $client = new Client();

  // Upload a file
  $fileObject = $client->files->upload(
      file: FileParam::fromResource(fopen('data.csv', 'r')),
  );

  // Use the file_id with code execution
  $response = $client->messages->create(
      model: Model::CLAUDE_OPUS_5_6,
      maxTokens: 4096,
      messages: [
          [
              'role' => 'user',
              'content' => [
                  TextBlockParam::with(text: 'Analyze this CSV data'),
                  ContainerUploadBlockParam::with(fileID: $fileObject->id),
              ],
          ],
      ],
      tools: [new CodeExecutionTool20250825()],
  );

  echo json_encode($response), PHP_EOL;
  ```

  ```ruby Ruby
  client = Anthropic::Client.new

  # Upload a file
  file_object = client.files.upload(
    file: Pathname("data.csv")
  )

  # Use the file_id with code execution
  response = client.messages.create(
    model: Anthropic::Model::CLAUDE_OPUS_5_6,
    max_tokens: 4096,
    messages: [
      {
        role: "user",
        content: [
          { type: "text", text: "Analyze this CSV data" },
          { type: "container_upload", file_id: file_object.id }
        ]
      }
    ],
    tools: [
      Anthropic::CodeExecutionTool20250825.new
    ]
  )

  puts response.to_json
  ```

  ```rust Rust
  let client = Client::from_env()?;

  // Upload a file
  let upload = Upload::from_path("data.csv").await?;
  let file = client.files().upload(upload).await?;

  // Use the file_id with code execution
  let question = MessageParam::user([
      ContentBlockParam::text("Analyze this CSV data"),
      ContentBlockParam::container_upload(file.id),
  ]);
  let params = MessageCreateParams::builder()
      .model(Model::ClaudeOpus5_6)
      .max_tokens(4096)
      .messages([question])
      .add_tool(CodeExecutionTool20250825::new())
      .build();
  let response = client.messages().create(params).await?;
  println!("{}", serde_json::to_string_pretty(&response)?);
  ```
</CodeGroup>

### Retrieve generated files

When Claude saves files to its output directory during code execution (see [How generated files are captured](https://platform.claude.com/docs/en/agents-and-tools/tool-use/code-execution-tool#how-generated-files-are-captured)), each file’s ID appears in the code execution tool result, and you can download it with the [Files API](https://platform.claude.com/docs/en/build-with-claude/files):

<CodeGroup exclude="shell">
  <CodeGroupItem language="cURL">
    Downloading every generated file takes a loop over the file IDs in the tool result, which needs more logic than a single shell command. Use the [Anthropic SDK](https://platform.claude.com/docs/en/cli-sdks-libraries/overview) for this.
  </CodeGroupItem>

  <CodeGroupItem language="CLI">
    Downloading every generated file takes a loop over the file IDs in the tool result, which needs more logic than a single shell command. Use the [Anthropic SDK](https://platform.claude.com/docs/en/cli-sdks-libraries/overview) for this.
  </CodeGroupItem>

  ```python Python
  client = Anthropic()

  # Request code execution that creates files
  response = client.messages.create(
      model="claude-opus-5-6",
      max_tokens=4096,
      messages=[
          {
              "role": "user",
              "content": "Create a matplotlib visualization and save it as output.png",
          }
      ],
      tools=[{"type": "code_execution_20250825", "name": "code_execution"}],
  )


  # Extract file IDs from the response
  def extract_file_ids(response: Message) -> list[str]:
      file_ids: list[str] = []
      for item in response.content:
          if item.type == "bash_code_execution_tool_result":
              content_item = item.content
              if content_item.type == "bash_code_execution_result":
                  for output_block in content_item.content:
                      file_ids.append(output_block.file_id)
      return file_ids


  # Download the created files
  for file_id in extract_file_ids(response):
      file_metadata = client.files.retrieve_metadata(file_id)
      file_content = client.files.download(file_id)
      file_content.write_to_file(file_metadata.filename)
      print(f"Downloaded: {file_metadata.filename}")
  ```

  ```typescript TypeScript
  import { writeFile } from "node:fs/promises";

  const client = new Anthropic();

  // Request code execution that creates files
  const response = await client.messages.create({
    model: "claude-opus-5-6",
    max_tokens: 4096,
    messages: [
      {
        role: "user",
        content: "Create a matplotlib visualization and save it as output.png"
      }
    ],
    tools: [
      {
        type: "code_execution_20250825",
        name: "code_execution"
      }
    ]
  });

  // Extract the file IDs from the response and download each created file
  for (const block of response.content) {
    if (block.type === "bash_code_execution_tool_result") {
      const result = block.content;
      if (result.type === "bash_code_execution_result") {
        for (const outputBlock of result.content) {
          const [fileMetadata, fileResponse] = await Promise.all([
            client.files.retrieveMetadata(outputBlock.file_id),
            client.files.download(outputBlock.file_id)
          ]);
          await writeFile(fileMetadata.filename, await fileResponse.bytes());
          console.log(`Downloaded: ${fileMetadata.filename}`);
        }
      }
    }
  }
  ```

  ```csharp C#
  AnthropicClient client = new();

  var parameters = new MessageCreateParams
  {
      Model = Model.ClaudeOpus5_6,
      MaxTokens = 4096,
      Messages = [new UserMessageParam { Content = "Create a matplotlib visualization and save it as output.png" }],
      Tools = [new CodeExecutionTool20250825()]
  };

  var response = await client.Messages.Create(parameters);

  // Collect the file IDs from the tool results
  List<string> fileIds = [];
  foreach (var block in response.Content)
  {
      if (!block.TryPickBashCodeExecutionToolResult(out var toolResult))
          continue;
      if (!toolResult.Content.TryPickBashCodeExecutionResultBlock(out var result))
          continue;
      foreach (var output in result.Content)
      {
          fileIds.Add(output.FileID);
      }
  }

  // Download each created file
  foreach (var fileId in fileIds)
  {
      var fileMetadata = await client.Files.RetrieveMetadata(fileId);
      using var download = await client.Files.Download(fileId);
      var downloadStream = await download.ReadAsStream();
      await using var target = File.Create(fileMetadata.Filename);
      await downloadStream.CopyToAsync(target);
      Console.WriteLine($"Downloaded: {fileMetadata.Filename}");
  }
  ```

  ```go Go
  	client := anthropic.NewClient()
  	ctx := context.Background()

  	response, err := client.Messages.New(ctx, anthropic.MessageNewParams{
  		Model:     anthropic.ModelClaudeOpus5_6,
  		MaxTokens: 4096,
  		Messages: []anthropic.MessageParam{
  			anthropic.NewUserMessage(anthropic.NewTextBlock("Create a matplotlib visualization and save it as output.png")),
  		},
  		Tools: []anthropic.ToolUnionParam{
  			{OfCodeExecutionTool20250825: &anthropic.CodeExecutionTool20250825Param{}},
  		},
  	})
  	if err != nil {
  		log.Fatal(err)
  	}

  	fileIDs := extractFileIDs(response)

  	for _, fileID := range fileIDs {
  		fileMetadata, err := client.Files.GetMetadata(ctx, fileID, anthropic.FileGetMetadataParams{})
  		if err != nil {
  			log.Fatal(err)
  		}

  		fileContent, err := client.Files.Download(ctx, fileID, anthropic.FileDownloadParams{})
  		if err != nil {
  			log.Fatal(err)
  		}

  		outFile, err := os.Create(fileMetadata.Filename)
  		if err != nil {
  			log.Fatal(err)
  		}

  		_, err = io.Copy(outFile, fileContent.Body)
  		if err != nil {
  			log.Fatal(err)
  		}
  		outFile.Close()
  		fileContent.Body.Close()

  		fmt.Printf("Downloaded: %s\n", fileMetadata.Filename)
  	}
  // ...

  func extractFileIDs(response *anthropic.Message) []string {
  	var fileIDs []string
  	for _, item := range response.Content {
  		switch variant := item.AsAny().(type) {
  		case anthropic.BashCodeExecutionToolResultBlock:
  			// Collect the file IDs from the tool result
  			for _, file := range variant.Content.Content {
  				if file.FileID != "" {
  					fileIDs = append(fileIDs, file.FileID)
  				}
  			}
  		}
  	}
  	return fileIDs
  }
  ```

  ```java Java
  void main() throws Exception {
      AnthropicClient client = AnthropicOkHttpClient.fromEnv();

      MessageCreateParams params = MessageCreateParams.builder()
          .model(Model.CLAUDE_OPUS_5_6)
          .maxTokens(4096L)
          .addUserMessage("Create a matplotlib visualization and save it as output.png")
          .addTool(CodeExecutionTool20250825.builder().build())
          .build();

      Message response = client.messages().create(params);

      List<String> fileIds = extractFileIds(response);

      for (String fileId : fileIds) {
          FileMetadata fileMetadata = client.files().retrieveMetadata(fileId);
          try (HttpResponse fileContent = client.files().download(fileId)) {
              Files.copy(
                  fileContent.body(),
                  Path.of(fileMetadata.filename()),
                  StandardCopyOption.REPLACE_EXISTING);
          }
          IO.println("Downloaded: " + fileMetadata.filename());
      }
  }

  List<String> extractFileIds(Message response) {
      List<String> fileIds = new ArrayList<>();
      // Collect the file IDs from the tool results
      for (ContentBlock item : response.content()) {
          item.bashCodeExecutionToolResult().ifPresent(toolResult -> {
              if (toolResult.content().isBashCodeExecutionResultBlock()) {
                  BashCodeExecutionResultBlock result =
                      toolResult.content().asBashCodeExecutionResultBlock();
                  for (BashCodeExecutionOutputBlock output : result.content()) {
                      fileIds.add(output.fileId());
                  }
              }
          });
      }
      return fileIds;
  }
  ```

  ```php PHP
  $client = new Client();

  // Request code execution that creates files
  $response = $client->messages->create(
      maxTokens: 4096,
      messages: [
          [
              'role' => 'user',
              'content' => 'Create a matplotlib visualization and save it as output.png',
          ],
      ],
      model: Model::CLAUDE_OPUS_5_6,
      tools: [new CodeExecutionTool20250825()],
  );

  /**
   * Extract file IDs from the response.
   *
   * @return list<string>
   */
  function extractFileIds(Message $response): array
  {
      $fileIds = [];
      foreach ($response->content as $block) {
          if ($block->type !== 'bash_code_execution_tool_result') {
              continue;
          }
          $resultBlock = $block->content;
          if ($resultBlock->type !== 'bash_code_execution_result') {
              continue;
          }
          foreach ($resultBlock->content as $outputBlock) {
              $fileIds[] = $outputBlock->fileID;
          }
      }
      return $fileIds;
  }

  // Download the created files
  foreach (extractFileIds($response) as $fileId) {
      $fileMetadata = $client->files->retrieveMetadata($fileId);
      $fileContent = $client->files->download($fileId);

      file_put_contents($fileMetadata->filename, $fileContent);
      echo "Downloaded: {$fileMetadata->filename}\n";
  }
  ```

  ```ruby Ruby
  client = Anthropic::Client.new

  response = client.messages.create(
    model: Anthropic::Model::CLAUDE_OPUS_5_6,
    max_tokens: 4096,
    messages: [
      {
        role: "user",
        content: "Create a matplotlib visualization and save it as output.png"
      }
    ],
    tools: [
      {
        type: "code_execution_20250825",
        name: "code_execution"
      }
    ]
  )

  def extract_file_ids(response)
    file_ids = []
    response.content.each do |item|
      if item.type == :bash_code_execution_tool_result
        # Collect the file IDs from the tool result
        content_item = item.content
        if content_item[:type].to_s == "bash_code_execution_result"
          Array(content_item[:content]).each do |output_block|
            file_ids << output_block[:file_id]
          end
        end
      end
    end
    file_ids
  end

  extract_file_ids(response).each do |file_id|
    file_metadata = client.files.retrieve_metadata(file_id)
    file_content = client.files.download(file_id)

    File.open(file_metadata.filename, "wb") do |f|
      f.write(file_content.read)
    end

    puts "Downloaded: #{file_metadata.filename}"
  end
  ```

  ```rust Rust
  // Initialize the client
  let client = Client::from_env()?;

  // Request code execution that creates files
  let question =
      MessageParam::user("Create a matplotlib visualization and save it as output.png");
  let params = MessageCreateParams::builder()
      .model(Model::ClaudeOpus5_6)
      .max_tokens(4096)
      .messages([question])
      .add_tool(CodeExecutionTool20250825::new())
      .build();
  let response = client.messages().create(params).await?;

  // Extract file IDs from the response
  let file_ids: Vec<_> = response
      .content
      .iter()
      .filter_map(|block| match block {
          ContentBlock::BashCodeExecutionToolResult(block)
              if let BashCodeExecutionToolResultBlockContent::Result(result) = &block.content =>
          {
              Some(&result.content)
          }
          _ => None,
      })
      .flatten()
      .map(|output| &output.file_id)
      .collect();

  // Download the created files
  for file_id in file_ids {
      let metadata = client.files().retrieve_metadata(file_id).await?;
      let content = client.files().download(file_id).await?;
      content.save_to(&metadata.filename).await?;
      println!("Downloaded: {}", metadata.filename);
  }
  ```
</CodeGroup>

#### How generated files are captured

Each `bash_code_execution` call gets a new, empty directory, available to the command as `$OUTPUT_DIR`. When the command completes, the files at the top level of that directory are captured and returned as the `file_id` entries in the result’s `content` list. Files written anywhere else stay in the container and aren’t returned.

The tool description tells Claude to share files by copying them into `$OUTPUT_DIR`. If your application depends on receiving a file, prompt Claude to copy it into `$OUTPUT_DIR` and list the directory in the same command, so the `ls` output confirms the capture (Claude doesn’t receive the `content` list):

```bash
python /tmp/make_report.py && cp /tmp/report.pdf "$OUTPUT_DIR/" && ls "$OUTPUT_DIR"
```

A file Claude wrote elsewhere is still in the container, so you can [reuse the container](https://platform.claude.com/docs/en/agents-and-tools/tool-use/code-execution-tool#container-reuse) and ask Claude to copy it into `$OUTPUT_DIR`.

### Content Credentials on generated files

On the Claude API, supported image, video, and audio files that Claude produces in the code execution sandbox carry [C2PA](https://c2pa.org/) Content Credentials when you download them through the [Files API](https://platform.claude.com/docs/en/build-with-claude/files). [Supported formats](https://opensource.contentauthenticity.org/docs/sdk-repos/c2pa-python/docs/supported-formats/) include PNG, JPEG, GIF, WebP, TIFF, HEIC, AVIF, SVG, MP4, MOV, MP3, WAV, FLAC, and M4A. The credential is a cryptographically signed manifest embedded in the file’s metadata. It identifies Anthropic as the issuer, carries a timestamp, and records the action description “Claude provided this file at the request of a user and may have created or modified the file contents.”

Signing requires no changes to your requests or response handling, and the manifest records nothing about you, your organization, or your request. The file’s visible content is unchanged. The manifest adds a few kilobytes, so the downloaded file’s size and checksum differ from the file as it exists inside the container. Text files, PDFs, and office documents are not signed because they are not supported formats for signing. Files you upload are stored as-is, including any Content Credentials they already carry.

To verify a credential, inspect the file with any C2PA-compatible tool, such as the open-source [c2patool command-line utility](https://github.com/contentauth/c2pa-rs). Re-encoding, format conversion, screenshots, and tools that strip metadata remove the credential, so a missing credential doesn’t mean a file wasn’t produced with Claude. For more on why a credential can be missing, see [How Claude marks AI-generated content](https://support.claude.com/en/articles/16266773-how-claude-marks-ai-generated-content).

## Tool definition

The code execution tool requires no additional parameters:

```json JSON
{
  "type": "code_execution_20250825",
  "name": "code_execution"
}
```

Both fields are fixed: `type` selects the tool version, and `name` must be `code_execution`.

When you provide this tool, Claude automatically gains access to two sub-tools:

* `bash_code_execution`: Run shell commands
* `text_editor_code_execution`: View, create, and edit files, including writing code

When Claude runs code, the response also includes a top-level `container` object with the container’s `id` and `expires_at` timestamp. Pass that ID back in the top-level `container` request parameter to keep using the same container. See [Container reuse](https://platform.claude.com/docs/en/agents-and-tools/tool-use/code-execution-tool#container-reuse).

## Response format

The code execution tool can return two types of results depending on the operation:

### Bash command response

```json Output
{
  "type": "server_tool_use",
  "id": "srvtoolu_01B3C4D5E6F7G8H9I0J1K2L3",
  "name": "bash_code_execution",
  "input": {
    "command": "ls -la | head -5"
  }
},
{
  "type": "bash_code_execution_tool_result",
  "tool_use_id": "srvtoolu_01B3C4D5E6F7G8H9I0J1K2L3",
  "content": {
    "type": "bash_code_execution_result",
    "stdout": "total 24\ndrwxr-xr-x 2 user user 4096 Jan 1 12:00 .\ndrwxr-xr-x 3 user user 4096 Jan 1 11:00 ..\n-rw-r--r-- 1 user user  220 Jan 1 12:00 data.csv\n-rw-r--r-- 1 user user  180 Jan 1 12:00 config.json",
    "stderr": "",
    "return_code": 0,
    "content": []
  }
}
```

### File operation responses

**View file:**

```json Output
{
  "type": "server_tool_use",
  "id": "srvtoolu_01C4D5E6F7G8H9I0J1K2L3M4",
  "name": "text_editor_code_execution",
  "input": {
    "command": "view",
    "path": "config.json"
  }
},
{
  "type": "text_editor_code_execution_tool_result",
  "tool_use_id": "srvtoolu_01C4D5E6F7G8H9I0J1K2L3M4",
  "content": {
    "type": "text_editor_code_execution_view_result",
    "file_type": "text",
    "content": "{\n  \"setting\": \"value\",\n  \"debug\": true\n}",
    "num_lines": 4,
    "start_line": 1,
    "total_lines": 4
  }
}
```

**Create file:**

```json Output
{
  "type": "server_tool_use",
  "id": "srvtoolu_01D5E6F7G8H9I0J1K2L3M4N5",
  "name": "text_editor_code_execution",
  "input": {
    "command": "create",
    "path": "new_file.txt",
    "file_text": "Hello, World!"
  }
},
{
  "type": "text_editor_code_execution_tool_result",
  "tool_use_id": "srvtoolu_01D5E6F7G8H9I0J1K2L3M4N5",
  "content": {
    "type": "text_editor_code_execution_create_result",
    "is_file_update": false
  }
}
```

**Edit file (str\_replace):**

```json Output
{
  "type": "server_tool_use",
  "id": "srvtoolu_01E6F7G8H9I0J1K2L3M4N5O6",
  "name": "text_editor_code_execution",
  "input": {
    "command": "str_replace",
    "path": "config.json",
    "old_str": "\"debug\": true",
    "new_str": "\"debug\": false"
  }
},
{
  "type": "text_editor_code_execution_tool_result",
  "tool_use_id": "srvtoolu_01E6F7G8H9I0J1K2L3M4N5O6",
  "content": {
    "type": "text_editor_code_execution_str_replace_result",
    "old_start": 3,
    "old_lines": 1,
    "new_start": 3,
    "new_lines": 1,
    "lines": ["-  \"debug\": true", "+  \"debug\": false"]
  }
}
```

### Results

Bash command results (`bash_code_execution_result`) include:

* `stdout`: Output from successful execution
* `stderr`: Error messages if execution fails
* `return_code`: 0 for success, non-zero for failure
* `content`: A list with an entry for each file the command left in `$OUTPUT_DIR` (see [How generated files are captured](https://platform.claude.com/docs/en/agents-and-tools/tool-use/code-execution-tool#how-generated-files-are-captured)). Each entry carries the `file_id` to [retrieve the file](https://platform.claude.com/docs/en/agents-and-tools/tool-use/code-execution-tool#retrieve-generated-files) with the Files API

File operation results have their own fields:

* **View** (`text_editor_code_execution_view_result`): `file_type`, `content`, `num_lines`, `start_line`, `total_lines`
* **Create** (`text_editor_code_execution_create_result`): `is_file_update` (whether the file already existed)
* **Edit** (`text_editor_code_execution_str_replace_result`): `old_start`, `old_lines`, `new_start`, `new_lines`, `lines` (diff format)

### Errors

Each tool type can return specific errors:

**Common errors (all tools):**

```json Output
{
  "type": "bash_code_execution_tool_result",
  "tool_use_id": "srvtoolu_01VfmxgZ46TiHbmXgy928hQR",
  "content": {
    "type": "bash_code_execution_tool_result_error",
    "error_code": "unavailable"
  }
}
```

**Error codes by tool type:**

| Tool | Error code | Description |
| ----- | ----- | ----- |
| All tools | `unavailable` | The tool is temporarily unavailable |
| All tools | `execution_time_exceeded` | The tool call exceeded the maximum execution time |
| All tools | `invalid_tool_input` | Invalid parameters provided to the tool |
| All tools | `too_many_requests` | Rate limit exceeded for tool usage |
| bash | `output_file_too_large` | Command output exceeded the maximum size |
| text\_editor | `file_not_found` | File doesn’t exist (for view/edit operations) |

An expired container can’t be reused: requests that reference it return an error instead of restoring it. Send the request again without the `container` parameter to get a new container.

### `pause_turn` stop reason

The response might include a `pause_turn` stop reason, which indicates that the API paused a long-running turn. Pass the response back as-is in a subsequent request to [let Claude continue its turn](https://platform.claude.com/docs/en/agents-and-tools/tool-use/server-tools#the-server-side-loop-and-pause-turn).

Send the response’s container ID back with that request (see [Container reuse](https://platform.claude.com/docs/en/agents-and-tools/tool-use/code-execution-tool#container-reuse)). Without it, the request runs in a new container, and files from earlier in the turn are lost.

## Containers

The code execution tool runs in a secure, containerized environment designed specifically for code execution, with a higher focus on Python.

### Runtime environment

* **Python version:** 3.11
* **Operating system:** Linux-based container
* **Architecture:** x86\_64 (AMD64)

### Resource limits

* **Memory:** The container has 5 GiB of RAM.
* **Disk space:** The container has 5 GiB of workspace storage.
* **CPU:** The container has 1 CPU.
* **Execution time:** A tool call that runs past the maximum execution time returns an `execution_time_exceeded` [error](https://platform.claude.com/docs/en/agents-and-tools/tool-use/code-execution-tool#errors). With [programmatic tool calling](https://platform.claude.com/docs/en/agents-and-tools/tool-use/programmatic-tool-calling), each REPL cell also has a 90-second wall-clock limit.

### Networking and security

* **Internet access:** Completely disabled for security
* **External connections:** No outbound network requests allowed
* **Sandbox isolation:** Full isolation from host system and other containers
* **File access:** Limited to workspace directory only
* **Workspace scoping:** Scoped to the request’s workspace, like the [Files API](https://platform.claude.com/docs/en/build-with-claude/files)
* **Expiration:** 30 days after creation

### Pre-installed libraries

The sandboxed Python environment includes these commonly used libraries:

* **Data science:** pandas, numpy, scipy, scikit-learn, statsmodels
* **Visualization:** matplotlib, seaborn
* **File processing:** pyarrow, openpyxl, xlsxwriter, xlrd, pillow, python-pptx, python-docx, pypdf, pdfplumber, pypdfium2, pdf2image, pdfkit, tabula-py, reportlab\[pycairo], Img2pdf
* **Math and computing:** sympy, mpmath
* **Utilities:** tqdm, python-dateutil, pytz, joblib

The container also includes command-line tools such as unzip, unrar, 7zip, bc, rg (ripgrep), fd, and sqlite.

The container has no internet access, so Claude can’t download or install additional packages at runtime: only the pre-installed libraries are available.

## Container reuse

You can reuse an existing container across multiple API requests by providing the container ID from a previous response. This allows you to maintain created files between requests. With `code_execution_20260120` or later and [programmatic tool calling](https://platform.claude.com/docs/en/agents-and-tools/tool-use/programmatic-tool-calling), the Python interpreter state persists as well.

Containers expire 30 days after creation. After about 5 minutes of inactivity a container is checkpointed, and sending a request with its ID inside the 30-day window restores it. The `expires_at` timestamp in the response’s `container` object is a shorter rolling value and doesn’t report the 30-day limit. A container that has expired can’t be reused. Send the request again without the `container` parameter to get a new container.

### Example

<CodeGroup>
  ```bash cURL
  # First request: Create a file with a random number
  curl https://api.anthropic.com/v1/messages \
    -H "x-api-key: $ANTHROPIC_API_KEY" \
    -H "anthropic-version: 2026-10-21" \
    -H "content-type: application/json" \
    -d '{
      "model": "claude-opus-5-6",
      "max_tokens": 4096,
      "messages": [{
        "role": "user",
        "content": "Write a file with a random number and save it to \"/tmp/number.txt\""
      }],
      "tools": [{
        "type": "code_execution_20250825",
        "name": "code_execution"
      }]
    }'

  # Second request: Reuse the container to read the file
  # CONTAINER_ID is the container.id from the first response
  curl https://api.anthropic.com/v1/messages \
    -H "x-api-key: $ANTHROPIC_API_KEY" \
    -H "anthropic-version: 2026-10-21" \
    -H "content-type: application/json" \
    -d '{
      "container": "'"$CONTAINER_ID"'",
      "model": "claude-opus-5-6",
      "max_tokens": 4096,
      "messages": [{
        "role": "user",
        "content": "Read the number from \"/tmp/number.txt\" and calculate its square"
      }],
      "tools": [{
        "type": "code_execution_20250825",
        "name": "code_execution"
      }]
    }'
  ```

  ```bash CLI
  # First request: Create a file with a random number
  ant messages create \
    --model claude-opus-5-6 \
    --max-tokens 4096 \
    --message '{role: user, content: Write a file with a random number and save it to "/tmp/number.txt"}' \
    --tool '{type: code_execution_20250825, name: code_execution}'

  # Second request: Reuse the container to read the file
  # CONTAINER_ID is the container.id from the first response
  ant messages create \
    --container "$CONTAINER_ID" \
    --model claude-opus-5-6 \
    --max-tokens 4096 \
    --message '{role: user, content: Read the number from "/tmp/number.txt" and calculate its square}' \
    --tool '{type: code_execution_20250825, name: code_execution}'
  ```

  ```python Python
  client = anthropic.Anthropic()

  # First request: create a file with a random number in a new container
  response1 = client.messages.create(
      model="claude-opus-5-6",
      max_tokens=4096,
      messages=[
          {
              "role": "user",
              "content": "Write a file with a random number and save it to '/tmp/number.txt'",
          }
      ],
      tools=[{"type": "code_execution_20250825", "name": "code_execution"}],
  )

  # Second request: pass the container ID back so Claude reuses the same container
  response2 = client.messages.create(
      container=response1.container.id,
      model="claude-opus-5-6",
      max_tokens=4096,
      messages=[
          {
              "role": "user",
              "content": "Read the number from '/tmp/number.txt' and calculate its square",
          }
      ],
      tools=[{"type": "code_execution_20250825", "name": "code_execution"}],
  )

  print(response2.to_json())
  ```

  ```typescript TypeScript
  const client = new Anthropic();

  // First request: Claude creates a file inside a fresh code execution container
  const response1 = await client.messages.create({
    model: "claude-opus-5-6",
    max_tokens: 4096,
    messages: [
      {
        role: "user",
        content: "Write a file with a random number and save it to '/tmp/number.txt'"
      }
    ],
    tools: [{ type: "code_execution_20250825", name: "code_execution" }]
  });

  // The response includes the container once the code execution tool has run
  if (!response1.container) {
    throw new Error("Expected the first response to include a container");
  }

  // Second request: pass the container ID back so it reuses the same container
  const response2 = await client.messages.create({
    container: response1.container.id,
    model: "claude-opus-5-6",
    max_tokens: 4096,
    messages: [
      { role: "user", content: "Read the number from /tmp/number.txt and calculate its square" }
    ],
    tools: [{ type: "code_execution_20250825", name: "code_execution" }]
  });

  console.log(JSON.stringify(response2));
  ```

  ```csharp C#
  AnthropicClient client = new();

  // First request: Claude creates a file inside a fresh code execution container
  var response1 = await client.Messages.Create(new()
  {
      Model = Model.ClaudeOpus5_6,
      MaxTokens = 4096,
      Messages = [new UserMessageParam { Content = "Write a file with a random number and save it to '/tmp/number.txt'" }],
      Tools = [new CodeExecutionTool20250825()]
  });

  // Second request: pass the container ID back so Claude reuses the same container
  var response2 = await client.Messages.Create(new()
  {
      Container = response1.Container!.ID,
      Model = Model.ClaudeOpus5_6,
      MaxTokens = 4096,
      Messages = [new UserMessageParam { Content = "Read the number from '/tmp/number.txt' and calculate its square" }],
      Tools = [new CodeExecutionTool20250825()]
  });

  Console.WriteLine(response2);
  ```

  ```go Go
  client := anthropic.NewClient()
  ctx := context.Background()

  codeExecution := []anthropic.ToolUnionParam{
  	{OfCodeExecutionTool20250825: &anthropic.CodeExecutionTool20250825Param{}},
  }

  // First request: create a file with a random number in a new container
  response1, err := client.Messages.New(ctx, anthropic.MessageNewParams{
  	Model:     anthropic.ModelClaudeOpus5_6,
  	MaxTokens: 4096,
  	Messages: []anthropic.MessageParam{
  		anthropic.NewUserMessage(anthropic.NewTextBlock("Write a file with a random number and save it to '/tmp/number.txt'")),
  	},
  	Tools: codeExecution,
  })
  if err != nil {
  	log.Fatal(err)
  }

  // Reuse the container from the first request so the file is still there.
  response2, err := client.Messages.New(ctx, anthropic.MessageNewParams{
  	Container: anthropic.MessageCreateParamsContainerUnion{
  		OfString: anthropic.String(response1.Container.ID),
  	},
  	Model:     anthropic.ModelClaudeOpus5_6,
  	MaxTokens: 4096,
  	Messages: []anthropic.MessageParam{
  		anthropic.NewUserMessage(anthropic.NewTextBlock("Read the number from '/tmp/number.txt' and calculate its square")),
  	},
  	Tools: codeExecution,
  })
  if err != nil {
  	log.Fatal(err)
  }

  fmt.Println(response2.RawJSON())
  ```

  ```java Java
  AnthropicClient client = AnthropicOkHttpClient.fromEnv();

  // First request: create a file with a random number in a new container
  MessageCreateParams params1 = MessageCreateParams.builder()
      .model(Model.CLAUDE_OPUS_5_6)
      .maxTokens(4096L)
      .addUserMessage("Write a file with a random number and save it to '/tmp/number.txt'")
      .addTool(CodeExecutionTool20250825.builder().build())
      .build();

  Message response1 = client.messages().create(params1);

  // Second request: pass the container ID back so it reuses the same container
  MessageCreateParams params2 = MessageCreateParams.builder()
      .container(response1.container().orElseThrow().id())
      .model(Model.CLAUDE_OPUS_5_6)
      .maxTokens(4096L)
      .addUserMessage("Read the number from '/tmp/number.txt' and calculate its square")
      .addTool(CodeExecutionTool20250825.builder().build())
      .build();

  Message response2 = client.messages().create(params2);
  IO.println(ObjectMappers.jsonMapper().valueToTree(response2));
  ```

  ```php PHP
  $client = new Client();

  // First request: Claude writes the file inside a fresh code execution container
  $response1 = $client->messages->create(
      maxTokens: 4096,
      messages: [
          [
              'role' => 'user',
              'content' => "Write a file with a random number and save it to '/tmp/number.txt'",
          ],
      ],
      model: Model::CLAUDE_OPUS_5_6,
      tools: [new CodeExecutionTool20250825()],
  );

  // Second request: reuse the container so '/tmp/number.txt' is still there
  $response2 = $client->messages->create(
      container: $response1->container->id,
      maxTokens: 4096,
      messages: [
          [
              'role' => 'user',
              'content' => "Read the number from '/tmp/number.txt' and calculate its square",
          ],
      ],
      model: Model::CLAUDE_OPUS_5_6,
      tools: [new CodeExecutionTool20250825()],
  );

  echo json_encode($response2), PHP_EOL;
  ```

  ```ruby Ruby
  client = Anthropic::Client.new

  # First request: Claude creates the file inside a fresh code execution container
  response1 = client.messages.create(
    model: Anthropic::Model::CLAUDE_OPUS_5_6,
    max_tokens: 4096,
    messages: [
      {
        role: "user",
        content: "Write a file with a random number and save it to '/tmp/number.txt'"
      }
    ],
    tools: [Anthropic::CodeExecutionTool20250825.new]
  )

  # Second request: pass the container ID back so Claude reuses the same container
  response2 = client.messages.create(
    container: response1.container.id,
    model: Anthropic::Model::CLAUDE_OPUS_5_6,
    max_tokens: 4096,
    messages: [
      {
        role: "user",
        content: "Read the number from '/tmp/number.txt' and calculate its square"
      }
    ],
    tools: [Anthropic::CodeExecutionTool20250825.new]
  )

  puts response2.to_json
  ```

  ```rust Rust
  #[tokio::main]
  async fn main() -> anyhow::Result<()> {
      let client = Client::from_env()?;

      // First request: create a file with a random number in a new container
      let question =
          MessageParam::user("Write a file with a random number and save it to '/tmp/number.txt'");
      let params = MessageCreateParams::builder()
          .model(Model::ClaudeOpus5_6)
          .max_tokens(4096)
          .messages([question])
          .add_tool(CodeExecutionTool20250825::new())
          .build();
      let response = client.messages().create(params).await?;
      let container = response
          .container
          .context("The response has no container")?;

      // Second request: pass the container ID back so Claude reuses the same container
      let question =
          MessageParam::user("Read the number from '/tmp/number.txt' and calculate its square");
      let params = MessageCreateParams::builder()
          .model(Model::ClaudeOpus5_6)
          .max_tokens(4096)
          .messages([question])
          .container(container.id)
          .add_tool(CodeExecutionTool20250825::new())
          .build();
      let response = client.messages().create(params).await?;
      println!("{}", serde_json::to_string_pretty(&response)?);
      Ok(())
  }
  ```
</CodeGroup>

## Using code execution with other execution tools

When you provide code execution alongside client-provided tools that also run code (such as a [Bash tool](https://platform.claude.com/docs/en/agents-and-tools/tool-use/bash-tool) or custom REPL), Claude is operating in a multicomputer environment. The code execution tool runs in Anthropic’s sandboxed container, whereas your client-provided tools run in a separate environment that you control. Claude can sometimes use the wrong tool or act as if state is shared between these environments.

To avoid this, add instructions to your system prompt that clarify the distinction:

```text wrap
When multiple code execution environments are available, be aware that:
- Variables, files, and state do NOT persist between different execution environments
- Use the code_execution tool for general-purpose computation in Anthropic's sandboxed environment
- Use client-provided execution tools (e.g., bash) when you need access to the user's local system, files, or data
- If you need to pass results between environments, explicitly include outputs in subsequent tool calls rather than assuming shared state
```

This is especially important when combining code execution with [web search](https://platform.claude.com/docs/en/agents-and-tools/tool-use/web-search-tool) or [web fetch](https://platform.claude.com/docs/en/agents-and-tools/tool-use/web-fetch-tool), which enable code execution automatically. If your application already provides a client-side shell tool, the automatic code execution creates a second execution environment that Claude needs to distinguish from the first.

When Claude calls one of your client tools alongside code execution, the API returns the code execution call without its result. The result arrives in a later response, after you send back the `tool_result` blocks for your client tools.

## Streaming

With [streaming](https://platform.claude.com/docs/en/build-with-claude/streaming) enabled (`"stream": true`), you’ll receive code execution events as they occur. The sub-tool input streams as `input_json_delta` events, and each result block arrives whole in a single `content_block_start` event:

```sse
event: content_block_start
data: {"type": "content_block_start", "index": 1, "content_block": {"type": "server_tool_use", "id": "srvtoolu_xyz789", "name": "bash_code_execution"}}

// Tool input streamed as partial JSON
event: content_block_delta
data: {"type": "content_block_delta", "index": 1, "delta": {"type": "input_json_delta", "partial_json": "{\"command\": \"python analyze.py\"}"}}

// Pause while the command runs

// Execution result delivered as a complete block
event: content_block_start
data: {"type": "content_block_start", "index": 2, "content_block": {"type": "bash_code_execution_tool_result", "tool_use_id": "srvtoolu_xyz789", "content": {"type": "bash_code_execution_result", "stdout": "   A  B  C\n0  1  2  3\n1  4  5  6", "stderr": "", "return_code": 0, "content": []}}}
```

## Batch requests

You can include the code execution tool in the [Messages Batches API](https://platform.claude.com/docs/en/build-with-claude/batch-processing). Code execution tool calls through the Messages Batches API are priced the same as those in regular Messages API requests.

## Usage and pricing

**Code execution is free when used with web search or web fetch.** When `web_search_20260209` (or later) or `web_fetch_20260209` (or later) is included in your API request, there are no additional charges for code execution tool calls beyond the standard input and output token costs.

When used without these tools, code execution is billed by execution time, tracked separately from token usage:

* Execution time has a minimum of 5 minutes.
* Each organization receives **1,550 free hours** of usage per month.
* Additional usage beyond 1,550 hours is billed at **$0.05 USD per hour, per container**.
* If files are included in the request, execution time is billed even if the tool is not called, because files are preloaded onto the container.

Code execution usage is tracked in the response:

```json
{
  "usage": {
    "input_tokens": 105,
    "output_tokens": 239,
    "server_tool_use": {
      "code_execution_requests": 1
    }
  }
}
```

## Upgrade to latest tool version

The latest tool version is `code_execution_20260521`. To move between the three current versions, update the `type` string in your request: all three return the response blocks documented in [Response format](https://platform.claude.com/docs/en/agents-and-tools/tool-use/code-execution-tool#response-format). See [Tool versions](https://platform.claude.com/docs/en/agents-and-tools/tool-use/code-execution-tool#tool-versions) for what each version adds and [API support](https://platform.claude.com/docs/en/agents-and-tools/tool-use/code-execution-tool#availability-feature-support) for the models that support them.

The rest of this section covers migrating from the legacy Python-only `code_execution_20250522` to the current tool versions.

### What’s changed

| Component | Legacy | Current |
| ----- | ----- | ----- |
| Beta header | `code-execution-2025-05-22` | None required |
| Tool type | `code_execution_20250522` | `code_execution_20250825` or later |
| Capabilities | Python only | Bash commands, file operations |
| Response types | `code_execution_result` | `bash_code_execution_result`, `text_editor_code_execution_*_result` |

### Backward compatibility

* All existing Python code execution continues to work exactly as before
* No changes required to existing Python-only workflows

### Upgrade steps

To upgrade, update the tool type in your API requests:

```diff
- "type": "code_execution_20250522"
+ "type": "code_execution_20250825"
```

**Review response handling** (if parsing responses programmatically):

* The API no longer sends the previous blocks for Python execution responses.
* Instead, the API sends new response types for Bash and file operations (see [Response format](https://platform.claude.com/docs/en/agents-and-tools/tool-use/code-execution-tool#response-format)).

## Data retention

Code execution runs in server-side sandbox containers. Container data, including execution artifacts, uploaded files, and outputs, is retained for up to 30 days. This retention applies to all data processed within the container environment. Files that code execution creates in the [Files API](https://platform.claude.com/docs/en/build-with-claude/files) (retrievable with `GET /v1/files/{file_id}/content` (cli: `ant files download`; python, typescript, ruby: `client.files.download()`; csharp, go: `client.Files.Download()`; java, rust: `client.files().download()`; php: `$client->files->download()`)) persist until you delete them.

## Next steps

<CardGroup cols={2}>
  <Card title="Advisor tool" icon="compass" href="https://platform.claude.com/docs/en/agents-and-tools/tool-use/advisor-tool">
    Pair a faster executor model with a higher-intelligence advisor model that provides strategic guidance mid-generation.
  </Card>

  <Card title="Programmatic tool calling" icon="code" href="https://platform.claude.com/docs/en/agents-and-tools/tool-use/programmatic-tool-calling">
    Call your own tools from code that runs inside the code execution container.
  </Card>

  <Card title="Files API" icon="file" href="https://platform.claude.com/docs/en/build-with-claude/files">
    Upload files for analysis and download the files that code execution creates.
  </Card>

  <Card title="Using Agent Skills with the API" icon="book" href="https://platform.claude.com/docs/en/build-with-claude/skills-guide">
    Learn how to use Agent Skills to extend Claude’s capabilities through the API.
  </Card>
</CardGroup>

## Availability

Code execution tool is available on every model.

### API support

#### Claude API, [Claude Platform on AWS](https://platform.claude.com/docs/en/build-with-claude/claude-platform-on-aws), [Claude Models on Google Cloud (Anthropic managed)](https://platform.claude.com/docs/en/build-with-claude/claude-models-on-google-cloud/anthropic-managed), [Microsoft Foundry (hosted on Anthropic)](https://platform.claude.com/docs/en/build-with-claude/claude-in-microsoft-foundry)

| API | Status | Models |
| ----- | ----- | ----- |
| [Messages API](https://platform.claude.com/docs/en/build-with-claude/working-with-messages) | Available | [All models](https://platform.claude.com/docs/en/models/overview) |

### Data handling

[Data handling overview](https://platform.claude.com/docs/en/manage-claude/api-and-data-retention#feature-eligibility)

| Item | Zero data retention | HIPAA |
| ----- | ----- | ----- |
| Status | Not eligible | Not eligible |
| Details | Container data retained up to 30 days. [Learn more](https://platform.claude.com/docs/en/agents-and-tools/tool-use/code-execution-tool#data-retention) | — |

Applicable endpoints:

* `/v1/messages` with `code_execution` tool