---
title: Computer use tool
url: https://platform.claude.com/docs/en/agents-and-tools/tool-use/computer-use-tool
description: Give Claude screenshot, mouse, and keyboard control of a desktop environment with the computer use tool, the computer_toolset_20260801 client toolset.
featureMetadata:
  betaHeader: computer-use-2025-11-24, computer-use-2025-01-24
  zdr:
    eligibility: eligible
    note: Restrictions apply to [Covered Models](https://platform.claude.com/docs/en/manage-claude/api-and-data-retention#model-specific-data-retention-requirements). Client-side tool where screenshots and files are captured and stored in your environment, not by Anthropic.
  supportedModels:
    - claude-fable-5-2
    - claude-mythos-5-2
    - claude-fable-5-1
    - claude-mythos-5-1
    - claude-fable-5
    - claude-mythos-5
    - claude-opus-5-6
    - claude-opus-5-5
    - claude-opus-5
    - claude-sonnet-5-6
    - claude-sonnet-5-5
    - claude-sonnet-5
    - claude-haiku-5-5
    - claude-haiku-4-5-20251001
    - claude-opus-4-8
    - claude-opus-4-7
    - claude-opus-4-6
    - claude-sonnet-4-6
    - claude-opus-4-5-20251101
  supportedPlatforms:
    Claude API: stable
    Amazon Bedrock: stable
    Amazon Bedrock (bedrock-runtime): stable
    Claude Platform on AWS: stable
    Claude Models on Google Cloud (Anthropic managed): stable
    Claude Models on Google Cloud (Google managed): stable
    Microsoft Foundry: stable
  details:
    - Some models, such as Claude Opus 5.5 on the Claude API, accept only the `computer_toolset_20260801` toolset and return a 400 error for earlier versions. [Earlier tool versions](https://platform.claude.com/docs/en/agents-and-tools/tool-use/computer-use-tool#earlier-tool-versions) lists the models that can use an earlier version.
    - Claude Opus 4.7, Claude Opus 4.6, Claude Sonnet 4.6, and Claude Opus 4.5 support computer use only through the `computer_20251124` tool version, which requires a beta header; see [Earlier tool versions](https://platform.claude.com/docs/en/agents-and-tools/tool-use/computer-use-tool#earlier-tool-versions).
    - To move a `computer_20251124` or `computer_20250124` integration to the toolset, see [Migrate from `computer_20251124`](https://platform.claude.com/docs/en/agents-and-tools/tool-use/computer-use-tool#migrate-from-computer-20251124).
---

<Note>
  **Start with the SDK toolsets:** For `computer_toolset_20260801`, the Python and TypeScript SDKs have a computer toolset class, in beta. Start from [a partner’s integration](https://platform.claude.com/docs/en/agents-and-tools/tool-use/browser-use-sdk#partner-integrations), or see the [computer toolset](https://platform.claude.com/docs/en/agents-and-tools/tool-use/browser-use-sdk#computer-toolset) section of the SDK toolsets page. Use this page as the tool reference, or when you handle the tool calls yourself.
</Note>

Claude can interact with computer environments through the computer use tool, which provides screenshot capabilities and mouse/keyboard control for autonomous desktop interaction.

The computer use tool is an Anthropic-defined [client toolset](https://platform.claude.com/docs/en/agents-and-tools/tool-use/tool-reference#client-toolsets): one `{"type": "computer_toolset_20260801"}` entry in `tools` gives Claude 17 member tools such as `screenshot`, `left_click`, `type`, and `zoom`, and your application runs every call in an environment you control. It isn’t currently available in [Claude Managed Agents](https://platform.claude.com/docs/en/managed-agents/tools). Claude’s calls are `tool_use` blocks whose `name` is the member and which carry `"toolset_name": "computer"`, often several in one turn (a [batch action](https://platform.claude.com/docs/en/agents-and-tools/tool-use/computer-use-tool#batch-actions)).

For tasks that stay inside webpages, the [browser use tool](https://platform.claude.com/docs/en/agents-and-tools/tool-use/browser-use-tool) is the closer fit: its member tools read and act on the page itself, and it doesn’t need a full desktop environment.

See [API support](https://platform.claude.com/docs/en/agents-and-tools/tool-use/computer-use-tool#availability-feature-support) for the models and platforms that support the toolset. [Earlier tool versions](https://platform.claude.com/docs/en/agents-and-tools/tool-use/computer-use-tool#earlier-tool-versions) lists each earlier version’s beta header and the models to use it with.

## Security considerations

Computer use has unique risks distinct from standard API features. These risks are heightened when interacting with the internet.

<Warning>
  To minimize risks, consider taking precautions such as:

  1. Using a dedicated virtual machine or container with minimal privileges to prevent direct system attacks or accidents.
  2. Avoiding giving the model access to sensitive data, such as account login information, to prevent information theft.
  3. Limiting internet access to an allowlist of domains to reduce exposure to malicious content.
  4. Asking a human to confirm decisions that might result in meaningful real-world consequences and any tasks requiring affirmative consent, such as accepting cookies, completing financial transactions, or agreeing to terms of service.
</Warning>

In some circumstances, Claude follows commands found in content even when they conflict with your instructions. For example, instructions on webpages or contained in images might override your instructions or cause Claude to make mistakes. Take precautions to isolate Claude from sensitive data and actions to avoid risks related to prompt injection.

Anthropic has trained the model to resist these prompt injections and has added an extra layer of defense. If you use the computer use tool, classifiers automatically scan what the tool returns, such as screenshots, to flag potential prompt injections. When these classifiers identify a potential prompt injection, they steer the model to check whether the instruction really came from you before acting on it.

This extra protection isn’t ideal for every use case (for example, use cases without a human in the loop), so if you’d like to opt out and turn it off, [contact support](https://support.claude.com/en/). The precautions listed earlier remain important even with these classifiers in place.

Inform end users of relevant risks and obtain their consent before enabling computer use in your own products.

## Quick start

Add the computer use toolset to the `tools` array of a [Messages API](https://platform.claude.com/docs/en/api/messages/create) request as `{"type": "computer_toolset_20260801"}`. The request needs no beta header. This example also declares the [text editor tool](https://platform.claude.com/docs/en/agents-and-tools/tool-use/text-editor-tool) and [bash tool](https://platform.claude.com/docs/en/agents-and-tools/tool-use/bash-tool), which Claude typically uses alongside computer use:

<CodeGroup>
  ```bash cURL
  curl https://api.anthropic.com/v1/messages \
    -H "content-type: application/json" \
    -H "x-api-key: $ANTHROPIC_API_KEY" \
    -H "anthropic-version: 2026-10-21" \
    -d '{
      "model": "claude-opus-5-6",
      "max_tokens": 1024,
      "tools": [
        {
          "type": "computer_toolset_20260801"
        },
        {
          "type": "text_editor_20250728",
          "name": "str_replace_based_edit_tool"
        },
        {
          "type": "bash_20250124",
          "name": "bash"
        }
      ],
      "messages": [
        {
          "role": "user",
          "content": "Save a picture of a cat to my desktop."
        }
      ]
    }'
  ```

  ```bash CLI
  ant messages create <<'YAML'
  model: claude-opus-5-6
  max_tokens: 1024
  tools:
    - type: computer_toolset_20260801
    - type: text_editor_20250728
      name: str_replace_based_edit_tool
    - type: bash_20250124
      name: bash
  messages:
    - role: user
      content: Save a picture of a cat to my desktop.
  YAML
  ```

  ```python Python
  client = anthropic.Anthropic()

  response = client.messages.create(
      model="claude-opus-5-6",
      max_tokens=1024,
      tools=[
          {"type": "computer_toolset_20260801"},
          {"type": "text_editor_20250728", "name": "str_replace_based_edit_tool"},
          {"type": "bash_20250124", "name": "bash"},
      ],
      messages=[{"role": "user", "content": "Save a picture of a cat to my desktop."}],
  )
  print(response)
  ```

  ```typescript TypeScript
  const client = new Anthropic();

  const response = await client.messages.create({
    model: "claude-opus-5-6",
    max_tokens: 1024,
    tools: [
      {
        type: "computer_toolset_20260801"
      },
      {
        type: "text_editor_20250728",
        name: "str_replace_based_edit_tool"
      },
      {
        type: "bash_20250124",
        name: "bash"
      }
    ],
    messages: [{ role: "user", content: "Save a picture of a cat to my desktop." }]
  });

  console.log(response);
  ```

  ```csharp C#
  var client = new AnthropicClient();

  var parameters = new MessageCreateParams
  {
      Model = Model.ClaudeOpus5_6,
      MaxTokens = 1024,
      Tools =
      [
          new ComputerToolset20260801(),
          new ToolTextEditor20250728(),
          new ToolBash20250124(),
      ],
      Messages = [new UserMessageParam { Content = "Save a picture of a cat to my desktop." }],
  };

  var response = await client.Messages.Create(parameters);
  Console.WriteLine(response);
  ```

  ```go Go
  client := anthropic.NewClient()

  response, err := client.Messages.New(context.TODO(), anthropic.MessageNewParams{
  	Model:     anthropic.ModelClaudeOpus5_6,
  	MaxTokens: 1024,
  	Tools: []anthropic.ToolUnionParam{
  		{OfComputerToolset20260801: &anthropic.ComputerToolset20260801Param{}},
  		{OfTextEditor20250728: &anthropic.ToolTextEditor20250728Param{}},
  		{OfBashTool20250124: &anthropic.ToolBash20250124Param{}},
  	},
  	Messages: []anthropic.MessageParam{
  		anthropic.NewUserMessage(anthropic.NewTextBlock("Save a picture of a cat to my desktop.")),
  	},
  })
  if err != nil {
  	log.Fatal(err)
  }
  fmt.Println(response.RawJSON())
  ```

  ```java Java
  import com.anthropic.models.messages.ComputerToolset20260801;
  // ...
  import com.anthropic.models.messages.ToolBash20250124;
  import com.anthropic.models.messages.ToolTextEditor20250728;

  void main() {
      AnthropicClient client = AnthropicOkHttpClient.fromEnv();

      MessageCreateParams params = MessageCreateParams.builder()
          .model(Model.CLAUDE_OPUS_5_6)
          .maxTokens(1024L)
          .addTool(ComputerToolset20260801.builder().build())
          .addTool(ToolTextEditor20250728.builder().build())
          .addTool(ToolBash20250124.builder().build())
          .addUserMessage("Save a picture of a cat to my desktop.")
          .build();

      Message response = client.messages().create(params);
      IO.println(response);
  }
  ```

  ```php PHP
  $client = new Client();

  $response = $client->messages->create(
      maxTokens: 1024,
      messages: [
          ['role' => 'user', 'content' => 'Save a picture of a cat to my desktop.'],
      ],
      model: Model::CLAUDE_OPUS_5_6,
      tools: [
          ['type' => 'computer_toolset_20260801'],
          [
              'type' => 'text_editor_20250728',
              'name' => 'str_replace_based_edit_tool',
          ],
          [
              'type' => 'bash_20250124',
              'name' => 'bash',
          ],
      ],
  );

  echo $response;
  ```

  ```ruby Ruby
  client = Anthropic::Client.new

  response = client.messages.create(
    model: Anthropic::Model::CLAUDE_OPUS_5_6,
    max_tokens: 1024,
    tools: [
      { type: "computer_toolset_20260801" },
      {
        type: "text_editor_20250728",
        name: "str_replace_based_edit_tool"
      },
      {
        type: "bash_20250124",
        name: "bash"
      }
    ],
    messages: [
      { role: "user", content: "Save a picture of a cat to my desktop." }
    ]
  )

  puts response
  ```

  ```rust Rust
  let client = Client::from_env()?;

  let question = MessageParam::user("Save a picture of a cat to my desktop.");
  let params = MessageCreateParams::builder()
      .model(Model::ClaudeOpus5_6)
      .max_tokens(1024)
      .messages([question])
      .add_tool(ComputerToolset20260801::new())
      .add_tool(ToolTextEditor20250728::new())
      .add_tool(ToolBash20250124::new())
      .build();
  let response = client.messages().create(params).await?;
  println!("{response:#?}");
  ```
</CodeGroup>

When Claude acts on the desktop, the response has a `stop_reason` of `tool_use` and contains one or more member `tool_use` blocks, each naming a member tool and carrying `"toolset_name": "computer"`. Partway through this task, after Claude has received a screenshot of the desktop, a response might look like this:

```json Output
{
  "id": "msg_01UZ3bXcQH8mTqNhVfL9eK2p",
  "type": "message",
  "role": "assistant",
  "model": "claude-opus-5-6",
  "content": [
    {
      "type": "text",
      "text": "I'll open the web browser to find a picture of a cat."
    },
    {
      "type": "tool_use",
      "id": "toolu_01WkoTUvSHDzTBu2xnGk8Ep8",
      "name": "left_click",
      "toolset_name": "computer",
      "input": { "coordinate": [512, 742] }
    },
    {
      "type": "tool_use",
      "id": "toolu_017nJn3RgSCkTMwuZDb4uUov",
      "name": "screenshot",
      "toolset_name": "computer",
      "input": {}
    }
  ],
  "stop_reason": "tool_use",
  "stop_sequence": null
}
```

Your application runs each call in order in your own environment, returns one `tool_result` block for each `tool_use` block, and calls the API again; [How computer use works](https://platform.claude.com/docs/en/agents-and-tools/tool-use/computer-use-tool#how-computer-use-works) describes that loop, and the rest of this page shows how to implement it.

***

## How computer use works

<Steps>
  <Step title="Provide Claude with the computer use tool and a user prompt">
    * Add the computer use toolset (and optionally other tools) to the `tools` array of your API request.
    * Include a user prompt that requires desktop interaction, for example, “Save a picture of a cat to my desktop.”
  </Step>

  <Step title="Claude responds with member tool calls">
    * Claude assesses whether acting on the desktop can help with the user’s query.
    * If so, Claude responds with one or more member `tool_use` blocks, such as `screenshot`, `left_click`, or `type`, each carrying `"toolset_name": "computer"`. A response with several of these blocks is a [batch action](https://platform.claude.com/docs/en/agents-and-tools/tool-use/computer-use-tool#batch-actions).
    * The API response has a `stop_reason` of `tool_use`, signaling a tool use request.
  </Step>

  <Step title="Run the calls in order and return results">
    * Iterate over every `tool_use` block in the response, in order. For each one, dispatch on the member `name` together with `toolset_name`, and perform that action with the block’s `input` on your container or virtual machine.
    * Continue the conversation with a new `user` message that contains one `tool_result` block for each `tool_use` block, matched by `tool_use_id`. Echo each block’s `toolset_name` on its result. Return an image for `screenshot` and `zoom`. For the other actions, text is enough.
    * If an action fails, return `is_error: true` for that block and answer the rest of the batch as described in [Batch actions](https://platform.claude.com/docs/en/agents-and-tools/tool-use/computer-use-tool#batch-actions).
  </Step>

  <Step title="Claude continues until the task is complete">
    * Claude analyzes the tool results to determine if more actions are needed or the task has been completed.
    * If Claude determines more actions are needed, it responds with another `tool_use` `stop_reason`; return to step 3.
    * Otherwise, it returns a text response to the user.
  </Step>
</Steps>

Steps 3 and 4, repeated without user input, form the “agent loop”: Claude responds with a tool use request, and your application responds to Claude with the results of evaluating that request.

### Batch actions

Claude can plan a short sequence of actions, such as click, type, and then take a screenshot, and return them together in one response. This is called a batch action; it uses the same response shape as [parallel tool use](https://platform.claude.com/docs/en/agents-and-tools/tool-use/parallel-tool-use) with one difference: you run the blocks in order rather than concurrently.

A response with a three-action batch looks like this:

```json
{
  "role": "assistant",
  "content": [
    {
      "type": "tool_use",
      "id": "toolu_01HqCF3nJ4Vzr8sTkPZ2wxYA",
      "name": "left_click",
      "toolset_name": "computer",
      "input": { "coordinate": [640, 60] }
    },
    {
      "type": "tool_use",
      "id": "toolu_01Ppr3sZ3TnE9m6VUu4RyH2K",
      "name": "type",
      "toolset_name": "computer",
      "input": { "text": "pictures of cats" }
    },
    {
      "type": "tool_use",
      "id": "toolu_01Xf5W1sD8Q9aBcJ7kLmN2pQ",
      "name": "screenshot",
      "toolset_name": "computer",
      "input": {}
    }
  ]
}
```

Return one `tool_result` block for each `tool_use` block, matched by `tool_use_id`, all in the next `user` message. Every result for a member tool must carry `"toolset_name": "computer"`; a result that omits it, or that names a different toolset from its `tool_use` block, is rejected. Only `screenshot` and `zoom` results need an image; for the other members, a short text acknowledgment such as `OK` is enough (`cursor_position` returns the coordinates as text):

```json
{
  "role": "user",
  "content": [
    {
      "type": "tool_result",
      "tool_use_id": "toolu_01HqCF3nJ4Vzr8sTkPZ2wxYA",
      "toolset_name": "computer",
      "content": [{ "type": "text", "text": "OK" }]
    },
    {
      "type": "tool_result",
      "tool_use_id": "toolu_01Ppr3sZ3TnE9m6VUu4RyH2K",
      "toolset_name": "computer",
      "content": [{ "type": "text", "text": "OK" }]
    },
    {
      "type": "tool_result",
      "tool_use_id": "toolu_01Xf5W1sD8Q9aBcJ7kLmN2pQ",
      "toolset_name": "computer",
      "content": [
        {
          "type": "image",
          "source": {
            "type": "base64",
            "media_type": "image/png",
            "data": "iVBORw0KGgo..."
          }
        }
      ]
    }
  ]
}
```

**Run blocks in order and stop at the first failure.** Later actions in a batch usually depend on earlier ones: the `type` in this example enters text into whatever the preceding click focused. Run the blocks sequentially in the order they appear in `content`, and if one fails, don’t run the rest. Every `tool_use` block still needs a `tool_result`, so answer the batch as follows:

* For each action that succeeded, return its normal result.
* For the action that failed, return `is_error: true` with a text description of what went wrong.
* For every later action in the batch, return `is_error: true` with exactly this text (the browser use tool uses its own [halt text](https://platform.claude.com/docs/en/agents-and-tools/tool-use/browser-use-tool#batch-actions)):

```json
{
  "type": "tool_result",
  "tool_use_id": "toolu_01Xf5W1sD8Q9aBcJ7kLmN2pQ",
  "toolset_name": "computer",
  "is_error": true,
  "content": "Not executed: an earlier computer action in this turn failed."
}
```

Claude then reads which actions succeeded, which one failed, and which were skipped, and replans on its next turn. A request that leaves any `tool_use` block in the batch unanswered is rejected with an `invalid_request_error`, so an agent loop that reads only the first block fails on its next call. If your application asks a human to confirm consequential actions, make that check before each block runs, because a batch can complete a multistep action within one turn.

Claude typically finishes a batch with `screenshot` so it can observe the outcome before determining what to do next. When a batch doesn’t end with one, your application can attach a screenshot as an extra `image` block on the last result in the batch so that Claude always receives the current state of the screen, which saves a round trip compared with waiting for Claude to ask. You can also prompt Claude to end every batch with a screenshot (see [Optimize model performance with prompting](https://platform.claude.com/docs/en/agents-and-tools/tool-use/computer-use-tool#optimize-model-performance-with-prompting)).

### The computing environment

Computer use requires a sandboxed computing environment where Claude can safely interact with applications and the web. This environment includes:

1. **Virtual display:** A virtual X11 display server (using Xvfb) that renders the desktop interface that Claude receives as screenshots and controls with mouse/keyboard actions.

2. **Desktop environment:** A lightweight UI with window manager (Mutter) and panel (Tint2) running on Linux, which provides a consistent graphical interface for Claude to interact with.

3. **Applications:** Preinstalled Linux applications such as Firefox, LibreOffice, text editors, and file managers that Claude can use to complete tasks.

4. **Tool implementations:** Integration code that translates Claude’s abstract tool requests (such as “move mouse” or “take screenshot”) into actual operations in the virtual environment.

5. **Agent loop:** A program that handles communication between Claude and the environment, sending Claude’s actions to the environment and returning the results (screenshots, command outputs) back to Claude.

When you use computer use, Claude doesn’t directly connect to this environment. Instead, your application:

1. Receives Claude’s tool use requests.
2. Translates them into actions in your computing environment.
3. Captures the results (such as screenshots and command outputs).
4. Returns these results to Claude.

For security and isolation, the reference implementation runs all of this inside a Docker container with appropriate port mappings for viewing and interacting with the environment.

***

## How to implement computer use

Upgrading an existing `computer_20251124` integration? Start with [Migrate from `computer_20251124`](https://platform.claude.com/docs/en/agents-and-tools/tool-use/computer-use-tool#migrate-from-computer-20251124); the rest of this section applies to both new and migrated integrations.

<Tip>
  The [computer use reference implementation](https://github.com/anthropics/claude-quickstarts/tree/main/computer-use-demo) is a complete working example: a [containerized environment](https://github.com/anthropics/claude-quickstarts/blob/main/computer-use-demo/Dockerfile) suitable for computer use, implementations of [the computer use tools](https://github.com/anthropics/claude-quickstarts/tree/main/computer-use-demo/computer_use_demo/tools), an [agent loop](https://github.com/anthropics/claude-quickstarts/blob/main/computer-use-demo/computer_use_demo/loop.py) that calls the Claude API and runs the tools, and a web interface for the container, loop, and tools. To use `computer_toolset_20260801`, choose a [model that supports it](https://platform.claude.com/docs/en/agents-and-tools/tool-use/computer-use-tool#availability-feature-support), then select the toolset under **Tool Versions** in the web interface’s sidebar.
</Tip>

### Understand the agent loop

The core of computer use is the “agent loop”: a cycle where Claude requests tool actions, and your application runs them and returns results to Claude. The loop uses the client you created in the [Quick start](https://platform.claude.com/docs/en/agents-and-tools/tool-use/computer-use-tool#quick-start), a `tools` array that declares only the computer use toolset, and the tool-call processing helper under [Implement the computer use tool](https://platform.claude.com/docs/en/agents-and-tools/tool-use/computer-use-tool#implement-the-computer-use-tool). If you also declare other tools, such as the Quick start’s bash and text editor tools, dispatch their `tool_use` blocks in the same pass; the helper answers only computer use member calls, and the loop treats a turn with no answered calls as complete. Here’s a simplified example:

<CodeGroup exclude="shell">
  ```python Python
  def sampling_loop(model: str, messages: list[MessageParam], max_iterations: int = 10):
      """
      Run the computer-use agent loop until Claude stops requesting tools
      or the iteration limit is reached.
      """
      for _ in range(max_iterations):
          response = client.messages.create(
              model=model,
              max_tokens=4096,
              messages=messages,
              tools=TOOLS,
          )

          # Add Claude's response to the conversation history
          messages.append({"role": "assistant", "content": response.content})

          # Run the actions Claude requested, in order, and collect the results
          tool_results = process_tool_calls(response)
          if not tool_results:
              return messages  # No more tool use; task complete

          # Send every result back to Claude in a single user message
          messages.append({"role": "user", "content": tool_results})

      return messages
  ```

  ```typescript TypeScript
  async function samplingLoop(
    model: string,
    messages: Anthropic.MessageParam[],
    maxIterations = 10
  ): Promise<Anthropic.MessageParam[]> {
    // Run the computer-use agent loop until Claude stops requesting tools
    // or the iteration limit is reached.
    for (let iteration = 0; iteration < maxIterations; iteration++) {
      const response = await client.messages.create({
        model,
        max_tokens: 4096,
        messages,
        tools
      });

      // Add Claude's response to the conversation history
      messages.push({ role: "assistant", content: response.content });

      // Run any tools Claude requested and collect results
      const toolResults = processToolCalls(response);
      if (toolResults.length === 0) {
        return messages; // No more tool use; task complete
      }

      // Send tool results back to Claude for the next iteration
      messages.push({ role: "user", content: toolResults });
    }

    return messages;
  }
  ```

  ```csharp C#
  async Task<List<MessageParam>> SamplingLoop(
      Model model,
      List<MessageParam> messages,
      int maxIterations = 10
  )
  {
      // Run the computer-use agent loop until Claude stops requesting tools
      // or the iteration limit is reached.
      for (var iteration = 0; iteration < maxIterations; iteration++)
      {
          var response = await client.Messages.Create(
              new MessageCreateParams
              {
                  Model = model,
                  MaxTokens = 4096,
                  Messages = messages,
                  Tools = tools,
              }
          );

          // Add Claude's response to the conversation history
          messages.Add(
              new AssistantMessageParam
              {
                  Content = response
                      .Content.Select(block => new ContentBlockParam(block.Json))
                      .ToList(),
              }
          );

          // Run any tools Claude requested and collect results
          var toolResults = ProcessToolCalls(response);
          if (toolResults.Count == 0)
          {
              return messages; // No more tool use; task complete
          }

          // Send tool results back to Claude for the next iteration
          messages.Add(new UserMessageParam { Content = toolResults });
      }

      return messages;
  }
  ```

  ```go Go
  // samplingLoop runs the computer-use agent loop until Claude stops
  // requesting tools or the iteration limit is reached.
  func samplingLoop(ctx context.Context, model anthropic.Model, messages []anthropic.MessageParam, maxIterations int) ([]anthropic.MessageParam, error) {
  	for range maxIterations {
  		response, err := client.Messages.New(ctx, anthropic.MessageNewParams{
  			Model:     model,
  			MaxTokens: 4096,
  			Messages:  messages,
  			Tools:     tools,
  		})
  		if err != nil {
  			return nil, err
  		}

  		// Add Claude's response to the conversation history
  		messages = append(messages, response.ToParam())

  		// Run the actions Claude requested, in order, and collect the results
  		toolResults := processToolCalls(response)
  		if len(toolResults) == 0 {
  			return messages, nil // No more tool use; task complete
  		}

  		// Send every result back to Claude in a single user message
  		messages = append(messages, anthropic.NewUserMessage(toolResults...))
  	}
  	return messages, nil
  }
  ```

  ```java Java
  /**
   * Run the computer-use agent loop until Claude stops requesting tools
   * or the iteration limit is reached.
   */
  List<MessageParam> samplingLoop(Model model, List<MessageParam> messages, int maxIterations) {
      for (int iteration = 0; iteration < maxIterations; iteration++) {
          Message response = client.messages().create(MessageCreateParams.builder()
              .model(model)
              .maxTokens(4096)
              .messages(messages)
              .addTool(COMPUTER_TOOLSET)
              .build());

          // Add Claude's response to the conversation history
          messages.add(response.toParam());

          // Run any tools Claude requested and collect results
          List<ContentBlockParam> toolResults = processToolCalls(response);
          if (toolResults.isEmpty()) {
              return messages; // No more tool use; task complete
          }

          // Send tool results back to Claude for the next iteration
          messages.add(MessageParam.ofUserOfContentBlockParams(toolResults));
      }
      return messages;
  }
  ```

  ```php PHP
  /**
   * Run the computer-use agent loop until Claude stops requesting tools
   * or the iteration limit is reached.
   */
  function samplingLoop(Model|string $model, array $messages, int $maxIterations = 10): array
  {
      global $client, $tools;

      for ($iteration = 0; $iteration < $maxIterations; $iteration++) {
          $response = $client->messages->create(
              model: $model,
              maxTokens: 4096,
              messages: $messages,
              tools: $tools,
          );

          // Add Claude's response to the conversation history
          $messages[] = MessageParam::with(role: Role::ASSISTANT, content: $response->content);

          // Run any tools Claude requested and collect results
          $toolResults = processToolCalls($response);
          if ($toolResults === []) {
              return $messages; // No more tool use; task complete
          }

          // Send tool results back to Claude for the next iteration
          $messages[] = MessageParam::with(role: Role::USER, content: $toolResults);
      }

      return $messages;
  }
  ```

  ```ruby Ruby
  # Run the computer-use agent loop until Claude stops requesting tools
  # or the iteration limit is reached.
  def sampling_loop(model, messages, max_iterations: 10)
    max_iterations.times do
      response = CLIENT.messages.create(
        model: model,
        max_tokens: 4096,
        messages: messages,
        tools: TOOLS
      )

      # Add Claude's response to the conversation history
      messages << { role: "assistant", content: response.content }

      # Run the actions Claude requested, in order, and collect the results
      tool_results = process_tool_calls(response)
      return messages if tool_results.empty? # No more tool use; task complete

      # Send every result back to Claude in a single user message
      messages << { role: "user", content: tool_results }
    end

    messages
  end
  ```

  ```rust Rust
  /// Runs the computer-use agent loop until Claude stops requesting tools
  /// or the iteration limit is reached.
  async fn sampling_loop(
      client: &Client,
      model: Model,
      messages: Vec<MessageParam>,
      max_iterations: usize,
  ) -> anthropic::Result<Vec<MessageParam>> {
      let mut params = MessageCreateParams::builder()
          .model(model)
          .max_tokens(4096)
          .messages(messages)
          .add_tool(ComputerToolset20260801::new())
          .build();

      for _ in 0..max_iterations {
          let response = client.messages().create(&params).await?;

          // Run the actions Claude requested, in order, and collect the results
          let tool_results = process_tool_calls(&response);

          // Add Claude's response to the conversation history
          params = params.add_message(response);
          if tool_results.is_empty() {
              break; // No more tool use; task complete
          }

          // Send every result back to Claude in a single user message
          params = params.add_message(MessageParam::user(tool_results));
      }

      Ok(params.messages)
  }
  ```
</CodeGroup>

The loop continues until either Claude responds without requesting any tools (task completion) or the maximum iteration limit is reached. This safeguard prevents potential infinite loops that could result in unexpected API costs.

### Optimize model performance with prompting

1. Specify well-defined tasks and provide explicit instructions for each step.
2. Claude sometimes acts as if its actions succeeded without explicitly checking their results. To prevent this, you can prompt Claude with `After each step, take a screenshot and carefully evaluate if you have achieved the right outcome. State in one sentence what the screenshot shows and whether the step succeeded. If it didn't, try again. Only when you confirm a step was executed correctly should you move on to the next one.`
3. Some UI elements (such as dropdowns and scrollbars) might be tricky for Claude to manipulate using mouse movements. If you experience this, try prompting the model to use keyboard shortcuts.
4. For repeatable tasks or UI interactions, include example screenshots and tool calls of successful outcomes in your prompt.
5. If you need the model to log in, provide it with the username and password in your prompt inside XML tags such as `<robot_credentials>`. Using computer use within applications that require login increases the risk of bad outcomes as a result of prompt injection. Review [Mitigate jailbreaks and prompt injections](https://platform.claude.com/docs/en/test-and-evaluate/strengthen-guardrails/mitigate-jailbreaks) before providing the model with login credentials.
6. When constructing a user turn’s `content` array, place the instruction text *before* the screenshot image. Providing the target description before the image is processed improves click accuracy.
7. Claude uses the `zoom` action to inspect a region at full resolution when asked about small text or specific UI elements that aren’t legible at the screenshot’s default resolution, such as file names in a sidebar, tab titles, status-bar text, line numbers, or button labels. If Claude isn’t zooming when you expect, ask about a specific region or element rather than the screen as a whole.
8. If you want every [batch action](https://platform.claude.com/docs/en/agents-and-tools/tool-use/computer-use-tool#batch-actions) to end with a screenshot, say so in the system prompt, for example, `End each group of actions with a screenshot so you can verify the result before continuing.`

If you repeatedly encounter a clear set of issues, or know in advance the tasks Claude has to complete, give Claude explicit tips or instructions for them in the system prompt.

For agents that span multiple sessions, run end-to-end verification at the start of each session, not only after implementation. Browser-based checks catch regressions from prior sessions that code-level review alone misses. See [Effective harnesses for long-running agents](https://www.anthropic.com/engineering/effective-harnesses-for-long-running-agents) for details.

### System prompts

When you include the computer use tool in a request, the API generates a computer use-specific system prompt. It’s similar to the [tool use system prompt](https://platform.claude.com/docs/en/agents-and-tools/tool-use/define-tools#tool-use-system-prompt) but starts with:

> You have access to a set of functions you can use to answer the user’s question. This includes access to a sandboxed computing environment. You do NOT currently have the ability to inspect files or interact with external resources, except by invoking the below functions.

As with regular tool use, the user-provided `system` parameter is still respected and used in the construction of the combined system prompt.

### Available actions

Each action is a member tool of the computer use toolset: Claude names the member in a `tool_use` block that carries `"toolset_name": "computer"`, and the block’s `input` holds only that member’s parameters, with no `action` field. The toolset has 17 member tools:

| Member | Input | Description |
| ----- | ----- | ----- |
| `screenshot` | None (`{}`) | Capture the full display and return it as an image. |
| `zoom` | `region`: `[x0, y0, x1, y1]`, the top-left and bottom-right corners of the area to inspect | Capture only that region of the display at full resolution and return it as an image, scaled to fit within your usual screenshot dimensions with its aspect ratio preserved. This lets Claude read small text or dense UI that isn’t legible in a downscaled full screenshot. |
| `left_click` | `coordinate` (optional): `[x, y]`; `text` (optional): modifier keys to hold during the click: `shift`, `ctrl`, `alt`, `super` (the Command or Windows key), or a `+`-joined combination such as `ctrl+shift` | Click the left mouse button at `coordinate`, or at the current cursor position when `coordinate` is omitted. |
| `right_click`, `middle_click`, `double_click`, `triple_click` | Same as `left_click` | Other mouse buttons and multiple clicks. |
| `left_click_drag` | `start_coordinate`: `[x, y]`; `coordinate`: `[x, y]`; `text` (optional): modifier keys | Press at `start_coordinate`, drag to `coordinate`, and release. |
| `mouse_move` | `coordinate`: `[x, y]` | Move the cursor without clicking, for example, to hover. |
| `left_mouse_down`, `left_mouse_up` | None (`{}`) | Press or release the left mouse button at the current cursor position, for drags that `left_click_drag` can’t express. Move the cursor with `mouse_move` first. |
| `cursor_position` | None (`{}`) | Report the cursor’s current `[x, y]` position as text. |
| `scroll` | `scroll_direction`: `"up"`, `"down"`, `"left"`, or `"right"`; `scroll_amount`: number of scroll-wheel clicks; `coordinate` (optional): `[x, y]`; `text` (optional): modifier keys | Scroll at `coordinate`, or at the current cursor position. |
| `type` | `text`: the string to type | Type literal text at the current keyboard focus. |
| `key` | `text`: a key or a `+`-joined combination such as `"Return"`, `"ctrl+s"`, or `"alt+Tab"`; `repeat` (optional): 1 to 100, default 1 | Press a key or key combination, `repeat` times. |
| `hold_key` | `text`: a key or combination; `duration`: seconds, up to 300 | Hold a key down for the given duration. |
| `wait` | `duration`: seconds, up to 300 | Pause before the next action, for example, while an application loads. |

Keep the following in mind when implementing the members:

* **Coordinates are in screenshot pixels.** Every `coordinate`, `start_coordinate`, and `region` value, and the position that `cursor_position` reports, is in the pixel space of the full-display screenshots you return, with the origin at the top left. Zoom images don’t change this: after a `zoom`, Claude still expresses coordinates in the full screenshot’s space, never relative to the zoomed image. If you scale screenshots down before returning them, scale Claude’s coordinates back up before applying them to the real display (see [Size screenshots to fit image limits](https://platform.claude.com/docs/en/agents-and-tools/tool-use/computer-use-tool#handle-coordinate-scaling-for-higher-resolutions)).
* **All members are enabled by default, including `zoom`.** If your environment can’t produce zoom images, withhold the member with `configs` (see [Tool parameters](https://platform.claude.com/docs/en/agents-and-tools/tool-use/computer-use-tool#tool-parameters)) rather than leaving it enabled and returning errors. If Claude calls a member that you have withheld or don’t implement, return a `tool_result` with `is_error: true` for that block.
* **Dispatch on the pair (`toolset_name`, `name`).** `toolset_name` is what marks a block as a computer action: a custom tool in the same request can share a member’s name, and a later toolset version can add members (see [Client toolsets](https://platform.claude.com/docs/en/agents-and-tools/tool-use/tool-reference#client-toolsets)).

<Accordion title="Example actions">
  Each example is a complete `tool_use` block as it appears in Claude’s response.

  Shift+click at a position, for example, to extend a selection. Unlike `hold_key`, `text` holds the modifiers only for the duration of that click or scroll:

  ```json
  {
    "type": "tool_use",
    "id": "toolu_01Qg8m3XqC5aRy7tD2eS4jUg",
    "name": "left_click",
    "toolset_name": "computer",
    "input": { "coordinate": [500, 300], "text": "shift" }
  }
  ```

  Drag from one point to another:

  ```json
  {
    "type": "tool_use",
    "id": "toolu_01Ed6j9VnA3yPw5rB8cQ2gSe",
    "name": "left_click_drag",
    "toolset_name": "computer",
    "input": {
      "start_coordinate": [200, 300],
      "coordinate": [600, 300]
    }
  }
  ```

  Scroll down three clicks of the wheel:

  ```json
  {
    "type": "tool_use",
    "id": "toolu_01Yc5h8UmZ2xNv4qA7bP9fRd",
    "name": "scroll",
    "toolset_name": "computer",
    "input": {
      "coordinate": [500, 400],
      "scroll_direction": "down",
      "scroll_amount": 3
    }
  }
  ```

  Press Tab four times:

  ```json
  {
    "type": "tool_use",
    "id": "toolu_01Sb4g7TkY9wLu3pX6zM8eQc",
    "name": "key",
    "toolset_name": "computer",
    "input": { "text": "Tab", "repeat": 4 }
  }
  ```

  Zoom in to inspect a region at full resolution:

  ```json
  {
    "type": "tool_use",
    "id": "toolu_01Kf7k2WpB4zQx6sC9dR3hTf",
    "name": "zoom",
    "toolset_name": "computer",
    "input": { "region": [100, 200, 400, 350] }
  }
  ```

  Report the cursor position. Answer this call with a short text result that gives the position in screenshot pixels, for example, `X=512, Y=384`:

  ```json
  {
    "type": "tool_use",
    "id": "toolu_01Ekh3vqB6yTs2mNc4Rw8pLd",
    "name": "cursor_position",
    "toolset_name": "computer",
    "input": {}
  }
  ```
</Accordion>

### Tool parameters

The toolset entry in the `tools` array accepts four parameters; the rules they share with the browser use toolset are listed under [Client toolsets](https://platform.claude.com/docs/en/agents-and-tools/tool-use/tool-reference#client-toolsets).

| Parameter | Required | Description |
| ----- | ----- | ----- |
| `type` | Yes | `computer_toolset_20260801` |
| `configs` | No | Per-member settings keyed by member name; each member accepts `enabled` (default `true` for all 17, including `zoom`) and `defer_loading` (default `false`, for [tool search](https://platform.claude.com/docs/en/agents-and-tools/tool-use/tool-search-tool#deferred-tool-loading)), and members you omit keep their defaults. |
| `cache_control` | No | [Prompt caching](https://platform.claude.com/docs/en/build-with-claude/prompt-caching) breakpoint at the toolset definition; entry only. A breakpoint on any `tool_use` or `tool_result` block in a batch takes effect at the end of that batch; see [Tool use with prompt caching](https://platform.claude.com/docs/en/agents-and-tools/tool-use/tool-use-with-prompt-caching#cache-control-on-tool-definitions). |
| `allowed_callers` | No | `["direct"]` only. |

For example, this entry withholds `zoom` for an environment that doesn’t implement it and sets a cache breakpoint at the toolset definition:

```json
{
  "type": "computer_toolset_20260801",
  "configs": {
    "zoom": { "enabled": false }
  },
  "cache_control": { "type": "ephemeral" }
}
```

If your agent loop can run only one action for each round trip, set `disable_parallel_tool_use` to `true` in `tool_choice`; Claude then returns at most one member `tool_use` block for each turn (see [Disable parallel tool use](https://platform.claude.com/docs/en/agents-and-tools/tool-use/parallel-tool-use#disable-parallel-tool-use)).

The entry rejects these parameters from earlier tool versions, and a request that includes any of them returns an `invalid_request_error`:

* `name`: member names are fixed by the toolset version.
* `display_width_px`, `display_height_px`, and `display_number`: coordinates are always in the pixel space of the screenshots you return.
* `enable_zoom`: zoom is a member tool that you control through `configs`.

The entry also can’t be declared in the same request as a `computer_20251124` entry or another tool named `computer`. For `strict`, `input_examples`, `defer_loading` placement, `tool_choice`, streaming, and caller restrictions, see [Client toolsets](https://platform.claude.com/docs/en/agents-and-tools/tool-use/tool-reference#client-toolsets).

### Combining with thinking

To combine computer use with thinking, see [Thinking](https://platform.claude.com/docs/en/build-with-claude/thinking).

<Tip>
  For the `computer_20251124` tool, internal benchmarking on the models that use it suggests these `effort` settings:

  * **Claude Opus 4.7:** use `high` as the default; use `low` for high-throughput or cost-sensitive workloads.
  * **Claude Sonnet 4.6 and Claude Opus 4.6:** use `medium` as the default (best accuracy-to-cost ratio). Avoid `max`, which adds token cost without improving accuracy on UI tasks. On these models, `low` uses *fewer* output tokens than disabling thinking entirely (fewer mistakes mean fewer retries), making it a strong option for cost-sensitive loops.
</Tip>

### Augmenting computer use with other tools

To add other tools alongside computer use, include them in the same `tools` array. The [Quick start](https://platform.claude.com/docs/en/agents-and-tools/tool-use/computer-use-tool#quick-start) section shows this pattern with the [bash tool](https://platform.claude.com/docs/en/agents-and-tools/tool-use/bash-tool) and [text editor tool](https://platform.claude.com/docs/en/agents-and-tools/tool-use/text-editor-tool). You can add your own [custom tool definitions](https://platform.claude.com/docs/en/agents-and-tools/tool-use/define-tools) the same way.

For tasks that stay inside webpages, you can also [declare the browser use tool in the same request](https://platform.claude.com/docs/en/agents-and-tools/tool-use/browser-use-tool#combine-with-other-tools). The two toolsets work independently, each in its own coordinate frame. The `toolset_name` value distinguishes calls to members that share a name, such as `screenshot` or `key`.

### Build a custom computer use environment

The [reference implementation](https://github.com/anthropics/claude-quickstarts/tree/main/computer-use-demo) is meant to help you get started with computer use. It includes all of the components needed to have Claude use a computer. However, you can build your own environment for computer use to suit your needs. You need:

* A virtualized or containerized environment suitable for computer use with Claude
* An implementation of the computer use tool’s actions
* An agent loop that interacts with the Claude API and runs the `tool_use` results using your tool implementations
* An API or UI that allows user input to start the agent loop

### Implement the computer use tool

The computer use tool is implemented as a schema-less tool. When using this tool, you don’t need to provide an input schema as with other tools; the schema is built into Claude’s model and can’t be modified.

<Steps>
  <Step title="Set up your computing environment">
    Create a virtual display or connect to an existing display that Claude interacts with. This typically involves setting up Xvfb (X Virtual Framebuffer) or similar technology.
  </Step>

  <Step title="Implement action handlers">
    Create functions to handle each action type that Claude might request:

    <CodeGroup exclude="shell">
      ```python Python
      # Placeholder image data; a real executor captures the screen and returns the PNG bytes
      PLACEHOLDER_PNG = "iVBORw0KGgoAAAANSUhEUgAAAAEAAAABCAYAAAAfFcSJAAAADUlEQVR42mNkYPhfDwAChwGA60e6kgAAAABJRU5ErkJggg=="


      def capture_screenshot() -> list[ImageBlockParam]:
          # screenshot answers with an image block rather than text: return the result content list
          return [
              {
                  "type": "image",
                  "source": {
                      "type": "base64",
                      "media_type": "image/png",
                      "data": PLACEHOLDER_PNG,
                  },
              }
          ]


      def click(coordinate=None):
          if coordinate is None:
              return "clicked at current cursor"
          x, y = coordinate
          return f"clicked at ({x}, {y})"


      def type_text(text):
          return f"typed: {text}"


      def handle_computer_action(name, tool_input):
          match name:
              case "screenshot":
                  return capture_screenshot()
              case "left_click":
                  # coordinate is optional; without it, click where the cursor already is
                  return click(tool_input.get("coordinate"))
              case "type":
                  return type_text(tool_input["text"])
          # Handle other actions as needed
          raise ValueError(f"Unknown or unimplemented member: {name}")
      ```

      ```typescript TypeScript
      // Placeholder image data; a real executor captures the screen as PNG bytes
      const PLACEHOLDER_PNG =
        "iVBORw0KGgoAAAANSUhEUgAAAAEAAAABCAYAAAAfFcSJAAAADUlEQVR42mNkYPhfDwAChwGA60e6kgAAAABJRU5ErkJggg==";

      function captureScreenshot(): Anthropic.ImageBlockParam[] {
        // screenshot answers with an image block rather than text
        return [
          {
            type: "image",
            source: {
              type: "base64",
              media_type: "image/png",
              data: PLACEHOLDER_PNG
            }
          }
        ];
      }

      function clickAt(x: number, y: number): string {
        return `clicked at (${x}, ${y})`;
      }

      function clickAtCursor(): string {
        return "clicked at the current cursor position";
      }

      function typeText(text: string): string {
        return `typed: ${text}`;
      }

      function handleComputerAction(
        action: string,
        input: unknown
      ): string | Anthropic.ImageBlockParam[] {
        const params: object = typeof input === "object" && input !== null ? input : {};
        switch (action) {
          case "screenshot":
            return captureScreenshot();
          case "left_click":
            // coordinate is optional on the toolset; without one, click at the cursor
            if ("coordinate" in params && Array.isArray(params.coordinate)) {
              const [x, y] = params.coordinate;
              return clickAt(x, y);
            }
            return clickAtCursor();
          case "type":
            if ("text" in params) {
              return typeText(String(params.text));
            }
            break;
        }
        // Handle other actions as needed
        throw new Error(`Unknown or unimplemented member: ${action}`);
      }
      ```

      ```csharp C#
      // Placeholder image data; a real executor captures the screen and returns the PNG bytes
      const string PlaceholderPng = "iVBORw0KGgoAAAANSUhEUgAAAAEAAAABCAYAAAAfFcSJAAAADUlEQVR42mNkYPhfDwAChwGA60e6kgAAAABJRU5ErkJggg==";

      // screenshot answers with an image block rather than text: return the result content list
      List<Block> CaptureScreenshot() =>
          [
              new ImageBlockParam(
                  new Base64ImageSource { Data = PlaceholderPng, MediaType = MediaType.ImagePng }
              ),
          ];

      string ClickAt(int x, int y) => $"clicked at ({x}, {y})";

      string ClickAtCursor() => "clicked at the current cursor position";

      string TypeText(string text) => $"typed: {text}";

      ToolResultBlockParamContent HandleComputerAction(
          string action,
          IReadOnlyDictionary<string, JsonElement> input
      ) =>
          action switch
          {
              "screenshot" => CaptureScreenshot(),
              // coordinate is optional on click members; without it, click where the cursor is
              "left_click" when input.TryGetValue("coordinate", out var xy) => ClickAt(
                  xy[0].GetInt32(),
                  xy[1].GetInt32()
              ),
              "left_click" => ClickAtCursor(),
              "type" => TypeText(input["text"].GetString()!),
              // Handle other actions as needed
              _ => throw new NotSupportedException($"Unknown or unimplemented member: {action}"),
          };
      ```

      ```go Go
      // placeholderPNG stands in for a real capture: an executor returns the
      // screen as base64-encoded PNG data.
      const placeholderPNG = "iVBORw0KGgoAAAANSUhEUgAAAAEAAAABCAYAAAAfFcSJAAAADUlEQVR42mNkYPhfDwAChwGA60e6kgAAAABJRU5ErkJggg=="

      // captureScreenshot returns an image block rather than text.
      func captureScreenshot() []anthropic.ToolResultBlockParamContentUnion {
      	return []anthropic.ToolResultBlockParamContentUnion{{
      		OfImage: &anthropic.ImageBlockParam{
      			Source: anthropic.ImageBlockParamSourceUnion{
      				OfBase64: &anthropic.Base64ImageSourceParam{
      					MediaType: anthropic.Base64ImageSourceMediaTypeImagePNG,
      					Data:      placeholderPNG,
      				},
      			},
      		},
      	}}
      }

      // textContent wraps text as tool_result content.
      func textContent(text string) []anthropic.ToolResultBlockParamContentUnion {
      	return []anthropic.ToolResultBlockParamContentUnion{
      		{OfText: &anthropic.TextBlockParam{Text: text}},
      	}
      }

      func clickAt(x, y int) string {
      	return fmt.Sprintf("clicked at (%d, %d)", x, y)
      }

      func clickAtCursor() string {
      	return "clicked at the current cursor position"
      }

      func typeText(text string) string {
      	return fmt.Sprintf("typed: %s", text)
      }

      func handleComputerAction(action string, params map[string]any) ([]anthropic.ToolResultBlockParamContentUnion, error) {
      	switch action {
      	case "screenshot":
      		return captureScreenshot(), nil
      	case "left_click":
      		// coordinate is optional; without it, click where the cursor already is
      		coord, ok := params["coordinate"].([]any)
      		if !ok {
      			return textContent(clickAtCursor()), nil
      		}
      		if len(coord) == 2 {
      			x, xok := coord[0].(float64)
      			y, yok := coord[1].(float64)
      			if xok && yok {
      				return textContent(clickAt(int(x), int(y))), nil
      			}
      		}
      	case "type":
      		if text, ok := params["text"].(string); ok {
      			return textContent(typeText(text)), nil
      		}
      	// Handle other actions as needed
      	default:
      		return nil, fmt.Errorf("unknown or unimplemented member: %s", action)
      	}
      	// Reached when a member's input is missing a field or a field has the wrong type
      	return nil, fmt.Errorf("invalid input for %s", action)
      }
      ```

      ```java Java
      /** Placeholder pixels; a real executor captures the screen and base64-encodes the PNG. */
      static final String PLACEHOLDER_PNG = "iVBORw0KGgoAAAANSUhEUgAAAAEAAAABCAYAAAAfFcSJAAAADUlEQVR42mNkYPhfDwAChwGA60e6kgAAAABJRU5ErkJggg==";

      ToolResultBlockParam.Content captureScreenshot() {
          ImageBlockParam image = ImageBlockParam.builder()
              .source(Base64ImageSource.builder()
                  .mediaType(Base64ImageSource.MediaType.IMAGE_PNG)
                  .data(PLACEHOLDER_PNG)
                  .build())
              .build();
          return ToolResultBlockParam.Content.ofBlocks(
              List.of(ToolResultBlockParam.Content.Block.ofImage(image)));
      }

      String clickAt(long x, long y) {
          return "clicked at (" + x + ", " + y + ")";
      }

      String clickAtCursor() {
          return "clicked at current cursor";
      }

      String typeText(String text) {
          return "typed: " + text;
      }

      /** Runs one computer toolset member; {@code action} is the tool_use block's name. */
      ToolResultBlockParam.Content handleComputerAction(String action, Map<String, JsonValue> input) {
          if (action.equals("screenshot")) {
              return captureScreenshot(); // the one member here that answers with an image block
          }
          String output = switch (action) {
              case "left_click" -> {
                  JsonValue coordinate = input.get("coordinate"); // optional on the toolset
                  if (coordinate == null) {
                      yield clickAtCursor();
                  }
                  List<JsonValue> point = (List<JsonValue>) coordinate.asArray().get();
                  long x = ((Number) point.get(0).asNumber().get()).longValue();
                  long y = ((Number) point.get(1).asNumber().get()).longValue();
                  yield clickAt(x, y);
              }
              case "type" -> typeText(input.get("text").asStringOrThrow());
              // Handle other actions as needed
              default -> throw new UnsupportedOperationException("Unknown or unimplemented member: " + action);
          };
          return ToolResultBlockParam.Content.ofString(output);
      }
      ```

      ```php PHP
      // Stand-in for real PNG bytes; a real executor captures the screen
      const PLACEHOLDER_PNG = 'iVBORw0KGgoAAAANSUhEUgAAAAEAAAABCAYAAAAfFcSJAAAADUlEQVR42mNkYPhfDwAChwGA60e6kgAAAABJRU5ErkJggg==';

      function captureScreenshot(): array
      {
          // screenshot answers with an image block rather than text, so return the result content list
          $image = [
              'type' => 'image',
              'source' => ['type' => 'base64', 'media_type' => 'image/png', 'data' => PLACEHOLDER_PNG],
          ];

          return [$image];
      }

      function clickAt(?array $coordinate): string
      {
          // left_click may omit coordinate, in which case the click lands where the cursor already is
          if ($coordinate === null) {
              return 'clicked at current cursor';
          }
          [$x, $y] = $coordinate;

          return "clicked at ({$x}, {$y})";
      }

      function typeText(string $text): string
      {
          return "typed: {$text}";
      }

      function handleComputerAction(string $name, array $input): string|array
      {
          return match ($name) {
              'screenshot' => captureScreenshot(),
              'left_click' => clickAt($input['coordinate'] ?? null),
              'type' => typeText($input['text']),
              // Handle other actions as needed
              default => throw new \RuntimeException("Unknown or unimplemented member: {$name}"),
          };
      }
      ```

      ```ruby Ruby
      # Stand-in image data; a real executor captures the screen as a PNG.
      PLACEHOLDER_PNG = "iVBORw0KGgoAAAANSUhEUgAAAAEAAAABCAYAAAAfFcSJAAAADUlEQVR42mNkYPhfDwAChwGA60e6kgAAAABJRU5ErkJggg=="

      # screenshot answers with an image block rather than text
      def capture_screenshot
        [
          {
            type: "image",
            source: { type: "base64", media_type: "image/png", data: PLACEHOLDER_PNG }
          }
        ]
      end

      def click(coordinate = nil)
        return "clicked at current cursor" if coordinate.nil?

        x, y = coordinate
        "clicked at (#{x}, #{y})"
      end

      def type_text(text)
        "typed: #{text}"
      end

      def handle_computer_action(name, input)
        case name
        when "screenshot"
          capture_screenshot
        when "left_click"
          # coordinate is optional; without it, click where the cursor already is
          click(input[:coordinate])
        when "type"
          type_text(input[:text])
        # Handle other actions as needed
        else
          raise ArgumentError, "Unknown or unimplemented member: #{name}"
        end
      end
      ```

      ```rust Rust
      // Placeholder image data; a real executor captures the screen and returns the PNG bytes
      const PLACEHOLDER_PNG: &str = "iVBORw0KGgoAAAANSUhEUgAAAAEAAAABCAYAAAAfFcSJAAAADUlEQVR42mNkYPhfDwAChwGA60e6kgAAAABJRU5ErkJggg==";

      fn capture_screenshot() -> Vec<ImageBlockParam> {
          // screenshot answers with an image block rather than text: return the result content list
          let image = ImageBlockParam::from_base64(PLACEHOLDER_PNG, Base64ImageSourceMediaType::Png);
          vec![image]
      }

      fn click(input: ComputerLeftClickInput) -> String {
          // coordinate is optional; without it, click where the cursor already is
          match input.coordinate.as_deref() {
              Some([x, y]) => format!("clicked at ({x}, {y})"),
              _ => "clicked at current cursor".to_string(),
          }
      }

      fn type_text(input: ComputerTypeInput) -> String {
          format!("typed: {}", input.text)
      }

      fn handle_computer_action(call: &ToolUseBlock) -> anyhow::Result<ToolResultBlockParamContent> {
          match call.name.as_str() {
              "screenshot" => Ok(capture_screenshot().into()),
              "left_click" => Ok(click(call.parse_input()?).into()),
              "type" => Ok(type_text(call.parse_input()?).into()),
              // Handle other actions as needed
              name => anyhow::bail!("Unknown or unimplemented member: {name}"),
          }
      }
      ```
    </CodeGroup>
  </Step>

  <Step title="Process Claude’s tool calls">
    Extract and run tool calls from Claude’s responses:

    <CodeGroup exclude="shell">
      ```python Python
      NOT_EXECUTED = "Not executed: an earlier computer action in this turn failed."


      def process_tool_calls(response: Message) -> list[ToolResultBlockParam]:
          """
          Run the computer actions in Claude's response in order and answer each
          one. After the first failure the rest are skipped, because Claude planned
          them assuming the earlier actions succeeded.
          """
          tool_results: list[ToolResultBlockParam] = []
          failed = False
          for block in response.content:
              # Only the computer toolset is declared; route other tools here if you add them
              if block.type != "tool_use" or block.toolset_name != "computer":
                  continue
              result: ToolResultBlockParam = {
                  "type": "tool_result",
                  "tool_use_id": block.id,
                  "toolset_name": "computer",
              }
              if failed:
                  result["content"] = NOT_EXECUTED
                  result["is_error"] = True
              else:
                  try:
                      # A string, or a list of content blocks such as the screenshot image
                      result["content"] = handle_computer_action(block.name, block.input)
                  except Exception as err:
                      result["content"] = f"Error: {err}"
                      result["is_error"] = True
                      failed = True
              tool_results.append(result)
          return tool_results
      ```

      ```typescript TypeScript
      const HALT_TEXT = "Not executed: an earlier computer action in this turn failed.";

      function computerResult(
        toolUseId: string,
        content: string | Anthropic.ImageBlockParam[],
        isError?: boolean
      ): Anthropic.ToolResultBlockParam {
        return {
          type: "tool_result",
          tool_use_id: toolUseId,
          toolset_name: "computer",
          content,
          is_error: isError
        };
      }

      function processToolCalls(response: Anthropic.Message): Anthropic.ToolResultBlockParam[] {
        const toolResults: Anthropic.ToolResultBlockParam[] = [];
        let failed = false;
        for (const block of response.content) {
          if (block.type !== "tool_use") {
            continue;
          }
          if (block.toolset_name !== "computer") {
            // This example declares only the computer toolset; route other tools
            // here if you add them.
            continue;
          }
          if (failed) {
            // A batch stops at its first failure; answer later actions without running them
            toolResults.push(computerResult(block.id, HALT_TEXT, true));
            continue;
          }
          try {
            // A string, or the image block list that screenshot returns
            const result = handleComputerAction(block.name, block.input);
            toolResults.push(computerResult(block.id, result));
          } catch (error) {
            failed = true;
            const message = error instanceof Error ? error.message : String(error);
            toolResults.push(computerResult(block.id, `Error: ${message}`, true));
          }
        }
        return toolResults;
      }
      ```

      ```csharp C#
      const string HaltText = "Not executed: an earlier computer action in this turn failed.";

      List<ContentBlockParam> ProcessToolCalls(Message response)
      {
          List<ContentBlockParam> toolResults = [];
          var failed = false;
          foreach (var block in response.Content)
          {
              if (!block.TryPickToolUse(out var toolUse))
              {
                  continue;
              }

              if (toolUse.ToolsetName != "computer")
              {
                  // This example declares only the computer toolset; route other tools
                  // here if you add them.
                  continue;
              }

              if (failed)
              {
                  // A batch stops at its first failure; answer later actions without running them
                  toolResults.Add(
                      new ToolResultBlockParam(toolUse.ID)
                      {
                          Content = HaltText,
                          IsError = true,
                          ToolsetName = "computer",
                      }
                  );
                  continue;
              }

              try
              {
                  // A string, or the image block list that screenshot returns
                  var result = HandleComputerAction(toolUse.Name, toolUse.Input);
                  toolResults.Add(
                      new ToolResultBlockParam(toolUse.ID) { Content = result, ToolsetName = "computer" }
                  );
              }
              catch (Exception e)
              {
                  failed = true;
                  toolResults.Add(
                      new ToolResultBlockParam(toolUse.ID)
                      {
                          Content = $"Error: {e.Message}",
                          IsError = true,
                          ToolsetName = "computer",
                      }
                  );
              }
          }
          return toolResults;
      }
      ```

      ```go Go
      const notExecuted = "Not executed: an earlier computer action in this turn failed."

      // computerToolResult builds the result for one computer action. Unlike an
      // ordinary tool result, it must echo the toolset name.
      func computerToolResult(toolUseID string, content []anthropic.ToolResultBlockParamContentUnion, isError bool) anthropic.ContentBlockParamUnion {
      	result := anthropic.ToolResultBlockParam{
      		ToolUseID:   toolUseID,
      		ToolsetName: anthropic.String("computer"),
      		Content:     content,
      	}
      	if isError {
      		result.IsError = anthropic.Bool(true)
      	}
      	return anthropic.ContentBlockParamUnion{OfToolResult: &result}
      }

      // processToolCalls runs the computer actions in Claude's response in order and
      // builds one tool_result for each tool_use block. After the first failure it skips
      // the rest: Claude planned them assuming the earlier actions succeeded.
      func processToolCalls(response *anthropic.Message) []anthropic.ContentBlockParamUnion {
      	var toolResults []anthropic.ContentBlockParamUnion
      	failed := false
      	for _, block := range response.Content {
      		switch variant := block.AsAny().(type) {
      		case anthropic.ToolUseBlock:
      			// This example declares only the computer toolset; route other tools here if you add them.
      			if variant.ToolsetName != "computer" {
      				continue
      			}
      			if failed {
      				toolResults = append(toolResults, computerToolResult(variant.ID, textContent(notExecuted), true))
      				continue
      			}
      			var input map[string]any
      			var content []anthropic.ToolResultBlockParamContentUnion
      			err := json.Unmarshal(variant.Input, &input)
      			if err == nil {
      				// Text, or the image block that screenshot returns
      				content, err = handleComputerAction(variant.Name, input)
      			}
      			if err != nil {
      				failed = true
      				content = textContent("Error: " + err.Error())
      			}
      			toolResults = append(toolResults, computerToolResult(variant.ID, content, err != nil))
      		}
      	}
      	return toolResults
      }
      ```

      ```java Java
      /** The exact text the toolset contract prescribes for member calls skipped after a failure. */
      static final String HALT_TEXT = "Not executed: an earlier computer action in this turn failed.";

      /** Every result answering a computer toolset member echoes toolset_name. */
      ToolResultBlockParam.Builder computerResult(ToolUseBlock toolUse) {
          return ToolResultBlockParam.builder()
              .toolUseId(toolUse.id())
              .toolsetName("computer");
      }

      /**
       * Run the computer actions in Claude's response in order and build one
       * tool_result for each tool_use block. After the first failure, skip the rest:
       * Claude planned them assuming the earlier actions succeeded.
       */
      List<ContentBlockParam> processToolCalls(Message response) {
          List<ContentBlockParam> toolResults = new ArrayList<>();
          boolean failed = false;
          for (ContentBlock block : response.content()) {
              // This example declares only the computer toolset; route other tools here if you add them.
              if (!block.isToolUse() || !block.asToolUse().toolsetName().equals(Optional.of("computer"))) {
                  continue;
              }
              ToolUseBlock toolUse = block.asToolUse();
              ToolResultBlockParam result;
              if (failed) {
                  result = computerResult(toolUse)
                      .content(HALT_TEXT)
                      .isError(true)
                      .build();
              } else {
                  try {
                      Map<String, JsonValue> input =
                          (Map<String, JsonValue>) toolUse._input().asObject().get();
                      // A string, or the image block that screenshot returns
                      ToolResultBlockParam.Content output = handleComputerAction(toolUse.name(), input);
                      result = computerResult(toolUse)
                          .content(output)
                          .build();
                  } catch (RuntimeException e) {
                      failed = true;
                      result = computerResult(toolUse)
                          .content("Error: " + e.getMessage())
                          .isError(true)
                          .build();
                  }
              }
              toolResults.add(ContentBlockParam.ofToolResult(result));
          }
          return toolResults;
      }
      ```

      ```php PHP
      const HALT_TEXT = 'Not executed: an earlier computer action in this turn failed.';

      function processToolCalls(Message $response): array
      {
          $toolResults = [];
          $failed = false;
          foreach ($response->content as $block) {
              // This example declares only the computer toolset; route other tools here if you add them.
              if (!($block instanceof \Anthropic\Messages\ToolUseBlock) || $block->toolsetName !== 'computer') {
                  continue;
              }
              $result = ['type' => 'tool_result', 'tool_use_id' => $block->id, 'toolset_name' => 'computer'];
              if ($failed) {
                  // A batch stops at its first failure; the remaining actions are answered without running
                  $toolResults[] = [...$result, 'content' => HALT_TEXT, 'is_error' => true];
                  continue;
              }
              try {
                  // A string, or the image block list that screenshot returns
                  $toolResults[] = [...$result, 'content' => handleComputerAction($block->name, $block->input)];
              } catch (\Throwable $e) {
                  $failed = true;
                  $toolResults[] = [...$result, 'content' => 'Error: ' . $e->getMessage(), 'is_error' => true];
              }
          }

          return $toolResults;
      }
      ```

      ```ruby Ruby
      NOT_EXECUTED = "Not executed: an earlier computer action in this turn failed."

      # Run the computer actions in Claude's response in order and build one
      # tool_result for each tool_use block. After the first failure, skip the rest:
      # Claude planned them assuming the earlier actions succeeded.
      def process_tool_calls(response)
        tool_results = []
        failed = false
        response.content.each do |block|
          # This example declares only the computer toolset; route other tools here
          # if you add them.
          next unless block.is_a?(Anthropic::Models::ToolUseBlock) && block.toolset_name == "computer"

          result = { type: "tool_result", tool_use_id: block.id, toolset_name: "computer" }
          if failed
            result.update(content: NOT_EXECUTED, is_error: true)
          else
            begin
              # A String, or the image content blocks that screenshot returns
              result[:content] = handle_computer_action(block.name, block.input)
            rescue => e
              result.update(content: "Error: #{e.message}", is_error: true)
              failed = true
            end
          end
          tool_results << result
        end
        tool_results
      end
      ```

      ```rust Rust
      const NOT_EXECUTED: &str = "Not executed: an earlier computer action in this turn failed.";

      /// Runs the computer actions in Claude's response in order and answers each
      /// one. After the first failure, the rest are skipped, because Claude planned
      /// them assuming the earlier actions succeeded.
      fn process_tool_calls(response: &Message) -> Vec<ToolResultBlockParam> {
          let mut tool_results = Vec::new();
          let mut failed = false;
          for call in response.tool_uses() {
              // Only the computer toolset is declared; route other tools here if you add them
              if call.toolset_name.as_deref() != Some("computer") {
                  continue;
              }
              // result() and error_result() echo the call's toolset_name
              let result = if failed {
                  call.error_result(NOT_EXECUTED)
              } else {
                  match handle_computer_action(call) {
                      // A string, or a list of content blocks such as the screenshot image
                      Ok(content) => call.result(content),
                      Err(error) => {
                          failed = true;
                          call.error_result(format!("Error: {error}"))
                      }
                  }
              };
              tool_results.push(result);
          }
          tool_results
      }
      ```
    </CodeGroup>
  </Step>

  <Step title="Implement the agent loop">
    Wrap the two previous steps in a loop that sends the results back and repeats until Claude returns no member tool calls; [Understand the agent loop](https://platform.claude.com/docs/en/agents-and-tools/tool-use/computer-use-tool#understanding-the-agentic-loop) shows this loop.
  </Step>
</Steps>

### Handle errors

Report a failed action to Claude as a `tool_result` with `is_error: true` and a short description, and include `"toolset_name": "computer"` as on any other member result. If the failed action was part of a [batch action](https://platform.claude.com/docs/en/agents-and-tools/tool-use/computer-use-tool#batch-actions), answer the remaining blocks in the batch with the halt text shown there instead of running them.

For example, when screenshot capture fails:

```json
{
  "role": "user",
  "content": [
    {
      "type": "tool_result",
      "tool_use_id": "toolu_01A09q90qw90lq917835lq9",
      "toolset_name": "computer",
      "content": "Error: Failed to capture screenshot. Display may be locked or unavailable.",
      "is_error": true
    }
  ]
}
```

Use the same shape for coordinates outside the display bounds and for actions that fail to run, with a message that says what went wrong.

### Size screenshots to fit image limits

Screenshots and zoom images that you return to the computer use toolset must already fit within your model’s [image size limits](https://platform.claude.com/docs/en/build-with-claude/vision#evaluate-image-size). The toolset takes no display dimensions, and the API doesn’t downscale images for you: it rejects an oversized `tool_result` image with a validation error. Claude returns coordinates in the pixel space of the full-display screenshots it receives. Keep the scale factor you used so that you can map those coordinates back to your screen.

<Note>
  Limits vary by model. Claude Opus 4.7 and later models, including every model that supports `computer_toolset_20260801`, accept up to 2,576 pixels on the long edge and 4,784 visual tokens total (`⌈width / 28⌉ × ⌈height / 28⌉`, approximately 3.75 megapixels). Earlier models accept up to 1,568 pixels on the long edge and approximately 1.15 megapixels total. See [Resolution and token cost](https://platform.claude.com/docs/en/build-with-claude/vision#evaluate-image-size) for each model’s tier. The following example uses the earlier-model 1,568 px / 1.15 MP limits. For a high-resolution-tier model, size to the visual-token limit rather than a pixel total, for example with the resize helper in [Resize your image before uploading](https://platform.claude.com/docs/en/build-with-claude/vision-coordinates#resize-your-image-before-uploading).
</Note>

If your screen is larger than the limit, resize each screenshot before returning it and scale Claude’s returned coordinates back to the original screen space. Because the toolset takes no display dimensions, the resize and the coordinate scaling in your application code are all you need:

<CodeGroup exclude="shell">
  ```python Python
  import math

  screen_width, screen_height = 1512, 982


  def get_scale_factor(width, height):
      """Calculate scale factor to meet API constraints."""
      long_edge = max(width, height)
      total_pixels = width * height

      long_edge_scale = 1568 / long_edge
      total_pixels_scale = math.sqrt(1_150_000 / total_pixels)

      return min(1.0, long_edge_scale, total_pixels_scale)


  # When capturing screenshot
  scale = get_scale_factor(screen_width, screen_height)
  scaled_width = int(screen_width * scale)
  scaled_height = int(screen_height * scale)

  # Resize image to scaled dimensions before sending to Claude
  screenshot = capture_and_resize(scaled_width, scaled_height)


  # When handling Claude's coordinates, scale them back up
  def execute_click(x, y):
      screen_x = x / scale
      screen_y = y / scale
      perform_click(screen_x, screen_y)
  ```

  ```typescript TypeScript
  const screenWidth = 1512;
  const screenHeight = 982;
  const MAX_LONG_EDGE = 1568;
  const MAX_PIXELS = 1_150_000;

  function getScaleFactor(width: number, height: number): number {
    const longEdge = Math.max(width, height);
    const totalPixels = width * height;

    const longEdgeScale = MAX_LONG_EDGE / longEdge;
    const totalPixelsScale = Math.sqrt(MAX_PIXELS / totalPixels);

    return Math.min(1.0, longEdgeScale, totalPixelsScale);
  }

  // When capturing screenshot
  const scale = getScaleFactor(screenWidth, screenHeight);
  const scaledWidth = Math.floor(screenWidth * scale);
  const scaledHeight = Math.floor(screenHeight * scale);

  // Resize image to scaled dimensions before sending to Claude
  const screenshot = captureAndResize(scaledWidth, scaledHeight);

  // When handling Claude's coordinates, scale them back up
  function executeClick(x: number, y: number): void {
    const screenX = x / scale;
    const screenY = y / scale;
    performClick(screenX, screenY);
  }
  ```

  ```csharp C#
  int screenWidth = 1512, screenHeight = 982;

  double GetScaleFactor(int width, int height)
  {
      // Calculate scale factor to meet API constraints.
      int longEdge = Math.Max(width, height);
      int totalPixels = width * height;

      double longEdgeScale = 1568.0 / longEdge;
      double totalPixelsScale = Math.Sqrt(1_150_000.0 / totalPixels);

      return Math.Min(1.0, Math.Min(longEdgeScale, totalPixelsScale));
  }

  // When capturing screenshot
  double scale = GetScaleFactor(screenWidth, screenHeight);
  int scaledWidth = (int)(screenWidth * scale);
  int scaledHeight = (int)(screenHeight * scale);

  // Resize image to scaled dimensions before sending to Claude
  var screenshot = CaptureAndResize(scaledWidth, scaledHeight);

  // When handling Claude's coordinates, scale them back up
  void ExecuteClick(int x, int y)
  {
      double screenX = x / scale;
      double screenY = y / scale;
      PerformClick(screenX, screenY);
  }
  ```

  ```go Go
  func getScaleFactor(width, height int) float64 {
  	longest := float64(max(width, height))
  	area := float64(width * height)
  	return min(1.0, 1568/longest, math.Sqrt(1_150_000/area))
  }

  // ...
  	screenWidth, screenHeight := 1512, 982

  	// When capturing screenshot
  	scale := getScaleFactor(screenWidth, screenHeight)
  	scaledWidth := int(float64(screenWidth) * scale)
  	scaledHeight := int(float64(screenHeight) * scale)

  	// Resize image to scaled dimensions before sending to Claude
  	screenshot := captureAndResize(scaledWidth, scaledHeight)

  	// When handling Claude's coordinates, scale them back up
  	executeClick := func(x, y int) {
  		performClick(float64(x)/scale, float64(y)/scale)
  	}
  ```

  ```java Java
  static double getScaleFactor(int width, int height) {
      return Math.min(
          1.0,
          Math.min(
              1568.0 / Math.max(width, height),
              Math.sqrt(1_150_000.0 / (width * height))
          )
      );
  }

  void main() {
      int screenWidth = 1512, screenHeight = 982;

      // When capturing screenshot
      double scale = getScaleFactor(screenWidth, screenHeight);
      int scaledWidth = (int)(screenWidth * scale);
      int scaledHeight = (int)(screenHeight * scale);

      // Resize image to scaled dimensions before sending to Claude
      var screenshot = captureAndResize(scaledWidth, scaledHeight);

      // When handling Claude's coordinates, scale them back up
      BiConsumer<Integer, Integer> executeClick =
          (x, y) -> performClick(x / scale, y / scale);
      // ...
  }
  ```

  ```php PHP
  function getScaleFactor(int $width, int $height): float
  {
      return min(
          1.0,
          1568 / max($width, $height),
          sqrt(1_150_000 / ($width * $height)),
      );
  }

  $screenWidth = 1512;
  $screenHeight = 982;

  // When capturing screenshot
  $scale = getScaleFactor($screenWidth, $screenHeight);
  $scaledWidth = (int)($screenWidth * $scale);
  $scaledHeight = (int)($screenHeight * $scale);

  // Resize image to scaled dimensions before sending to Claude
  $screenshot = captureAndResize($scaledWidth, $scaledHeight);

  // When handling Claude's coordinates, scale them back up
  $executeClick = fn(int $x, int $y) => performClick($x / $scale, $y / $scale);
  ```

  ```ruby Ruby
  def get_scale_factor(width, height)
    [1.0, 1568.0 / [width, height].max, Math.sqrt(1_150_000.0 / (width * height))].min
  end

  screen_width, screen_height = 1512, 982

  # When capturing screenshot
  scale = get_scale_factor(screen_width, screen_height)
  scaled_width = (screen_width * scale).to_i
  scaled_height = (screen_height * scale).to_i

  # Resize image to scaled dimensions before sending to Claude
  screenshot = capture_and_resize(scaled_width, scaled_height)

  # When handling Claude's coordinates, scale them back up
  execute_click = ->(x, y) { perform_click(x / scale, y / scale) }
  ```

  ```rust Rust
  /// Calculates the scale factor to meet API constraints.
  fn scale_factor(width: f64, height: f64) -> f64 {
      let long_edge_scale = 1568.0 / width.max(height);
      let total_pixels_scale = (1_150_000.0 / (width * height)).sqrt();

      long_edge_scale.min(total_pixels_scale).min(1.0)
  }

  #[tokio::main]
  async fn main() -> anthropic::Result<()> {
      let (screen_width, screen_height) = (1512.0, 982.0);

      // When capturing screenshot
      let scale = scale_factor(screen_width, screen_height);
      let scaled_width = (screen_width * scale) as u32;
      let scaled_height = (screen_height * scale) as u32;

      // Resize image to scaled dimensions before sending to Claude
      let screenshot = capture_and_resize(scaled_width, scaled_height);

      // When handling Claude's coordinates, scale them back up
      let execute_click = |x: f64, y: f64| perform_click(x / scale, y / scale);
      Ok(())
  }
  ```
</CodeGroup>

<Note>
  **macOS Retina displays** capture screenshots at a device pixel ratio of 2, so the image is twice the resolution of the logical screen coordinates. Either downscale the screenshot by 2x before sending, or halve the coordinates Claude returns before issuing the click.
</Note>

When you choose a display resolution and return screenshots:

* For general desktop tasks, use 1024x768 or 1280x720; for web applications, use 1280x800 or 1366x768.
* Avoid resolutions above 1920x1080 to prevent performance issues.
* Encode screenshots as base64 PNG or JPEG, and consider compressing large screenshots to improve performance.
* Include relevant metadata such as timestamp or display state.
* If you use higher resolutions, ensure coordinates are accurately scaled.

### Manage screenshot history

Each screenshot adds roughly 1,000–1,800 input tokens. In a long agent loop, shorten the history before it reaches the API’s [limits on image count and request size](https://platform.claude.com/docs/en/build-with-claude/vision#request-limits):

* **On [models with preserved thinking](https://platform.claude.com/docs/en/build-with-claude/preserved-thinking/prefix-checks#outcomes):** Use [on-demand compaction](https://platform.claude.com/docs/en/build-with-claude/compaction-on-demand), which is in beta. Avoid pruning (removing older screenshots), which [invalidates later thinking](https://platform.claude.com/docs/en/agents-and-tools/tool-use/computer-use-tool#pruning-with-preserved-thinking).
* **On other models:** [Prune older screenshots](https://platform.claude.com/docs/en/agents-and-tools/tool-use/computer-use-tool#pruning-without-preserved-thinking).

[Tool result clearing](https://platform.claude.com/docs/en/build-with-claude/context-editing#tool-result-clearing) saves tokens without invalidating thinking, but cleared screenshots still count toward those limits.

A request with more than 20 images also has a [stricter limit on each image’s width and height](https://platform.claude.com/docs/en/build-with-claude/vision#request-limits). Screenshots of 1920x1080 or smaller fit it. If yours exceed the limit, resize them before you first send them.

To keep [prompt caching](https://platform.claude.com/docs/en/build-with-claude/prompt-caching) effective, put one `cache_control` breakpoint after the system prompt and tool definitions. Put up to three more on the most recent turns, one on each turn’s last `tool_result` block, and advance them every turn. Several breakpoints in a [batch action](https://platform.claude.com/docs/en/agents-and-tools/tool-use/computer-use-tool#batch-actions) act as one, but each counts toward the limit of four.

#### Prune older screenshots

Remove several screenshots at a time, because removing one every turn invalidates the cache every turn. A reasonable default is to keep the last three screenshots and prune every 25 turns. If your screenshots exceed the stricter limit on width and height, prune often enough to stay at 20 or fewer images.

If you must prune on a model with preserved thinking, also [drop the thinking that pruning invalidates](https://platform.claude.com/docs/en/agents-and-tools/tool-use/computer-use-tool#pruning-with-preserved-thinking).

#### Drop thinking that pruning invalidates

On a model with preserved thinking, removing a screenshot [invalidates every later thinking block already in the history](https://platform.claude.com/docs/en/build-with-claude/preserved-thinking/prefix-checks#prefix-check). A request that includes those blocks can get a 400 error. If you can’t use compaction, [prune several screenshots at a time](https://platform.claude.com/docs/en/agents-and-tools/tool-use/computer-use-tool#pruning-without-preserved-thinking) and drop the invalid blocks. Claude continues without that reasoning, which [can cost more output tokens](https://platform.claude.com/docs/en/build-with-claude/preserved-thinking/fix-bound-to-a-different-conversation#drop-block-cost).

To have the API drop them, do the following on the first pruned request and every later one:

1. Send the `thinking-binding-controls-2026-08-01` beta header.
2. Set `thinking.type` to `"adaptive"`.
3. Set [`thinking.block_binding.prefix_mismatch_behavior`](https://platform.claude.com/docs/en/build-with-claude/preserved-thinking/prefix-checks#preserved-thinking-controls) to `"drop_block"`.

The `"drop_block"` setting doesn’t work with a `thinking.type` of `"disabled"` or `"between_tools"`. If you use one of those on a [model that accepts it](https://platform.claude.com/docs/en/build-with-claude/thinking/reference/configuration#thinking-types-by-model), remove every `thinking` and `redacted_thinking` block after the earliest pruned screenshot instead.

### Diagnose click issues

If clicks miss their targets, the cause is usually one of the following:

| Symptom | Likely cause | Try |
| ----- | ----- | ----- |
| Clicks consistently offset in one direction | Claude’s coordinates, which are in the pixel space of the screenshots you return, are being applied to a display of a different size without scaling | Scale each coordinate by the ratio of your screen size to your screenshot size before clicking (see [Size screenshots to fit image limits](https://platform.claude.com/docs/en/agents-and-tools/tool-use/computer-use-tool#handle-coordinate-scaling-for-higher-resolutions)); on macOS Retina displays, account for the 2x device pixel ratio |
| Clicks land in the right area but miss the target | Target is very small, detail was lost downscaling a 4K+ source, or aspect ratio was distorted | Keep the `zoom` member enabled and implement it so Claude can inspect the region at full resolution; capture at lower DPI or crop to the relevant region; preserve aspect ratio when resizing |
| Claude clicks the wrong element entirely | Ambiguous instruction, or visually similar elements nearby | Use positional prompts (“the blue Submit button in the bottom-right”); break the interaction into smaller steps |
| Accuracy is consistently poor | Resolution too low | Try 1280x720 as a baseline |

<Tip>
  **Model choice affects click precision.** Among the models that use the `computer_20251124` tool, Claude Sonnet 4.6 is more mechanically precise at clicking than Claude Opus 4.6 and is more robust when screenshots require heavy downscaling. Claude Opus 4.7 narrows that gap: its click precision is roughly comparable to Sonnet 4.6, and its higher resolution limit means less downscaling is needed.
</Tip>

### Follow implementation best practices

<AccordionGroup>
  <Accordion title="Add action delays">
    Some applications need time to respond to actions:

    <CodeGroup exclude="shell">
      ```python Python
      def click_and_wait(x, y, wait_time=0.5):
          click_at(x, y)
          time.sleep(wait_time)  # Allow UI to update
      ```

      ```typescript TypeScript
      async function clickAndWait(x: number, y: number, waitMs = 500): Promise<void> {
        clickAt(x, y);
        await new Promise((resolve) => setTimeout(resolve, waitMs)); // Allow UI to update
      }
      ```

      ```csharp C#
      static void ClickAndWait(int x, int y, double waitSeconds = 0.5)
      {
          ClickAt(x, y);
          Thread.Sleep(TimeSpan.FromSeconds(waitSeconds));  // Allow UI to update
      }
      ```

      ```go Go
      func clickAndWaitFor(x, y int, wait time.Duration) {
      	clickAt(x, y)
      	time.Sleep(wait) // Allow UI to update
      }

      func clickAndWait(x, y int) {
      	clickAndWaitFor(x, y, 500*time.Millisecond)
      }
      ```

      ```java Java
      void clickAndWait(int x, int y) throws InterruptedException {
          clickAndWait(x, y, 500);
      }

      void clickAndWait(int x, int y, long waitTimeMillis) throws InterruptedException {
          clickAt(x, y);
          Thread.sleep(waitTimeMillis);  // Allow UI to update
      }
      ```

      ```php PHP
      function clickAndWait(int $x, int $y, float $waitSeconds = 0.5): void
      {
          clickAt($x, $y);
          usleep((int) ($waitSeconds * 1_000_000));  // Allow UI to update
      }
      ```

      ```ruby Ruby
      def click_and_wait(x, y, wait_time: 0.5)
        click_at(x, y)
        sleep(wait_time) # Allow UI to update
      end
      ```

      ```rust Rust
      async fn click_and_wait(x: i64, y: i64, wait: Duration) {
          click_at(x, y);
          tokio::time::sleep(wait).await; // Allow UI to update
      }
      ```
    </CodeGroup>
  </Accordion>

  <Accordion title="Validate actions before running them">
    Check that requested actions are safe and valid:

    <CodeGroup exclude="shell">
      ```python Python
      display_width, display_height = 1024, 768


      def validate_action(action_type, params):
          if action_type == "left_click" and "coordinate" in params:
              x, y = params["coordinate"]
              if not (0 <= x < display_width and 0 <= y < display_height):
                  return False, "Coordinates out of bounds"
          return True, None
      ```

      ```typescript TypeScript
      const displayWidth = 1024;
      const displayHeight = 768;

      interface ActionParams {
        coordinate?: [number, number];
      }

      function validateAction(actionType: string, params: ActionParams): [boolean, string | null] {
        if (actionType === "left_click" && params.coordinate) {
          const [x, y] = params.coordinate;
          if (!(x >= 0 && x < displayWidth && y >= 0 && y < displayHeight)) {
            return [false, "Coordinates out of bounds"];
          }
        }
        return [true, null];
      }
      ```

      ```csharp C#
      const int DisplayWidth = 1024;
      const int DisplayHeight = 768;
      // ...
      static (bool IsValid, string? Error) ValidateAction(string actionType, IReadOnlyDictionary<string, JsonElement> parameters)
      {
          if (actionType == "left_click" && parameters.TryGetValue("coordinate", out JsonElement coordinate))
          {
              int x = coordinate[0].GetInt32();
              int y = coordinate[1].GetInt32();
              if (x is < 0 or >= DisplayWidth || y is < 0 or >= DisplayHeight)
              {
                  return (false, "Coordinates out of bounds");
              }
          }
          return (true, null);
      }
      ```

      ```go Go
      const (
      	displayWidth  = 1024
      	displayHeight = 768
      )

      func validateAction(actionType string, params map[string]any) (bool, string) {
      	raw, hasCoordinate := params["coordinate"]
      	if actionType == "left_click" && hasCoordinate {
      		coord, ok := raw.([]any)
      		if !ok || len(coord) != 2 {
      			return false, "Invalid coordinate"
      		}
      		x, y := int(coord[0].(float64)), int(coord[1].(float64))
      		if !(0 <= x && x < displayWidth && 0 <= y && y < displayHeight) {
      			return false, "Coordinates out of bounds"
      		}
      	}
      	return true, ""
      }
      ```

      ```java Java
      static final int DISPLAY_WIDTH = 1024;
      static final int DISPLAY_HEIGHT = 768;

      record Validation(boolean valid, String error) {}

      Validation validateAction(String actionType, Map<String, JsonValue> params) {
          if (actionType.equals("left_click") && params.containsKey("coordinate")) {
              List<JsonValue> coord = (List<JsonValue>) params.get("coordinate").asArray().get();
              long x = ((Number) coord.get(0).asNumber().get()).longValue();
              long y = ((Number) coord.get(1).asNumber().get()).longValue();
              if (!(0 <= x && x < DISPLAY_WIDTH && 0 <= y && y < DISPLAY_HEIGHT)) {
                  return new Validation(false, "Coordinates out of bounds");
              }
          }
          return new Validation(true, null);
      }
      ```

      ```php PHP
      const DISPLAY_WIDTH = 1024;
      const DISPLAY_HEIGHT = 768;

      /** @return array{bool, ?string} */
      function validateAction(string $actionType, array $params): array
      {
          if ($actionType === 'left_click' && isset($params['coordinate'])) {
              [$x, $y] = $params['coordinate'];
              if (!(0 <= $x && $x < DISPLAY_WIDTH && 0 <= $y && $y < DISPLAY_HEIGHT)) {
                  return [false, 'Coordinates out of bounds'];
              }
          }
          return [true, null];
      }
      ```

      ```ruby Ruby
      DISPLAY_WIDTH = 1024
      DISPLAY_HEIGHT = 768

      def validate_action(action_type, params)
        if action_type == "left_click" && params.key?(:coordinate)
          x, y = params[:coordinate]
          unless (0...DISPLAY_WIDTH).cover?(x) && (0...DISPLAY_HEIGHT).cover?(y)
            return [false, "Coordinates out of bounds"]
          end
        end
        [true, nil]
      end
      ```

      ```rust Rust
      const DISPLAY_WIDTH: i64 = 1024;
      const DISPLAY_HEIGHT: i64 = 768;

      fn validate_action(call: &ToolUseBlock) -> anyhow::Result<()> {
          if call.name == "left_click"
              && let ComputerLeftClickInput { coordinate, .. } = call.parse_input()?
              && let Some([x, y]) = coordinate.as_deref()
          {
              let in_bounds = (0..DISPLAY_WIDTH).contains(x) && (0..DISPLAY_HEIGHT).contains(y);
              anyhow::ensure!(in_bounds, "Coordinates out of bounds");
          }
          Ok(())
      }
      ```
    </CodeGroup>
  </Accordion>

  <Accordion title="Log actions for debugging">
    Keep a log of all actions for troubleshooting:

    <CodeGroup exclude="shell">
      ```python Python
      import logging


      def log_action(action_type, params, result):
          logging.info(f"Action: {action_type}, Params: {params}, Result: {result}")
      ```

      ```typescript TypeScript
      function logAction(actionType: string, params: unknown, result: unknown): void {
        console.error(
          `Action: ${actionType}, Params: ${JSON.stringify(params)}, Result: ${JSON.stringify(
            result
          )}`
        );
      }
      ```

      ```csharp C#
      static void LogAction(string actionType, object? parameters, object? result)
      {
          Console.Error.WriteLine($"Action: {actionType}, Params: {parameters}, Result: {result}");
      }
      ```

      ```go Go
      func logAction(actionType string, params map[string]any, result any) {
      	log.Printf("Action: %s, Params: %v, Result: %v", actionType, params, result)
      }
      ```

      ```java Java
      import static java.lang.System.Logger.Level.INFO;

      static final System.Logger LOGGER = System.getLogger("computer-use");

      void logAction(String actionType, Object params, Object result) {
          LOGGER.log(INFO, "Action: {0}, Params: {1}, Result: {2}", actionType, params, result);
      }
      ```

      ```php PHP
      function logAction(string $actionType, array $params, mixed $result): void
      {
          error_log(sprintf(
              'Action: %s, Params: %s, Result: %s',
              $actionType,
              json_encode($params),
              json_encode($result),
          ));
      }
      ```

      ```ruby Ruby
      require "logger"

      LOGGER = Logger.new($stderr)

      def log_action(action_type, params, result)
        LOGGER.info("Action: #{action_type}, Params: #{params}, Result: #{result}")
      end
      ```

      ```rust Rust
      fn log_action(action_type: &str, params: &serde_json::Value, result: &str) {
          eprintln!("Action: {action_type}, Params: {params}, Result: {result}");
      }
      ```
    </CodeGroup>
  </Accordion>
</AccordionGroup>

***

## Migrate from `computer_20251124`

A `computer_20251124` or `computer_20250124` integration works without changes on the models listed for its version under [Earlier tool versions](https://platform.claude.com/docs/en/agents-and-tools/tool-use/computer-use-tool#earlier-tool-versions). Upgrade it before you move to a model, such as Claude Opus 5.6, that accepts the `computer_toolset_20260801` toolset but not your version.

To upgrade from either version, make the following changes together:

1. **Remove the beta header.** Drop `anthropic-beta: computer-use-2025-11-24` or `anthropic-beta: computer-use-2025-01-24` from your requests. With the SDK, remove `betas` (csharp, go: `Betas`; java: `.addBeta()`; rust: `.add_beta()`) and call the Messages API through the standard client rather than the beta namespace.
2. **Change the `tools` entry.** Set `type` to `computer_toolset_20260801` and delete `name`, `display_width_px`, `display_height_px`, `display_number`, and `enable_zoom`. The toolset rejects each of these fields.
3. **Choose whether to keep zoom enabled.** Zoom is enabled by default on the toolset, whereas `enable_zoom` defaults to `false`. If your environment doesn’t implement zoom, add `"configs": {"zoom": {"enabled": false}}` to keep the previous behavior; otherwise implement it (see [Available actions](https://platform.claude.com/docs/en/agents-and-tools/tool-use/computer-use-tool#available-actions)).
4. **Handle every block in a turn.** Update your agent loop to iterate over every `tool_use` block in a response rather than reading only the first, and to dispatch on the block’s `name` together with `toolset_name` instead of on `input.action`. Member inputs no longer contain an `action` field; the remaining fields are unchanged.
5. **Run blocks in order and use the halt text.** Run the blocks sequentially, stop at the first failure, and answer the remaining blocks with `Not executed: an earlier computer action in this turn failed.` as described in [Batch actions](https://platform.claude.com/docs/en/agents-and-tools/tool-use/computer-use-tool#batch-actions). If your loop can’t run batches yet, [Tool parameters](https://platform.claude.com/docs/en/agents-and-tools/tool-use/computer-use-tool#tool-parameters) explains how to limit Claude to one action for each turn.
6. **Echo `toolset_name` on results.** Add `"toolset_name": "computer"` to every `tool_result` that answers a member call. Results may contain only `text` and `image` content.
7. **Support `repeat` on `key`.** The `key` member accepts an optional `repeat` count from 1 to 100. A handler that ignores unrecognized fields would press the key once, so make your `key` handler honor `repeat`.
8. **Resize screenshots yourself.** The toolset rejects a screenshot or zoom image that exceeds the model’s image limits instead of downscaling it. Resize before returning the image and keep scaling coordinates as described in [Size screenshots to fit image limits](https://platform.claude.com/docs/en/agents-and-tools/tool-use/computer-use-tool#handle-coordinate-scaling-for-higher-resolutions).
9. **Remove unsupported options.** Move any `defer_loading` from the entry into `configs`, with the same value on every enabled member. The other options not supported on toolset entries are listed under [Client toolsets](https://platform.claude.com/docs/en/agents-and-tools/tool-use/tool-reference#client-toolsets).
10. **Replace the fine-grained tool streaming header.** A request that sends the `fine-grained-tool-streaming-2025-05-14` beta header with the toolset returns a 400 error. Replace the header with `eager_input_streaming: true` on each user-defined tool that needs fine-grained streaming. Without the field, fine-grained streaming turns off with no error. See [Fine-grained tool streaming](https://platform.claude.com/docs/en/agents-and-tools/tool-use/fine-grained-tool-streaming).

This is the `tools` entry before the change, sent with the `anthropic-beta: computer-use-2025-11-24` header:

```json
{
  "type": "computer_20251124",
  "name": "computer",
  "display_width_px": 1024,
  "display_height_px": 768,
  "display_number": 1
}
```

This is the `tools` entry after the change, sent with no beta header. The `configs` object keeps zoom off to match the earlier entry, which doesn’t set `enable_zoom`; omit `configs` entirely to accept the default and let Claude zoom:

```json
{
  "type": "computer_toolset_20260801",
  "configs": {
    "zoom": { "enabled": false }
  }
}
```

The following pair shows a `tool_use` block before and after the change. The action name moves from `input.action` to `name`, and the block gains `toolset_name`:

```json
{
  "type": "tool_use",
  "id": "toolu_01A9r5kQm2LxWc7vT3nZ4bJs",
  "name": "computer",
  "input": { "action": "left_click", "coordinate": [500, 300] }
}
```

```json
{
  "type": "tool_use",
  "id": "toolu_01A9r5kQm2LxWc7vT3nZ4bJs",
  "name": "left_click",
  "toolset_name": "computer",
  "input": { "coordinate": [500, 300] }
}
```

## Earlier tool versions

Two earlier versions of the computer use tool are available in beta. Each requires its [beta header](https://platform.claude.com/docs/en/api/beta-headers) on every request, and their parameters are documented in the [beta Messages API reference](https://platform.claude.com/docs/en/api/beta/messages/create). With the SDK, pass the header through `betas` (csharp, go: `Betas`; java: `.addBeta()`; rust: `.add_beta()`) and use the beta namespace; only the computer use tool needs the header, not the bash or text editor tools in the same request.

| Tool version | Beta header | Use with | Parameters |
| ----- | ----- | ----- | ----- |
| `computer_20251124` | `computer-use-2025-11-24` | Claude Fable 5.1, Claude Mythos 5.1, Claude Fable 5, Claude Mythos 5, Claude Opus 5, Claude Sonnet 5, Claude Opus 4.8, Claude Opus 4.7, Claude Opus 4.6, Claude Sonnet 4.6, and Claude Opus 4.5 | [API reference](https://platform.claude.com/docs/en/api/beta/messages/create) |
| `computer_20250124` | `computer-use-2025-01-24` | Claude Sonnet 4.5, Claude Haiku 4.5, Claude Opus 4.1, Claude Sonnet 4, and Claude Opus 4 | [API reference](https://platform.claude.com/docs/en/api/beta/messages/create) |

Claude Opus 4.1, Claude Sonnet 4, and Claude Opus 4 are retired on [Anthropic-operated platforms](https://platform.claude.com/docs/en/about-claude/model-deprecations#overview).

Claude Opus 4.5 is deprecated on [Anthropic-operated platforms](https://platform.claude.com/docs/en/about-claude/model-deprecations#overview). Claude Sonnet 4.5 is retired on the same platforms. For retirement dates and recommended replacements, see [Deprecation history](https://platform.claude.com/docs/en/about-claude/model-deprecations#deprecation-history) on the Model deprecations page. [Partner-operated platforms](https://platform.claude.com/docs/en/about-claude/model-deprecations#overview) set their own retirement schedules.

On Amazon Bedrock, Claude Fable 5.2, Claude Mythos 5.2, Claude Opus 5.5, Claude Sonnet 5.5, and Claude Haiku 5.5 also accept the `computer_20251124` tool with the `computer-use-2025-11-24` beta header. With Amazon Bedrock’s InvokeModel API, send `computer-use-2025-11-24` in the `anthropic_beta` array of the request body instead of in a header. For that API, see [Claude on Amazon Bedrock (`bedrock-runtime`)](https://platform.claude.com/docs/en/build-with-claude/claude-on-amazon-bedrock-legacy).

***

## Limitations

1. **Latency:** Computer use latency for human-AI interactions might be too slow compared with regular human-directed computer actions. Focus on use cases where speed isn’t critical (for example, background information gathering, automated software testing) in trusted environments.
2. **Computer vision accuracy and reliability:** Claude might make mistakes or hallucinate when outputting specific coordinates while generating actions. Claude’s [summarized thinking](https://platform.claude.com/docs/en/build-with-claude/thinking/reference/blocks#summaries) output can help you understand the model’s reasoning and identify potential issues; set `display: "summarized"` on the thinking configuration, because the models that support the toolset omit thinking text by default.
3. **Tool selection accuracy and reliability:** Claude might make mistakes or hallucinate when selecting tools while generating actions or take unexpected actions to solve problems. Additionally, reliability might be lower when interacting with niche applications or multiple applications at once. Prompt the model carefully when requesting complex tasks.
4. **Scrolling reliability:** The scroll action supports direction control (up, down, left, right) and a specified amount. In applications where scrolling doesn’t take effect, keyboard alternatives such as Page Down can help.
5. **Spreadsheet interaction:** Use the fine-grained mouse control actions (`left_mouse_down`, `left_mouse_up`) and modifier-key combinations to select individual cells. Complex spreadsheet operations might still require multiple attempts.
6. **Account creation and content generation on social and communications platforms:** Although Claude visits websites, its ability to create accounts, generate and share content, or otherwise engage in human impersonation across social media websites and platforms is limited.
7. **Vulnerabilities:** Jailbreaks and prompt injection can affect computer use as they can any frontier AI system, including through instructions embedded in webpages or images; apply the precautions in [Security considerations](https://platform.claude.com/docs/en/agents-and-tools/tool-use/computer-use-tool#security-considerations).
8. **Inappropriate or illegal actions:** Under Anthropic’s Terms of Service, you must not employ computer use to violate any laws or the Acceptable Use Policy.

Always carefully review and verify Claude’s computer use actions and logs. Do not use Claude for tasks requiring perfect precision or sensitive user information without human oversight.

## Data retention

Computer use is a client-side tool. All screenshots, mouse actions, keyboard inputs, and any files involved in a session are captured and stored in your environment, not by Anthropic. Anthropic processes the screenshot images and action requests in real time as part of the API call. Retention for those API requests is governed by [API and data retention](https://platform.claude.com/docs/en/manage-claude/api-and-data-retention).

Because your application controls where and how computer use data is stored, computer use is ZDR eligible.

## Pricing

Computer use follows the standard [tool use pricing in the tool use overview](https://platform.claude.com/docs/en/agents-and-tools/tool-use/overview#pricing). When using the computer use tool:

**Toolset definition overhead:** Declaring `computer_toolset_20260801` with its default members adds about 4,500 input tokens to a request: about 4,590 on Claude Sonnet 5 and about 4,520 on the other supported models. These tokens cover the member tool definitions and the tool use system prompt. Disabling `zoom` with `configs` removes about 410 of those tokens. The response `usage` reports the exact count for a request, and you can estimate it in advance with the [token counting endpoint](https://platform.claude.com/docs/en/build-with-claude/token-counting).

**Earlier tool versions:** The following figures apply to the `computer_20251124` and `computer_20250124` tool versions, not to `computer_toolset_20260801`:

* System prompt overhead: 466–499 tokens added to the system prompt
* Tool definition: about 735 input tokens for each tool definition (measured with `computer_20250124`)

**Additional token consumption:**

* Screenshot and zoom images returned in tool results, billed as image input (see [Resolution and token cost](https://platform.claude.com/docs/en/build-with-claude/vision#evaluate-image-size))
* Tool execution results returned to Claude

<Note>
  If you’re also using bash or text editor tools alongside computer use, those tools have their own token costs as documented in their respective pages.
</Note>

## Next steps

<CardGroup cols={2}>
  <Card title="Computer toolset in the SDKs" icon="code" href="https://platform.claude.com/docs/en/agents-and-tools/tool-use/browser-use-sdk#computer-toolset">
    Start from a partner’s driver, or write your own in Python or TypeScript. The SDK runs the loop and the approval callback you pass.
  </Card>

  <Card title="Troubleshooting tool use" icon="wrench" href="https://platform.claude.com/docs/en/agents-and-tools/tool-use/troubleshooting-tool-use">
    Fix the most common tool-use errors with symptom-to-fix diagnostic tables.
  </Card>

  <Card title="Reference implementation" icon="github-logo" href="https://github.com/anthropics/claude-quickstarts/tree/main/computer-use-demo">
    Get started with the complete Docker-based implementation.
  </Card>

  <Card title="Tool use with Claude" icon="tool" href="https://platform.claude.com/docs/en/agents-and-tools/tool-use/overview">
    Connect Claude to external tools and APIs. See where tools run, when Claude calls them, and which tool fits your task.
  </Card>

  <Card title="Best practices in detail" icon="book" href="https://claude.com/blog/best-practices-for-computer-and-browser-use-with-claude">
    Benchmarked recommendations for resolution, thinking effort, and context management.
  </Card>

  <Card title="Browser use tool" icon="browser" href="https://platform.claude.com/docs/en/agents-and-tools/tool-use/browser-use-tool">
    Let Claude navigate, read, and interact with webpages in your own browser environment, for tasks that stay inside the browser.
  </Card>
</CardGroup>

## Availability

Computer use tool is available or in beta on select models and eligible for zero data retention and HIPAA readiness.

### API support

* **[Managed Agents](https://platform.claude.com/docs/en/managed-agents/overview)**: Not available.

#### Claude API, [Claude Models on Google Cloud (Anthropic managed)](https://platform.claude.com/docs/en/build-with-claude/claude-models-on-google-cloud/anthropic-managed), [Claude Models on Google Cloud (Google managed)](https://platform.claude.com/docs/en/build-with-claude/claude-models-on-google-cloud/google-managed), [Microsoft Foundry (hosted on Anthropic)](https://platform.claude.com/docs/en/build-with-claude/claude-in-microsoft-foundry)

| API | Status | Models |
| ----- | ----- | ----- |
| [Messages API](https://platform.claude.com/docs/en/build-with-claude/working-with-messages) | Available | [Claude Fable 5.2](https://platform.claude.com/docs/en/models/fable-5-2/overview), [Claude Mythos 5.2](https://platform.claude.com/docs/en/models/mythos-5-2/overview), [Claude Fable 5.1](https://platform.claude.com/docs/en/models/fable-5-1/overview), [Claude Mythos 5.1](https://platform.claude.com/docs/en/models/mythos-5-1/overview), [Claude Fable 5](https://platform.claude.com/docs/en/models/fable-5/overview), [Claude Mythos 5](https://platform.claude.com/docs/en/models/mythos-5/overview), [Claude Opus 5.6](https://platform.claude.com/docs/en/models/opus-5-6/overview), [Claude Opus 5.5](https://platform.claude.com/docs/en/models/opus-5-5/overview), [Claude Opus 5](https://platform.claude.com/docs/en/models/opus-5/overview), [Claude Opus 4.8](https://platform.claude.com/docs/en/models/opus-4-8/overview), [Claude Sonnet 5.6](https://platform.claude.com/docs/en/models/sonnet-5-6/overview), [Claude Sonnet 5.5](https://platform.claude.com/docs/en/models/sonnet-5-5/overview), [Claude Sonnet 5](https://platform.claude.com/docs/en/models/sonnet-5/overview), [Claude Haiku 5.5](https://platform.claude.com/docs/en/models/haiku-5-5/overview) |
| [Messages API](https://platform.claude.com/docs/en/build-with-claude/working-with-messages) | Beta | [Claude Opus 4.7](https://platform.claude.com/docs/en/models/opus-4-7/overview), [Claude Opus 4.6](https://platform.claude.com/docs/en/models/opus-4-6/overview), [Claude Opus 4.5](https://platform.claude.com/docs/en/models/opus-4-5/overview), [Claude Sonnet 4.6](https://platform.claude.com/docs/en/models/sonnet-4-6/overview), [Claude Haiku 4.5](https://platform.claude.com/docs/en/models/haiku-4-5/overview) |

#### [Amazon Bedrock](https://platform.claude.com/docs/en/build-with-claude/claude-in-amazon-bedrock)

| API | Status | Models |
| ----- | ----- | ----- |
| [Messages API](https://platform.claude.com/docs/en/build-with-claude/working-with-messages) | Available | Claude Fable 5.1, Claude Mythos 5.1, Claude Fable 5, Claude Mythos 5, Claude Opus 5.5, Claude Opus 5, Claude Opus 4.8, Claude Sonnet 5.5, Claude Sonnet 5, Claude Haiku 5.5 |
| [Messages API](https://platform.claude.com/docs/en/build-with-claude/working-with-messages) | Beta | Claude Opus 4.7, Claude Haiku 4.5 |

#### [Amazon Bedrock (bedrock-runtime)](https://platform.claude.com/docs/en/build-with-claude/claude-on-amazon-bedrock-legacy)

| API | Status | Models |
| ----- | ----- | ----- |
| [Messages API](https://platform.claude.com/docs/en/build-with-claude/working-with-messages) | Available | Claude Fable 5.2, Claude Mythos 5.2, Claude Fable 5.1, Claude Mythos 5.1, Claude Fable 5, Claude Opus 5.6, Claude Opus 5.5, Claude Opus 5, Claude Opus 4.8, Claude Sonnet 5.6, Claude Sonnet 5.5, Claude Sonnet 5, Claude Haiku 5.5 |
| [Messages API](https://platform.claude.com/docs/en/build-with-claude/working-with-messages) | Beta | Claude Opus 4.7, Claude Opus 4.6, Claude Opus 4.5, Claude Sonnet 4.6, Claude Haiku 4.5 |

#### [Claude Platform on AWS](https://platform.claude.com/docs/en/build-with-claude/claude-platform-on-aws)

| API | Status | Models |
| ----- | ----- | ----- |
| [Messages API](https://platform.claude.com/docs/en/build-with-claude/working-with-messages) | Available | Claude Fable 5.2, Claude Fable 5.1, Claude Fable 5, Claude Opus 5.6, Claude Opus 5.5, Claude Opus 5, Claude Opus 4.8, Claude Sonnet 5.6, Claude Sonnet 5.5, Claude Sonnet 5, Claude Haiku 5.5 |
| [Messages API](https://platform.claude.com/docs/en/build-with-claude/working-with-messages) | Beta | Claude Opus 4.7, Claude Opus 4.6, Claude Opus 4.5, Claude Sonnet 4.6, Claude Haiku 4.5 |

#### [Microsoft Foundry (hosted on Azure)](https://platform.claude.com/docs/en/build-with-claude/claude-in-microsoft-foundry)

| API | Status | Models |
| ----- | ----- | ----- |
| [Messages API](https://platform.claude.com/docs/en/build-with-claude/working-with-messages) | Available | Claude Opus 5.5, Claude Opus 5, Claude Opus 4.8, Claude Sonnet 5.6, Claude Sonnet 5.5, Claude Sonnet 5, Claude Haiku 5.5 |
| [Messages API](https://platform.claude.com/docs/en/build-with-claude/working-with-messages) | Beta | Claude Haiku 4.5 |

### Required beta headers

[Beta headers overview](https://platform.claude.com/docs/en/api/beta-headers)

Beta headers allow you to access experimental features and new model capabilities before they become part of the standard API.

| Header | Models |
| ----- | ----- |
| `computer-use-2025-11-24` | Claude Opus 4.7, Claude Opus 4.6, Claude Sonnet 4.6, Claude Opus 4.5 |
| `computer-use-2025-01-24` | Claude Haiku 4.5 |

### Data handling

[Data handling overview](https://platform.claude.com/docs/en/manage-claude/api-and-data-retention#feature-eligibility)

| Item | Zero data retention | HIPAA |
| ----- | ----- | ----- |
| Status | Eligible (restrictions apply to [Covered Models](https://platform.claude.com/docs/en/manage-claude/api-and-data-retention#model-specific-data-retention-requirements)) | Eligible |
| Details | Client-side tool where screenshots and files are captured and stored in your environment, not by Anthropic. [Learn more](https://platform.claude.com/docs/en/agents-and-tools/tool-use/computer-use-tool#data-retention) | — |

Applicable endpoints:

* `/v1/messages` with `computer` toolset or tool