---
title: Define tools
url: https://platform.claude.com/docs/en/agents-and-tools/tool-use/define-tools
description: Specify tool schemas, write effective descriptions, and control when Claude calls your tools.
featureMetadata:
  status: stable
  supportedModels:
    - claude-fable-5-2
    - claude-mythos-5-2
    - claude-fable-5-1
    - claude-mythos-5-1
    - claude-fable-5
    - claude-mythos-5
    - claude-mythos-preview
    - claude-opus-5-6
    - claude-opus-5-5
    - claude-opus-5
    - claude-sonnet-5-6
    - claude-sonnet-5-5
    - claude-sonnet-5
    - claude-haiku-5-5
    - claude-haiku-4-5-20251001
    - claude-opus-4-8
    - claude-opus-4-7
    - claude-opus-4-6
    - claude-sonnet-4-6
    - claude-opus-4-5-20251101
  supportedPlatforms:
    Claude API: stable
    Amazon Bedrock: stable
    Amazon Bedrock (bedrock-runtime): stable
    Claude Platform on AWS: stable
    Claude Models on Google Cloud (Anthropic managed): stable
    Claude Models on Google Cloud (Google managed): stable
    Microsoft Foundry: stable
---

**API support**: Usage differs by product.

* **Messages API**: Define them in the request’s `tools`, and send the results as `tool_result` blocks.
* **Managed Agents**: Declare them on the agent with `type` `"custom"`; calls arrive as `agent.custom_tool_use` events.

## Prerequisites

* Familiarity with the [tool use overview](https://platform.claude.com/docs/en/agents-and-tools/tool-use/overview)
* A Claude API key and a working SDK or cURL setup

<Tip>
  If using Claude with tool use and thinking, see [Thinking](https://platform.claude.com/docs/en/build-with-claude/thinking) for more information.
</Tip>

## Specifying client tools

Client tools are specified in the `tools` top-level parameter of the API request. Anthropic-schema client tools, such as the bash and text editor tools, are declared by a date-versioned `type`; see each tool’s page, linked from the [Tool reference](https://platform.claude.com/docs/en/agents-and-tools/tool-use/tool-reference), for the fields it accepts. The computer use and browser use tools are [client toolsets](https://platform.claude.com/docs/en/agents-and-tools/tool-use/tool-reference#client-toolsets): a single entry with no `name` that declares a fixed set of member tools. A user-defined tool definition includes:

| Parameter | Description |
| ----- | ----- |
| `name` | The name of the tool. Must match the regex `^[a-zA-Z0-9_-]{1,128}$`. |
| `description` | A detailed plain text description of what the tool does, when it should be used, and how it behaves. |
| `input_schema` | A [JSON Schema](https://json-schema.org/) object defining the expected parameters for the tool. |
| `input_examples` | (Optional) An array of example input objects that show Claude how to use the tool. See [Providing tool use examples](https://platform.claude.com/docs/en/agents-and-tools/tool-use/define-tools#providing-tool-use-examples). |

For the full set of optional properties available on any single tool definition, including `cache_control`, `strict`, `defer_loading`, and `allowed_callers`, see [Tool definition properties](https://platform.claude.com/docs/en/agents-and-tools/tool-use/tool-reference#tool-definition-properties). A client toolset entry accepts `cache_control` and `allowed_callers` on the entry and sets `defer_loading` for each member; see [Client toolsets](https://platform.claude.com/docs/en/agents-and-tools/tool-use/tool-reference#client-toolsets).

<Accordion title="Example simple tool definition">
  ```json JSON
  {
    "name": "get_weather",
    "description": "Get the current weather in a given location",
    "input_schema": {
      "type": "object",
      "properties": {
        "location": {
          "type": "string",
          "description": "The city and state, e.g. San Francisco, CA"
        },
        "unit": {
          "type": "string",
          "enum": ["celsius", "fahrenheit"],
          "description": "The unit of temperature, either 'celsius' or 'fahrenheit'"
        }
      },
      "required": ["location"]
    }
  }
  ```

  This tool, named `get_weather`, expects an input object with a required `location` string and an optional `unit` string that must be either `celsius` or `fahrenheit`.
</Accordion>

### Tool use system prompt

When you call the Claude API with the `tools` parameter, the API constructs a special system prompt from the tool definitions, tool configuration, and any user-specified system prompt. The constructed prompt is designed to instruct the model to use the specified tool(s) and provide the necessary context for the tool to operate properly:

```text wrap
In this environment you have access to a set of tools you can use to answer the user's question.
{{ FORMATTING INSTRUCTIONS }}
String and scalar parameters should be specified as is, while lists and objects should use JSON format. Note that spaces for string values are not stripped. The output is not expected to be valid XML and is parsed with regular expressions.
Here are the functions available in JSONSchema format:
{{ TOOL DEFINITIONS IN JSON SCHEMA }}
{{ USER SYSTEM PROMPT }}
{{ TOOL CONFIGURATION }}
```

### Best practices for tool definitions

To get the best performance out of Claude when using tools, follow these guidelines:

* **Provide extremely detailed descriptions.** This is by far the most important factor in tool performance. Your descriptions should explain every detail about the tool, including:

  * What the tool does
  * When it should be used (and when it shouldn’t)
  * What each parameter means and how it affects the tool’s behavior
  * Any important caveats or limitations, such as what information the tool does not return if the tool name is unclear. The more context you can give Claude about your tools, the better it will be at determining when and how to use them. Aim for at least 3–4 sentences for each tool description, more if the tool is complex.

* **Prioritize descriptions, but consider using `input_examples` for complex tools.** Clear descriptions are most important, but for tools with complex inputs, nested objects, or format-sensitive parameters, you can use the `input_examples` field to provide schema-validated examples. See [Providing tool use examples](https://platform.claude.com/docs/en/agents-and-tools/tool-use/define-tools#providing-tool-use-examples) for details.

* **Consolidate related operations into fewer tools.** Rather than creating a separate tool for every action (`create_pr`, `review_pr`, `merge_pr`), group them into a single tool with an `action` parameter. Fewer, more capable tools reduce selection ambiguity and make your tool surface easier for Claude to navigate.

* **Use meaningful namespacing in tool names.** When your tools span multiple services or resources, prefix names with the service (for example, `github_list_prs`, `slack_send_message`). This makes tool selection unambiguous as your library grows, and is especially important when using [tool search](https://platform.claude.com/docs/en/agents-and-tools/tool-use/tool-search-tool).

* **Design tool responses to return only high-signal information.** Return semantic, stable identifiers (for example, slugs or UUIDs) rather than opaque internal references, and include only the fields Claude needs to reason about its next step. Bloated responses waste context and make it harder for Claude to extract what matters.

* **Ask for an explanation, not reasoning.** If a parameter asks Claude why it is making the call, ask for a short explanation or the supporting evidence. A parameter that asks for the model’s thinking or step-by-step reasoning might lead to a `reasoning_extraction` refusal. See [Reasoning extraction](https://platform.claude.com/docs/en/build-with-claude/refusals-and-fallback/reference/categories#reasoning-extraction).

<AccordionGroup>
  <Accordion title="Example of a good tool description">
    ```json JSON
    {
      "name": "get_stock_price",
      "description": "Retrieves the current stock price for a given ticker symbol. The ticker symbol must be a valid symbol for a publicly traded company on a major US stock exchange like NYSE or NASDAQ. The tool will return the latest trade price in USD. It should be used when the user asks about the current or most recent price of a specific stock. It will not provide any other information about the stock or company.",
      "input_schema": {
        "type": "object",
        "properties": {
          "ticker": {
            "type": "string",
            "description": "The stock ticker symbol, e.g. AAPL for Apple Inc."
          }
        },
        "required": ["ticker"]
      }
    }
    ```
  </Accordion>

  <Accordion title="Example poor tool description">
    ```json JSON
    {
      "name": "get_stock_price",
      "description": "Gets the stock price for a ticker.",
      "input_schema": {
        "type": "object",
        "properties": {
          "ticker": {
            "type": "string"
          }
        },
        "required": ["ticker"]
      }
    }
    ```
  </Accordion>
</AccordionGroup>

The good description clearly explains what the tool does, when to use it, what data it returns, and what the `ticker` parameter means. The poor description is too brief and leaves Claude with many open questions about the tool’s behavior and usage.

<Tip>
  For deeper guidance on tool design (consolidation, naming, and response shaping), see [Writing tools for agents](https://www.anthropic.com/engineering/writing-tools-for-agents).
</Tip>

## Providing tool use examples

You can provide concrete examples of valid tool inputs to show Claude how to use your tools more effectively. This is particularly useful for complex tools with nested objects, optional parameters, or format-sensitive inputs.

### Basic usage

Add an optional `input_examples` field to your tool definition with an array of example input objects. Each example must be valid according to the tool’s `input_schema`:

<CodeGroup>
  ```bash cURL
  curl -sS https://api.anthropic.com/v1/messages \
    -H "content-type: application/json" \
    -H "x-api-key: $ANTHROPIC_API_KEY" \
    -H "anthropic-version: 2026-10-21" \
    -d '{
      "model": "claude-opus-5-6",
      "max_tokens": 1024,
      "tools": [
        {
          "name": "get_weather",
          "description": "Get the current weather in a given location",
          "input_schema": {
            "type": "object",
            "properties": {
              "location": {
                "type": "string",
                "description": "The city and state, e.g. San Francisco, CA"
              },
              "unit": {
                "type": "string",
                "enum": ["celsius", "fahrenheit"],
                "description": "The unit of temperature"
              }
            },
            "required": ["location"]
          },
          "input_examples": [
            {"location": "San Francisco, CA", "unit": "fahrenheit"},
            {"location": "Tokyo, Japan", "unit": "celsius"},
            {"location": "New York, NY"}
          ]
        }
      ],
      "messages": [
        {"role": "user", "content": "What is the weather like in San Francisco?"}
      ]
    }'
  ```

  ```bash CLI
  ant messages create <<'YAML'
  model: claude-opus-5-6
  max_tokens: 1024
  tools:
    - name: get_weather
      description: Get the current weather in a given location
      input_schema:
        type: object
        properties:
          location:
            type: string
            description: The city and state, e.g. San Francisco, CA
          unit:
            type: string
            enum: [celsius, fahrenheit]
            description: The unit of temperature
        required: [location]
      input_examples:
        - location: San Francisco, CA
          unit: fahrenheit
        - location: Tokyo, Japan
          unit: celsius
        - location: New York, NY  # 'unit' is optional
  messages:
    - role: user
      content: What's the weather like in San Francisco?
  YAML
  ```

  ```python Python
  client = anthropic.Anthropic()

  response = client.messages.create(
      model="claude-opus-5-6",
      max_tokens=1024,
      tools=[
          {
              "name": "get_weather",
              "description": "Get the current weather in a given location",
              "input_schema": {
                  "type": "object",
                  "properties": {
                      "location": {
                          "type": "string",
                          "description": "The city and state, e.g. San Francisco, CA",
                      },
                      "unit": {
                          "type": "string",
                          "enum": ["celsius", "fahrenheit"],
                          "description": "The unit of temperature",
                      },
                  },
                  "required": ["location"],
              },
              "input_examples": [
                  {"location": "San Francisco, CA", "unit": "fahrenheit"},
                  {"location": "Tokyo, Japan", "unit": "celsius"},
                  {
                      "location": "New York, NY"  # 'unit' is optional
                  },
              ],
          }
      ],
      messages=[{"role": "user", "content": "What's the weather like in San Francisco?"}],
  )

  print(response)
  ```

  ```typescript TypeScript
  const client = new Anthropic();

  const response = await client.messages.create({
    model: "claude-opus-5-6",
    max_tokens: 1024,
    tools: [
      {
        name: "get_weather",
        description: "Get the current weather in a given location",
        input_schema: {
          type: "object",
          properties: {
            location: {
              type: "string",
              description: "The city and state, e.g. San Francisco, CA"
            },
            unit: {
              type: "string",
              enum: ["celsius", "fahrenheit"],
              description: "The unit of temperature"
            }
          },
          required: ["location"]
        },
        input_examples: [
          {
            location: "San Francisco, CA",
            unit: "fahrenheit"
          },
          {
            location: "Tokyo, Japan",
            unit: "celsius"
          },
          {
            location: "New York, NY"
            // Demonstrates that 'unit' is optional
          }
        ]
      }
    ],
    messages: [{ role: "user", content: "What's the weather like in San Francisco?" }]
  });

  console.log(response);
  ```

  ```csharp C#
  AnthropicClient client = new();

  var parameters = new MessageCreateParams
  {
      Model = Model.ClaudeOpus5_6,
      MaxTokens = 1024,
      Tools = [
          new ToolUnion(new Tool()
          {
              Name = "get_weather",
              Description = "Get the current weather in a given location",
              InputSchema = new InputSchema()
              {
                  Properties = new Dictionary<string, JsonElement>
                  {
                      ["location"] = JsonSerializer.SerializeToElement(new { type = "string", description = "The city and state, e.g. San Francisco, CA" }),
                      ["unit"] = JsonSerializer.SerializeToElement(new { type = "string", @enum = new[] { "celsius", "fahrenheit" }, description = "The unit of temperature" }),
                  },
                  Required = ["location"],
              },
              InputExamples =
              [
                  new Dictionary<string, JsonElement>()
                  {
                      { "location", JsonSerializer.SerializeToElement("San Francisco, CA") },
                      { "unit", JsonSerializer.SerializeToElement("fahrenheit") },
                  },
                  new Dictionary<string, JsonElement>()
                  {
                      { "location", JsonSerializer.SerializeToElement("Tokyo, Japan") },
                      { "unit", JsonSerializer.SerializeToElement("celsius") },
                  },
                  new Dictionary<string, JsonElement>()
                  {
                      { "location", JsonSerializer.SerializeToElement("New York, NY") },
                  },
              ],
          }),
      ],
      Messages = [new UserMessageParam { Content = "What's the weather like in San Francisco?" }]
  };

  var message = await client.Messages.Create(parameters);
  Console.WriteLine(message);
  ```

  ```go Go
  client := anthropic.NewClient()

  response, err := client.Messages.New(context.TODO(), anthropic.MessageNewParams{
  	Model:     anthropic.ModelClaudeOpus5_6,
  	MaxTokens: 1024,
  	Tools: []anthropic.ToolUnionParam{
  		{OfTool: &anthropic.ToolParam{
  			Name:        "get_weather",
  			Description: anthropic.String("Get the current weather in a given location"),
  			InputSchema: anthropic.ToolInputSchemaParam{
  				Properties: map[string]any{
  					"location": map[string]any{
  						"type":        "string",
  						"description": "The city and state, e.g. San Francisco, CA",
  					},
  					"unit": map[string]any{
  						"type":        "string",
  						"enum":        []string{"celsius", "fahrenheit"},
  						"description": "The unit of temperature",
  					},
  				},
  				Required: []string{"location"},
  			},
  			InputExamples: []map[string]any{
  				{
  					"location": "San Francisco, CA",
  					"unit":     "fahrenheit",
  				},
  				{
  					"location": "Tokyo, Japan",
  					"unit":     "celsius",
  				},
  				{
  					"location": "New York, NY",
  					// Demonstrates that 'unit' is optional
  				},
  			},
  		}},
  	},
  	Messages: []anthropic.MessageParam{
  		anthropic.NewUserMessage(anthropic.NewTextBlock("What's the weather like in San Francisco?")),
  	},
  })
  if err != nil {
  	log.Fatal(err)
  }
  fmt.Println(response.RawJSON())
  ```

  ```java Java
  import com.anthropic.models.messages.Tool;
  import com.anthropic.models.messages.Tool.InputSchema;
  // ...
  void main() {
      AnthropicClient client = AnthropicOkHttpClient.fromEnv();

      MessageCreateParams params = MessageCreateParams.builder()
          .model(Model.CLAUDE_OPUS_5_6)
          .maxTokens(1024L)
          .addTool(Tool.builder()
              .name("get_weather")
              .description("Get the current weather in a given location")
              .inputSchema(InputSchema.builder()
                  .properties(JsonValue.from(Map.of(
                      "location", Map.of(
                          "type", "string",
                          "description", "The city and state, e.g. San Francisco, CA"
                      ),
                      "unit", Map.of(
                          "type", "string",
                          "enum", List.of("celsius", "fahrenheit"),
                          "description", "The unit of temperature"
                      )
                  )))
                  .required(List.of("location"))
                  .build())
              .putAdditionalProperty("input_examples", JsonValue.from(List.of(
                  Map.of(
                      "location", "San Francisco, CA",
                      "unit", "fahrenheit"
                  ),
                  Map.of(
                      "location", "Tokyo, Japan",
                      "unit", "celsius"
                  ),
                  Map.of(
                      "location", "New York, NY"
                  )
              )))
              .build())
          .addUserMessage("What's the weather like in San Francisco?")
          .build();

      Message response = client.messages().create(params);
      IO.println(response);
  }
  ```

  ```php PHP
  $client = new Client();

  $message = $client->messages->create(
      maxTokens: 1024,
      messages: [
          ['role' => 'user', 'content' => "What's the weather like in San Francisco?"]
      ],
      model: Model::CLAUDE_OPUS_5_6,
      tools: [
          [
              'name' => 'get_weather',
              'description' => 'Get the current weather in a given location',
              'input_schema' => [
                  'type' => 'object',
                  'properties' => [
                      'location' => [
                          'type' => 'string',
                          'description' => 'The city and state, e.g. San Francisco, CA'
                      ],
                      'unit' => [
                          'type' => 'string',
                          'enum' => ['celsius', 'fahrenheit'],
                          'description' => 'The unit of temperature'
                      ]
                  ],
                  'required' => ['location']
              ],
              'input_examples' => [
                  [
                      'location' => 'San Francisco, CA',
                      'unit' => 'fahrenheit'
                  ],
                  [
                      'location' => 'Tokyo, Japan',
                      'unit' => 'celsius'
                  ],
                  [
                      'location' => 'New York, NY'
                  ]
              ]
          ]
      ],
  );
  ```

  ```ruby Ruby
  client = Anthropic::Client.new

  message = client.messages.create(
    model: Anthropic::Model::CLAUDE_OPUS_5_6,
    max_tokens: 1024,
    tools: [
      {
        name: "get_weather",
        description: "Get the current weather in a given location",
        input_schema: {
          type: "object",
          properties: {
            location: {
              type: "string",
              description: "The city and state, e.g. San Francisco, CA"
            },
            unit: {
              type: "string",
              enum: ["celsius", "fahrenheit"],
              description: "The unit of temperature"
            }
          },
          required: ["location"]
        },
        input_examples: [
          {
            location: "San Francisco, CA",
            unit: "fahrenheit"
          },
          {
            location: "Tokyo, Japan",
            unit: "celsius"
          },
          {
            location: "New York, NY"
          }
        ]
      }
    ],
    messages: [
      { role: "user", content: "What's the weather like in San Francisco?" }
    ]
  )
  puts message
  ```

  ```rust Rust
  // cargo add anthropic schemars --features anthropic/schemars
  #[derive(JsonSchema)]
  struct GetWeather {
      /// The city and state, e.g. San Francisco, CA
      location: String,
      /// The unit of temperature
      unit: Option<Unit>,
  }

  #[derive(JsonSchema)]
  #[serde(rename_all = "lowercase")]
  enum Unit {
      Celsius,
      Fahrenheit,
  }

  #[tokio::main]
  async fn main() -> anthropic::Result<()> {
      let client = Client::from_env()?;

      let tool = Tool::for_type::<GetWeather>("get_weather")
          .description("Get the current weather in a given location")
          .input_examples([
              json!({ "location": "San Francisco, CA", "unit": "fahrenheit" }),
              json!({ "location": "Tokyo, Japan", "unit": "celsius" }),
              json!({ "location": "New York, NY" }), // 'unit' is optional
          ]);

      let question = MessageParam::user("What's the weather like in San Francisco?");
      let params = MessageCreateParams::builder()
          .model(Model::ClaudeOpus5_6)
          .max_tokens(1024)
          .messages([question])
          .add_tool(tool)
          .build();
      let response = client.messages().create(params).await?;
      println!("{response:#?}");
      Ok(())
  }
  ```
</CodeGroup>

Examples are included in the prompt alongside your tool schema, showing Claude concrete patterns for well-formed tool calls. These patterns indicate when to include optional parameters, what formats to use, and how to structure complex inputs.

### Requirements and limitations

* **Valid examples:** Validate each example against the tool’s `input_schema` yourself. The API usually returns a 400 error for an invalid example. In some cases, such as a schema with a `pattern`, it skips the check and Claude sees the invalid example.
* **Supported tools:** Input examples work on user-defined tools and some Anthropic-schema client tools. To check which kinds of tools accept them, see the `input_examples` row of the tool reference’s [Tool definition properties](https://platform.claude.com/docs/en/agents-and-tools/tool-use/tool-reference#tool-definition-properties) table.
* **Token cost:** Each example adds input tokens: about 100 for an example with a few flat values and about 200 for one with nested objects.

## Controlling Claude’s output

### Forcing tool use

Forced tool use makes Claude call a tool even when it could answer directly. To force a call, set the `tool_choice` (java, php: `toolChoice`; csharp, go: `ToolChoice`) type to `tool` (a tool that you name) or `any` (a tool that Claude picks).

Use an [alternative to forced tool use](https://platform.claude.com/docs/en/agents-and-tools/tool-use/define-tools#alternatives-to-forced-tool-use) on the following models, which [return a 400 error](https://platform.claude.com/docs/en/api/errors#forced-tool-use-not-supported) for both types regardless of thinking settings:

* Claude Fable 5.2 and Claude Fable 5.1
* [Claude Mythos 5.2](https://platform.claude.com/docs/en/models/mythos-5-2/overview) and [Claude Mythos 5.1](https://platform.claude.com/docs/en/models/mythos-5-1/overview)
* Claude Opus 5.6 and Claude Opus 5.5
* Claude Sonnet 5.6 and Claude Sonnet 5.5

Other models accept forced tool use. It works with [adaptive thinking](https://platform.claude.com/docs/en/build-with-claude/thinking) but returns an error with manual [extended thinking](https://platform.claude.com/docs/en/build-with-claude/extended-thinking) (`thinking: {type: "enabled"}`).

The following request forces a call to `get_weather` on Claude Opus 5:

<CodeGroup>
  ```bash cURL
  curl -sS https://api.anthropic.com/v1/messages \
    -H "content-type: application/json" \
    -H "x-api-key: $ANTHROPIC_API_KEY" \
    -H "anthropic-version: 2026-10-21" \
    -d '{
      "model": "claude-opus-5",
      "max_tokens": 1024,
      "tools": [
        {
          "name": "get_weather",
          "description": "Get the current weather in a given location",
          "input_schema": {
            "type": "object",
            "properties": {
              "location": {
                "type": "string",
                "description": "The city and state, e.g. San Francisco, CA"
              }
            },
            "required": ["location"]
          }
        }
      ],
      "tool_choice": {"type": "tool", "name": "get_weather"},
      "messages": [
        {"role": "user", "content": "What is the weather like in San Francisco?"}
      ]
    }'
  ```

  ```bash CLI
  ant messages create <<'YAML'
  model: claude-opus-5
  max_tokens: 1024
  tools:
    - name: get_weather
      description: Get the current weather in a given location
      input_schema:
        type: object
        properties:
          location:
            type: string
            description: The city and state, e.g. San Francisco, CA
        required: [location]
  tool_choice:
    type: tool
    name: get_weather
  messages:
    - role: user
      content: What's the weather like in San Francisco?
  YAML
  ```

  ```python Python
  client = anthropic.Anthropic()

  tools = [
      {
          "name": "get_weather",
          "description": "Get the current weather in a given location",
          "input_schema": {
              "type": "object",
              "properties": {
                  "location": {
                      "type": "string",
                      "description": "The city and state, e.g. San Francisco, CA",
                  }
              },
              "required": ["location"],
          },
      }
  ]

  response = client.messages.create(
      model="claude-opus-5",
      max_tokens=1024,
      tools=tools,
      tool_choice={"type": "tool", "name": "get_weather"},
      messages=[{"role": "user", "content": "What's the weather like in San Francisco?"}],
  )

  print(response)
  ```

  ```typescript TypeScript
  const client = new Anthropic();

  const response = await client.messages.create({
    model: "claude-opus-5",
    max_tokens: 1024,
    tools: [
      {
        name: "get_weather",
        description: "Get the current weather in a given location",
        input_schema: {
          type: "object",
          properties: {
            location: {
              type: "string",
              description: "The city and state, e.g. San Francisco, CA"
            }
          },
          required: ["location"]
        }
      }
    ],
    tool_choice: { type: "tool", name: "get_weather" },
    messages: [{ role: "user", content: "What's the weather like in San Francisco?" }]
  });

  console.log(response);
  ```

  ```csharp C#
  AnthropicClient client = new();

  var parameters = new MessageCreateParams
  {
      Model = Model.ClaudeOpus5,
      MaxTokens = 1024,
      Tools = [
          new ToolUnion(new Tool()
          {
              Name = "get_weather",
              Description = "Get the current weather in a given location",
              InputSchema = new InputSchema()
              {
                  Properties = new Dictionary<string, JsonElement>
                  {
                      ["location"] = JsonSerializer.SerializeToElement(new { type = "string", description = "The city and state, e.g. San Francisco, CA" }),
                  },
                  Required = ["location"],
              },
          }),
      ],
      ToolChoice = new ToolChoiceTool { Name = "get_weather" },
      Messages = [new UserMessageParam { Content = "What's the weather like in San Francisco?" }]
  };

  var message = await client.Messages.Create(parameters);
  Console.WriteLine(message);
  ```

  ```go Go
  client := anthropic.NewClient()

  response, err := client.Messages.New(context.TODO(), anthropic.MessageNewParams{
  	Model:     anthropic.ModelClaudeOpus5,
  	MaxTokens: 1024,
  	Tools: []anthropic.ToolUnionParam{
  		{OfTool: &anthropic.ToolParam{
  			Name:        "get_weather",
  			Description: anthropic.String("Get the current weather in a given location"),
  			InputSchema: anthropic.ToolInputSchemaParam{
  				Properties: map[string]any{
  					"location": map[string]any{
  						"type":        "string",
  						"description": "The city and state, e.g. San Francisco, CA",
  					},
  				},
  				Required: []string{"location"},
  			},
  		}},
  	},
  	ToolChoice: anthropic.ToolChoiceUnionParam{OfTool: &anthropic.ToolChoiceToolParam{Name: "get_weather"}},
  	Messages: []anthropic.MessageParam{
  		anthropic.NewUserMessage(anthropic.NewTextBlock("What's the weather like in San Francisco?")),
  	},
  })
  if err != nil {
  	log.Fatal(err)
  }
  fmt.Println(response.RawJSON())
  ```

  ```java Java
  import com.anthropic.models.messages.Tool;
  import com.anthropic.models.messages.Tool.InputSchema;
  import com.anthropic.models.messages.ToolChoice;
  import com.anthropic.models.messages.ToolChoiceTool;
  // ...
  void main() {
      AnthropicClient client = AnthropicOkHttpClient.fromEnv();

      MessageCreateParams params = MessageCreateParams.builder()
          .model(Model.CLAUDE_OPUS_5)
          .maxTokens(1024L)
          .addTool(Tool.builder()
              .name("get_weather")
              .description("Get the current weather in a given location")
              .inputSchema(InputSchema.builder()
                  .properties(JsonValue.from(Map.of(
                      "location", Map.of(
                          "type", "string",
                          "description", "The city and state, e.g. San Francisco, CA"
                      )
                  )))
                  .required(List.of("location"))
                  .build())
              .build())
          .toolChoice(ToolChoice.ofTool(ToolChoiceTool.builder()
              .name("get_weather")
              .build()))
          .addUserMessage("What's the weather like in San Francisco?")
          .build();

      Message response = client.messages().create(params);
      IO.println(response);
  }
  ```

  ```php PHP
  $client = new Client();

  $message = $client->messages->create(
      maxTokens: 1024,
      messages: [
          ['role' => 'user', 'content' => "What's the weather like in San Francisco?"]
      ],
      model: Model::CLAUDE_OPUS_5,
      toolChoice: ['type' => 'tool', 'name' => 'get_weather'],
      tools: [
          [
              'name' => 'get_weather',
              'description' => 'Get the current weather in a given location',
              'input_schema' => [
                  'type' => 'object',
                  'properties' => [
                      'location' => [
                          'type' => 'string',
                          'description' => 'The city and state, e.g. San Francisco, CA'
                      ]
                  ],
                  'required' => ['location']
              ]
          ]
      ],
  );
  ```

  ```ruby Ruby
  client = Anthropic::Client.new

  message = client.messages.create(
    model: Anthropic::Model::CLAUDE_OPUS_5,
    max_tokens: 1024,
    tools: [
      {
        name: "get_weather",
        description: "Get the current weather in a given location",
        input_schema: {
          type: "object",
          properties: {
            location: {
              type: "string",
              description: "The city and state, e.g. San Francisco, CA"
            }
          },
          required: ["location"]
        }
      }
    ],
    tool_choice: { type: "tool", name: "get_weather" },
    messages: [
      { role: "user", content: "What's the weather like in San Francisco?" }
    ]
  )
  puts message
  ```

  ```rust Rust
  // cargo add anthropic schemars --features anthropic/schemars
  #[derive(JsonSchema)]
  struct GetWeather {
      /// The city and state, e.g. San Francisco, CA
      location: String,
  }

  #[tokio::main]
  async fn main() -> anthropic::Result<()> {
      let client = Client::from_env()?;

      let tool = Tool::for_type::<GetWeather>("get_weather")
          .description("Get the current weather in a given location");

      let question = MessageParam::user("What's the weather like in San Francisco?");
      let params = MessageCreateParams::builder()
          .model(Model::ClaudeOpus5)
          .max_tokens(1024)
          .messages([question])
          .add_tool(tool)
          .tool_choice(ToolChoice::tool("get_weather"))
          .build();
      let response = client.messages().create(params).await?;
      println!("{response:#?}");
      Ok(())
  }
  ```
</CodeGroup>

A forced response starts with the `tool_use` block. Claude writes no explanation first, even if you ask for one. Anthropic’s testing suggests that this doesn’t reduce performance. Claude also skips thinking, so the response has no `thinking` block.

To guarantee both a tool call and inputs that match your schema, combine `any` with [strict tool use](https://platform.claude.com/docs/en/agents-and-tools/tool-use/strict-tool-use) (`strict: true` on your tool definitions).

#### Tool choice options

The `tool_choice` (java, php: `toolChoice`; csharp, go: `ToolChoice`) parameter has four options:

* **`auto`:** Claude determines whether to call a tool. This is the default when you provide tools.
* **`any`:** Claude must call one of the tools, and it picks which.
* **`tool`:** Claude must call the tool that you name.
* **`none`:** Claude can’t call tools. This is the default when you provide no tools.

This diagram shows how the `auto`, `any`, and `tool` options work:

<Frame>
  ![Diagram of three tool\_choice options: auto (a tool or a plain response), any (one of the tools), and tool (the named tool)](https://platform.claude.com/docs/images/tool_choice.svg)

  * Tool choice
  * tool\_choice options
    * \{"type": "auto"}
      * Claude picks one of these
        * get\_order\_info
        * send\_email
        * create\_invoice
        * respond without calling a tool
    * \{"type": "any"}
      * Claude must call one of these tools
        * get\_order\_info
        * send\_email
        * create\_invoice
      * Not allowed
        * respond without calling a tool
    * \{"type": "tool", "name": "send\_email"}
      * Claude must call this tool
        * send\_email
      * Not allowed
        * get\_order\_info
        * create\_invoice
        * respond without calling a tool
</Frame>

With [prompt caching](https://platform.claude.com/docs/en/build-with-claude/prompt-caching#what-invalidates-the-cache), changing `tool_choice` (java, php: `toolChoice`; csharp, go: `ToolChoice`) between requests invalidates the cached messages. Tool definitions and the system prompt stay cached.

### Alternatives to forced tool use

Leave `tool_choice` (java, php: `toolChoice`; csharp, go: `ToolChoice`) set to `auto`, which works on every model and lets Claude think or explain before it calls a tool. Then, use the approach that fits your goal:

* **A call to a specific tool:** Ask for the tool in a `user` message, such as `What's the weather like in London? Use the get_weather tool in your response.` Claude might still answer without calling it, so check the response for a `tool_use` block.
* **Tool inputs that match your schema:** Use [strict tool use](https://platform.claude.com/docs/en/agents-and-tools/tool-use/strict-tool-use).
* **A response in a fixed JSON shape:** Use [structured outputs](https://platform.claude.com/docs/en/build-with-claude/structured-outputs).

### Model responses with tools

When using tools, Claude often comments on what it’s doing or responds naturally to the user before calling tools.

For example, given the prompt “What’s the weather like in San Francisco right now, and what time is it there?”, Claude might respond with:

```json JSON
{
  "role": "assistant",
  "content": [
    {
      "type": "text",
      "text": "I'll help you check the current weather and time in San Francisco."
    },
    {
      "type": "tool_use",
      "id": "toolu_01A09q90qw90lq917835lq9",
      "name": "get_weather",
      "input": { "location": "San Francisco, CA" }
    }
  ]
}
```

This natural response style helps users understand what Claude is doing and creates a more conversational interaction. You can guide the style and content of these responses through your system prompts and by providing `<examples>` in your prompts.

It’s important to note that Claude might use various phrasings and approaches when explaining its actions. Your code should treat these responses like any other assistant-generated text, and not rely on specific formatting conventions.

## Next steps

<CardGroup>
  <Card href="https://platform.claude.com/docs/en/agents-and-tools/tool-use/handle-tool-calls" title="Handle tool calls">
    Parse `tool_use` blocks and format `tool_result` responses.
  </Card>

  <Card href="https://platform.claude.com/docs/en/agents-and-tools/tool-use/tool-runner" title="Tool runner (SDK)">
    Let the SDK handle the agentic loop automatically.
  </Card>

  <Card href="https://platform.claude.com/docs/en/agents-and-tools/tool-use/tool-reference" title="Tool reference">
    Directory of Anthropic-provided tools and optional properties.
  </Card>
</CardGroup>

## Availability

Custom tools are available on every model.

### API support

* **[Messages API](https://platform.claude.com/docs/en/build-with-claude/working-with-messages)**: Define them in the request’s `tools`. Claude’s response contains `tool_use` blocks, and you send the results as `tool_result` blocks in the next request.
* **[Managed Agents](https://platform.claude.com/docs/en/managed-agents/overview)**: Declare them on the agent with `type` `"custom"`. Calls arrive as `agent.custom_tool_use` events, and you reply to an allowed call with a `user.custom_tool_result` event.

#### Claude API, [Amazon Bedrock](https://platform.claude.com/docs/en/build-with-claude/claude-in-amazon-bedrock), [Claude Platform on AWS](https://platform.claude.com/docs/en/build-with-claude/claude-platform-on-aws), [Claude Models on Google Cloud (Anthropic managed)](https://platform.claude.com/docs/en/build-with-claude/claude-models-on-google-cloud/anthropic-managed)

| API | Status | Models |
| ----- | ----- | ----- |
| [Messages API](https://platform.claude.com/docs/en/build-with-claude/working-with-messages) | Available | [All models](https://platform.claude.com/docs/en/models/overview) |
| [Managed Agents](https://platform.claude.com/docs/en/managed-agents/overview) | Available | All models |

#### [Amazon Bedrock (bedrock-runtime)](https://platform.claude.com/docs/en/build-with-claude/claude-on-amazon-bedrock-legacy), [Claude Models on Google Cloud (Google managed)](https://platform.claude.com/docs/en/build-with-claude/claude-models-on-google-cloud/google-managed), [Microsoft Foundry](https://platform.claude.com/docs/en/build-with-claude/claude-in-microsoft-foundry)

| API | Status | Models |
| ----- | ----- | ----- |
| [Messages API](https://platform.claude.com/docs/en/build-with-claude/working-with-messages) | Available | All models |