---
title: Handle tool calls
url: https://platform.claude.com/docs/en/agents-and-tools/tool-use/handle-tool-calls
description: Parse tool_use blocks, format tool_result responses, and handle errors with is_error.
---

When Claude’s response contains `tool_use` blocks, your code runs each tool and sends back `tool_result` blocks, including any errors. Write this code yourself when you need custom control over tool execution. Otherwise, use the SDK’s [tool runner](https://platform.claude.com/docs/en/agents-and-tools/tool-use/tool-runner), which runs the tools and sends the results for you.

Claude’s response differs based on whether it uses a [client or server tool](https://platform.claude.com/docs/en/agents-and-tools/tool-use/overview#how-tool-use-works).

## Handling results from client tools

The response has a `stop_reason` of `tool_use` and one or more `tool_use` content blocks that include:

* `id`: A unique identifier for this particular tool use block. This is used to match up the tool results later.
* `name`: The name of the tool being used.
* `input`: An object containing the input being passed to the tool, conforming to the tool’s `input_schema`.

A `tool_use` block for a member of the [computer use](https://platform.claude.com/docs/en/agents-and-tools/tool-use/computer-use-tool) or [browser use](https://platform.claude.com/docs/en/agents-and-tools/tool-use/browser-use-tool) toolset also carries a `toolset_name` field (`"computer"` or `"browser"`). Its `name` is the member tool Claude is calling, such as `screenshot` or `navigate`, so dispatch those blocks on both fields.

<Accordion title="Example API response with a `tool_use` content block">
  ```json JSON
  {
    "id": "msg_01Aq9w938a90dw8q",
    "model": "claude-opus-5-6",
    "stop_reason": "tool_use",
    "role": "assistant",
    "content": [
      {
        "type": "text",
        "text": "I'll check the current weather in San Francisco for you."
      },
      {
        "type": "tool_use",
        "id": "toolu_01A09q90qw90lq917835lq9",
        "name": "get_weather",
        "input": { "location": "San Francisco, CA", "unit": "celsius" }
      }
    ]
  }
  ```
</Accordion>

When you receive a tool use response for a client tool and its stop reason is `tool_use`, follow these steps:

1. For each `tool_use` block, run the tool that the block names, passing in its `input`.
2. In a new request, keep the earlier messages and add the response’s `content` unchanged as an `assistant` message.
3. Add a `user` message with one `tool_result` block for each `tool_use` block in that content, even if the tool failed.
4. Send the request with the same `tools` as the first request. Claude uses the tool results to continue its response.
5. If the next response’s `stop_reason` is also `tool_use`, repeat these steps. For other values, see the [stop reason quick reference](https://platform.claude.com/docs/en/build-with-claude/handling-stop-reasons#quick-reference).

For these steps as complete programs, see [Tutorial: Build a tool-using agent](https://platform.claude.com/docs/en/agents-and-tools/tool-use/build-a-tool-using-agent).

Each `tool_result` block has `type` set to `tool_result`, plus these fields:

* `tool_use_id`: The `id` of the `tool_use` block that this result answers.
* `content` (optional): The result of the tool as a string or a list of content blocks. These content blocks can use the `text`, `image`, `document`, or [`search_result`](https://platform.claude.com/docs/en/build-with-claude/search-results) types.
* `is_error` (optional): Set to `true` if the tool failed or the call was invalid.

For example, a successful tool result looks like this:

```json JSON
{
  "role": "user",
  "content": [
    {
      "type": "tool_result",
      "tool_use_id": "toolu_01A09q90qw90lq917835lq9",
      "content": "15 degrees"
    }
  ]
}
```

A `tool_result` block can also have an optional `status` field. With it, you answer a slow custom tool’s call before the tool finishes and send its result in a later `tool_result` block. See [Make tool calls async](https://platform.claude.com/docs/en/agents-and-tools/tool-use/make-tool-calls-async) for the field’s values and for what else the request and your loop need.

A `tool_result` that answers a computer use or browser use member block must also echo the same `toolset_name` value as the `tool_use` block; a member result that omits it is rejected. Its `content` is also narrower: a member result may contain only `text` and `image` blocks, and a browser use result may add one [`browser_state`](https://platform.claude.com/docs/en/agents-and-tools/tool-use/browser-use-tool#track-tabs-and-page-state) block (the [tab-management members](https://platform.claude.com/docs/en/agents-and-tools/tool-use/browser-use-tool#tab-management-results) return only that block).

<Note>
  **Important formatting requirements:**

  * Tool result blocks must immediately follow their corresponding tool use blocks in the message history. You cannot include any messages between the assistant’s tool use message and the user’s tool result message. With async tools, this rule applies to a call’s first `tool_result` block. Later blocks for that call go in later messages: see [Send a late result](https://platform.claude.com/docs/en/agents-and-tools/tool-use/make-tool-calls-async#send-a-late-result) in Make tool calls async.
  * In the user message containing tool results, the `tool_result` blocks must come FIRST in the content array. Any text must come AFTER all tool results.
  * If the assistant turn also called a [server tool](https://platform.claude.com/docs/en/agents-and-tools/tool-use/server-tools) that has no result block yet, the user message must contain only `tool_result` blocks. Text after the results ends the turn early; for a server tool Claude called directly, the request then fails with a 400 error that names the unresolved server tool. See [Stop reasons and fallback](https://platform.claude.com/docs/en/build-with-claude/handling-stop-reasons#tool-use).

  If you receive an error such as “tool\_use ids were found without tool\_result blocks immediately after”, check that your tool results are formatted correctly.
</Note>

<Warning>
  Tool results often carry content from sources outside your control: webpages, inbound email, user uploads, third-party APIs. Treat that content as untrusted: an attacker who can influence it might embed instructions that try to redirect Claude (indirect prompt injection). Keep untrusted content inside `tool_result` blocks rather than `system` prompts or plain user `text` blocks, and see [Mitigate jailbreaks and prompt injections](https://platform.claude.com/docs/en/test-and-evaluate/strengthen-guardrails/mitigate-jailbreaks#indirect-prompt-injection) for further hardening.
</Warning>

<AccordionGroup>
  <Accordion title="Example of tool result with images">
    ```json JSON
    {
      "role": "user",
      "content": [
        {
          "type": "tool_result",
          "tool_use_id": "toolu_01A09q90qw90lq917835lq9",
          "content": [
            { "type": "text", "text": "15 degrees" },
            {
              "type": "image",
              "source": {
                "type": "base64",
                "media_type": "image/jpeg",
                "data": "/9j/4AAQSkZJRg..."
              }
            }
          ]
        }
      ]
    }
    ```
  </Accordion>

  <Accordion title="Example of empty tool result">
    ```json JSON
    {
      "role": "user",
      "content": [
        {
          "type": "tool_result",
          "tool_use_id": "toolu_01A09q90qw90lq917835lq9"
        }
      ]
    }
    ```
  </Accordion>

  <Accordion title="Example of tool result with documents">
    ```json JSON
    {
      "role": "user",
      "content": [
        {
          "type": "tool_result",
          "tool_use_id": "toolu_01A09q90qw90lq917835lq9",
          "content": [
            { "type": "text", "text": "The weather is" },
            {
              "type": "document",
              "source": {
                "type": "text",
                "media_type": "text/plain",
                "data": "15 degrees"
              }
            }
          ]
        }
      ]
    }
    ```
  </Accordion>

  <Accordion title="Example of text before and after a tool result">
    For example, this causes a 400 error:

    ```json
    {
      "role": "user",
      "content": [
        { "type": "text", "text": "Here are the results:" }, // ❌ Text before tool_result
        { "type": "tool_result", "tool_use_id": "toolu_01" /* ... */ }
      ]
    }
    ```

    This is correct when the assistant turn calls only client tools:

    ```json
    {
      "role": "user",
      "content": [
        { "type": "tool_result", "tool_use_id": "toolu_01" /* ... */ },
        { "type": "text", "text": "What should I do next?" } // ✅ Text after tool_result
      ]
    }
    ```
  </Accordion>
</AccordionGroup>

## Handling results from server tools

Claude runs the tool internally and incorporates the results directly into its response without requiring additional user interaction.

<Note>
  A response can contain both a client `tool_use` block and a `server_tool_use` block that has no result block. That server tool call is not complete yet, and its result block arrives in a later response. Reply with a user message that contains only the `tool_result` blocks for the client tools and keep the same `tools` array; for a server tool Claude called directly, the API runs it on that request and the next response starts with its result block. See [Stop reasons and fallback](https://platform.claude.com/docs/en/build-with-claude/handling-stop-reasons#tool-use).
</Note>

<Tip>
  **Differences from other APIs**

  Unlike APIs that separate tool use or use special roles like `tool` or `function`, the Claude API integrates tools directly into the `user` and `assistant` message structure.

  Messages contain arrays of `text`, `image`, `tool_use`, and `tool_result` blocks. `user` messages include client content and `tool_result`, whereas `assistant` messages contain AI-generated content and `tool_use`.
</Tip>

## Handling errors with is\_error

When a client tool fails or a call is invalid, send a `tool_result` block with `is_error` set to `true`. Claude might then call the tool again with a new `tool_use` block, so limit how many retries your loop allows.

<AccordionGroup>
  <Accordion title="Tool execution error">
    If the tool itself throws an error during execution (for example, a network error when fetching weather data), you can return the error message in the `content` along with `"is_error": true`:

    ```json JSON
    {
      "role": "user",
      "content": [
        {
          "type": "tool_result",
          "tool_use_id": "toolu_01A09q90qw90lq917835lq9",
          "content": "ConnectionError: the weather service API is not available (HTTP 500)",
          "is_error": true
        }
      ]
    }
    ```

    Claude can then call the tool again or tell the user what happened. For example, Claude might say “I’m sorry, I was unable to retrieve the current weather because the weather service API is not available. Please try again later.”

    <Tip>
      Write instructive error messages. Instead of generic errors such as `"failed"`, include what went wrong and what Claude should try next (for example, `"Rate limit exceeded. Retry after 60 seconds."`). This gives Claude the context it needs to recover or adapt without guessing.
    </Tip>
  </Accordion>

  <Accordion title="Invalid tool call">
    If Claude’s attempted use of a tool is invalid (for example, missing required parameters), it usually means that there wasn’t enough information for Claude to use the tool correctly. The best approach during development is to try the request again with more-detailed `description` values in your tool definitions.

    However, you can also continue the conversation with a `tool_result` that indicates the error:

    ```json JSON
    {
      "role": "user",
      "content": [
        {
          "type": "tool_result",
          "tool_use_id": "toolu_01A09q90qw90lq917835lq9",
          "content": "Error: Missing required 'location' parameter",
          "is_error": true
        }
      ]
    }
    ```

    Claude can then call the tool again with the missing information filled in.

    <Tip>
      To have tool inputs follow your schema, use [strict tool use](https://platform.claude.com/docs/en/agents-and-tools/tool-use/strict-tool-use) with `strict: true` on your tool definitions.
    </Tip>
  </Accordion>

  <Accordion title="Server tool errors">
    Unlike with client tools, you don’t send `is_error` results for server tools. When a server tool hits an error, such as a network issue during web search, the API returns the error inside the tool’s result block. In most cases, Claude then continues with another approach or an explanation for the user.

    For web search error codes, see [Web search tool errors](https://platform.claude.com/docs/en/agents-and-tools/tool-use/web-search-tool#errors).
  </Accordion>
</AccordionGroup>

## Next steps

<CardGroup cols={3}>
  <Card title="Parallel tool use" icon="grid" href="https://platform.claude.com/docs/en/agents-and-tools/tool-use/parallel-tool-use">
    Handle responses where Claude calls several tools in a single turn.
  </Card>

  <Card title="Tool runner (SDK)" icon="wrench" href="https://platform.claude.com/docs/en/agents-and-tools/tool-use/tool-runner">
    Let the SDK manage the `tool_use` loop, result formatting, and retries for you.
  </Card>

  <Card title="Define tools" icon="hammer" href="https://platform.claude.com/docs/en/agents-and-tools/tool-use/define-tools">
    Write schemas and descriptions that steer Claude toward the right tool.
  </Card>
</CardGroup>