---
title: How tool use works
url: https://platform.claude.com/docs/en/agents-and-tools/tool-use/how-tool-use-works
description: Understand the tool use loop, where tools run, and when to use tools instead of prose.
---

This page explains the concepts behind tool use: where tools run, how the agentic loop works, and when tool use is the right approach. For hands-on guidance, start with the [Build a tool-using agent](https://platform.claude.com/docs/en/agents-and-tools/tool-use/build-a-tool-using-agent) tutorial or the [Define tools](https://platform.claude.com/docs/en/agents-and-tools/tool-use/define-tools) guide.

## The tool-use contract

Tool use is a contract between your application and the model. You specify what operations are available and what shape their inputs and outputs take; Claude determines when and how to call them. The model never runs anything on its own. It emits a structured request, your code (or Anthropic’s servers) runs the operation, and the result flows back into the conversation.

This contract makes the model behave less like a text generator and more like a function you call. Engineers with classical API experience can integrate tool use the same way they would any other typed interface: define the schema, handle the callback, return a result. The difference is that the caller on the other side is a language model choosing which function to call based on the conversation.

## Where tools run

The primary axis along which tools differ is where the code runs. Every tool falls into one of three buckets, and the bucket determines what your application is responsible for.

### User-defined tools (client-executed)

You write the schema, run the code, and return the results. This is the most common case: the vast majority of tool-use traffic is [user-defined tools](https://platform.claude.com/docs/en/agents-and-tools/tool-use/define-tools) calling into application-specific logic.

When Claude calls one of your tools, the API response contains a `tool_use` block with the tool name and a JSON object of arguments. Your application extracts those arguments, runs the operation (a database query, an HTTP call, a file write, whatever the tool does), and sends the output back in a `tool_result` block on the next request. Claude never receives your implementation; it only receives the schema you provided and the result you returned.

### Anthropic-schema tools (client-executed)

For a handful of common operations (managing scratchpad memory, running shell commands, editing files, controlling a desktop or a browser), Anthropic publishes the tool schema and your application handles execution. The tools in this category are [`memory`](https://platform.claude.com/docs/en/agents-and-tools/tool-use/memory-tool), [`bash`](https://platform.claude.com/docs/en/agents-and-tools/tool-use/bash-tool), [`text_editor`](https://platform.claude.com/docs/en/agents-and-tools/tool-use/text-editor-tool), [`computer`](https://platform.claude.com/docs/en/agents-and-tools/tool-use/computer-use-tool), and [`browser`](https://platform.claude.com/docs/en/agents-and-tools/tool-use/browser-use-tool).

The execution model is identical to user-defined tools: the response contains a `tool_use` block, your code runs the operation, and you send back a `tool_result`. The reason to use an Anthropic-schema tool instead of defining your own equivalent is that these schemas are trained-in. Claude has been optimized on thousands of successful trajectories that use these exact tool signatures, so it calls them more reliably and recovers from errors more gracefully than it would with a custom tool that does the same thing. The schema is the interface the model already expects.

### Server-executed tools

For [`web_search`](https://platform.claude.com/docs/en/agents-and-tools/tool-use/web-search-tool), [`web_fetch`](https://platform.claude.com/docs/en/agents-and-tools/tool-use/web-fetch-tool), [`code_execution`](https://platform.claude.com/docs/en/agents-and-tools/tool-use/code-execution-tool), and [`tool_search`](https://platform.claude.com/docs/en/agents-and-tools/tool-use/tool-search-tool), Anthropic runs the code. You enable the tool in your request and the server handles everything else. You never construct a `tool_result` block for these tools. When a turn calls only [server tools](https://platform.claude.com/docs/en/agents-and-tools/tool-use/server-tools), the server-side loop runs the operation and feeds the output back to the model before the response reaches you, unless the loop stops before it completes, most often because it pauses.

The response you receive contains `server_tool_use` blocks showing what ran and what came back. In the common case, execution is already complete by the time you see them, and your application’s job is to enable the tool and read the final answer rather than to participate in the execution loop; the main exceptions are a paused loop ([`pause_turn`](https://platform.claude.com/docs/en/agents-and-tools/tool-use/how-tool-use-works#the-server-side-loop)) and a turn that also calls a client tool.

## The agentic loop (client tools)

Client-executed tools (both user-defined and Anthropic-schema) require your application to drive a loop. The model can’t run your code, so every tool call is a round trip: the model asks, you execute, you report back, the model continues.

The canonical shape is a `while` loop keyed on `stop_reason`:

1. Send a request with your `tools` array and the user message.
2. Claude responds with `stop_reason: "tool_use"` and one or more `tool_use` blocks.
3. Run each tool. Format the outputs as `tool_result` blocks.
4. Send a new request containing the original messages, the assistant’s response, and a user message with the `tool_result` blocks.
5. Repeat from step 2 while `stop_reason` is `"tool_use"`.

In practice, this reads as: while `stop_reason == "tool_use"`, run the tools and continue the conversation. The loop exits on any other stop reason, such as `"end_turn"`, `"max_tokens"`, `"stop_sequence"`, or `"refusal"`. At that point, Claude has either produced a final answer or stopped for another reason that your application should handle.

[Async tools](https://platform.claude.com/docs/en/agents-and-tools/tool-use/async-tools) are an optional way to handle a slow user-defined tool. Answer the call with a `tool_result` block before the tool finishes, and send its output later. If you use them, change this loop as [Make tool calls async](https://platform.claude.com/docs/en/agents-and-tools/tool-use/make-tool-calls-async) describes.

For the mechanics of building requests, handling parallel tool calls, and formatting results, see [Handle tool calls](https://platform.claude.com/docs/en/agents-and-tools/tool-use/handle-tool-calls).

## The server-side loop

Server-executed tools run their own loop inside Anthropic’s infrastructure. A single request from your application might trigger several web searches or code executions before a response comes back. The model searches, reads results, determines whether to search again, and iterates until it has what it needs, all without your application participating.

This internal loop has an iteration limit. If the model is still iterating when it hits the cap, the response comes back with `stop_reason: "pause_turn"` instead of `"end_turn"`. A paused turn means the work isn’t complete; re-send the conversation (including the paused response) to let the model continue where it left off. See [Server tools](https://platform.claude.com/docs/en/agents-and-tools/tool-use/server-tools) for the continuation pattern.

The loop also hands control back to you before a server tool runs if Claude calls that server tool and a client tool in the same group of parallel tool calls. The response then comes back with `stop_reason: "tool_use"` and a `server_tool_use` block that has no result block yet; the API runs it after you return the client tool results. See [Stop reasons and fallback](https://platform.claude.com/docs/en/build-with-claude/handling-stop-reasons#tool-use) for the exact contract.

## When to use tools (and when not to)

Tool use fits when the task requires something the model can’t do from text alone:

* **Actions with side effects.** Sending an email, writing a file, updating a record. The model can describe these actions, but only a tool can perform them.
* **Fresh or external data.** Current prices, today’s weather, the contents of a database. Anything outside the training data or specific to your system needs a tool to fetch it.
* **Structured, guaranteed-shape outputs.** When you need a JSON object with specific fields rather than prose that happens to contain the information, a tool schema enforces the shape.
* **Calling into existing systems.** Databases, internal APIs, filesystems. Tool use is the bridge between natural-language requests and the systems that fulfill them.

A clear sign that you should be using tools: if you’re writing a regex to extract a decision from model output, that decision should have been a tool call. Parsing free-form text to recover structured intent is a sign the structure belongs in the schema.

Tool use doesn’t fit when:

* The model can answer from training alone. Summarization, translation, and general-knowledge questions don’t need a tool round trip.
* The interaction is one-shot Q\&A with no side effects. If there’s nothing to run, there’s nothing for a tool to do.
* Tool-calling latency would dominate a trivial response. Every tool call is at least one extra round trip; for lightweight tasks the overhead can exceed the work.

## Choosing between approaches

| Approach | When to use it | What to expect | Learn more |
| ----- | ----- | ----- | ----- |
| User-defined client tools | Custom business logic, internal APIs, proprietary data | You handle execution and the agentic loop | [Define tools](https://platform.claude.com/docs/en/agents-and-tools/tool-use/define-tools) |
| Anthropic-schema client tools | Standard dev operations (bash, file editing, desktop and browser control) | You handle execution; Claude calls the tool reliably because the schema is trained-in | [Tool reference](https://platform.claude.com/docs/en/agents-and-tools/tool-use/tool-reference) |
| Server-executed tools | Web search, code sandbox, web fetch | Anthropic handles execution; you read the results instead of producing them | [Server tools](https://platform.claude.com/docs/en/agents-and-tools/tool-use/server-tools) |

## Next steps

<CardGroup>
  <Card href="https://platform.claude.com/docs/en/agents-and-tools/tool-use/build-a-tool-using-agent" title="Tutorial: Build a tool-using agent">
    Build an agent step by step from a single tool call to production.
  </Card>

  <Card href="https://platform.claude.com/docs/en/agents-and-tools/tool-use/define-tools" title="Define tools">
    Schema specification, descriptions, and `tool_choice`.
  </Card>

  <Card href="https://platform.claude.com/docs/en/agents-and-tools/tool-use/tool-reference" title="Tool reference">
    Directory of Anthropic-provided tools.
  </Card>
</CardGroup>