---
title: Memory tool
url: https://platform.claude.com/docs/en/agents-and-tools/tool-use/memory-tool
description: Let Claude store and retrieve information across conversations by implementing the memory tool's file operations in your application.
featureMetadata:
  status: stable
  zdr:
    eligibility: eligible
    note: Restrictions apply to [Covered Models](https://platform.claude.com/docs/en/manage-claude/api-and-data-retention#model-specific-data-retention-requirements). Client-side memory storage where you control data retention.
  supportedModels:
    - claude-fable-5-2
    - claude-mythos-5-2
    - claude-fable-5-1
    - claude-mythos-5-1
    - claude-fable-5
    - claude-mythos-5
    - claude-mythos-preview
    - claude-opus-5-6
    - claude-opus-5-5
    - claude-opus-5
    - claude-sonnet-5-6
    - claude-sonnet-5-5
    - claude-sonnet-5
    - claude-haiku-5-5
    - claude-haiku-4-5-20251001
    - claude-opus-4-8
    - claude-opus-4-7
    - claude-opus-4-6
    - claude-sonnet-4-6
    - claude-opus-4-5-20251101
  supportedPlatforms:
    Claude API: stable
    Amazon Bedrock: stable
    Amazon Bedrock (bedrock-runtime): stable
    Claude Platform on AWS: stable
    Claude Models on Google Cloud (Anthropic managed): stable
    Claude Models on Google Cloud (Google managed): stable
    Microsoft Foundry: stable
---

The memory tool lets Claude store and retrieve information across conversations in a directory of memory files. Claude can create, read, update, and delete files that persist between sessions, building up knowledge over time without keeping everything in the context window.

Memory supports just-in-time context retrieval. Rather than loading all relevant information up front, an agent records what it learns in memory files and reads them back on demand. This keeps the active context focused on the current task, which matters for long-running sessions that would otherwise overwhelm the context window. See [Effective context engineering](https://www.anthropic.com/engineering/effective-context-engineering-for-ai-agents) for the broader pattern.

The memory tool operates client-side: Claude requests file operations, and your application runs them. You control where and how the data is stored through your own infrastructure.

<Note>
  Use the [feedback form](https://forms.gle/YXC2EKGMhjN1c4L88) to share your feedback on this feature.
</Note>

## Use cases

* Maintain project context across multiple agent sessions
* Apply lessons from past interactions, decisions, and feedback to new tasks
* Build up a knowledge base over time

## How it works

When the memory tool is enabled, Claude automatically checks its memory directory before starting a task. As it works, Claude stores what it learns in files under `/memories` and reads them back in later conversations to continue earlier work.

Because the memory tool is client-side, Claude only requests memory operations. Your application runs each request against storage you control and returns the result in a `tool_result` block (see [Handle tool calls](https://platform.claude.com/docs/en/agents-and-tools/tool-use/handle-tool-calls)). The `/memories` path is a prefix that your handler maps onto real storage, such as a per-user directory or keys in a database. Memory lives entirely in your application. A later conversation continues from the same memory when it sends the same `tools` entry and your handler serves the same store. For security, restrict all memory operations to the `/memories` directory (see [Path traversal protection](https://platform.claude.com/docs/en/agents-and-tools/tool-use/memory-tool#path-traversal-protection)).

### Example: How memory tool calls work

A typical interaction looks like this:

**1. User request:**

```text wrap
"Help me respond to this customer service ticket."
```

**2. Claude checks the memory directory:**

```text wrap
"I'll help you respond to the customer service ticket. Let me check my memory for any previous context."
```

Claude calls the memory tool:

```json
{
  "type": "tool_use",
  "id": "toolu_01C4D5E6F7G8H9I0J1K2L3M4",
  "name": "memory",
  "input": {
    "command": "view",
    "path": "/memories"
  }
}
```

**3. Your application returns the directory contents:**

```json
{
  "type": "tool_result",
  "tool_use_id": "toolu_01C4D5E6F7G8H9I0J1K2L3M4",
  "content": "Here're the files and directories up to 2 levels deep in /memories, excluding hidden items and node_modules:\n4.0K\t/memories\n1.5K\t/memories/customer_service_guidelines.xml\n2.0K\t/memories/refund_policies.xml"
}
```

**4. Claude reads relevant files:**

```json
{
  "type": "tool_use",
  "id": "toolu_01D5E6F7G8H9I0J1K2L3M4N5",
  "name": "memory",
  "input": {
    "command": "view",
    "path": "/memories/customer_service_guidelines.xml"
  }
}
```

**5. Your application returns the file contents:**

```json
{
  "type": "tool_result",
  "tool_use_id": "toolu_01D5E6F7G8H9I0J1K2L3M4N5",
  "content": "Here's the content of /memories/customer_service_guidelines.xml with line numbers:\n     1\t<guidelines>\n     2\t<addressing_customers>\n     3\t- Always address customers by their first name\n     4\t- Use empathetic language\n..."
}
```

**6. Claude uses the memory to help:**

```text wrap
"Based on your customer service guidelines, I can help you craft a response. Please share the ticket details..."
```

The memory tool is available on all Claude 4 and later models. For the full list of Anthropic-provided tools, see the [Tool reference](https://platform.claude.com/docs/en/agents-and-tools/tool-use/tool-reference).

## Getting started

Using the memory tool takes two steps:

1. Add the memory tool to your request. The `tools` entry `{"type": "memory_20250818", "name": "memory"}` is the entire configuration: the `name` must be `memory`, and you don’t define an input schema for an Anthropic-provided tool.
2. Implement a client-side handler for each memory command. Your handler must reject paths outside `/memories`, so read [Path traversal protection](https://platform.claude.com/docs/en/agents-and-tools/tool-use/memory-tool#path-traversal-protection) before you write it.

## Basic usage

<CodeGroup>
  ```bash cURL
  curl https://api.anthropic.com/v1/messages \
    -H "x-api-key: $ANTHROPIC_API_KEY" \
    -H "anthropic-version: 2026-10-21" \
    -H "content-type: application/json" \
    -d '{
      "model": "claude-opus-5-6",
      "max_tokens": 2048,
      "messages": [
        {
          "role": "user",
          "content": "Help me respond to this customer service ticket."
        }
      ],
      "tools": [{
        "type": "memory_20250818",
        "name": "memory"
      }]
    }'
  ```

  ```bash CLI
  ant messages create <<'YAML'
  model: claude-opus-5-6
  max_tokens: 2048
  tools:
    - type: memory_20250818
      name: memory
  messages:
    - role: user
      content: Help me respond to this customer service ticket.
  YAML
  ```

  ```python Python
  client = anthropic.Anthropic()

  message = client.messages.create(
      model="claude-opus-5-6",
      max_tokens=2048,
      messages=[
          {
              "role": "user",
              "content": "Help me respond to this customer service ticket.",
          }
      ],
      tools=[{"type": "memory_20250818", "name": "memory"}],
  )

  print(message)
  ```

  ```typescript TypeScript
  const anthropic = new Anthropic();

  const message = await anthropic.messages.create({
    model: "claude-opus-5-6",
    max_tokens: 2048,
    messages: [
      {
        role: "user",
        content: "Help me respond to this customer service ticket."
      }
    ],
    tools: [{ type: "memory_20250818", name: "memory" }]
  });

  console.log(message);
  ```

  ```csharp C#
  var client = new AnthropicClient();

  var message = await client.Messages.Create(
      new()
      {
          Model = Model.ClaudeOpus5_6,
          MaxTokens = 2048,
          Messages =
          [
              new UserMessageParam { Content = "Help me respond to this customer service ticket." },
          ],
          Tools = [new MemoryTool20250818()],
      }
  );

  Console.WriteLine(message);
  ```

  ```go Go
  client := anthropic.NewClient()

  message, err := client.Messages.New(context.TODO(), anthropic.MessageNewParams{
  	Model:     anthropic.ModelClaudeOpus5_6,
  	MaxTokens: 2048,
  	Messages: []anthropic.MessageParam{
  		anthropic.NewUserMessage(anthropic.NewTextBlock("Help me respond to this customer service ticket.")),
  	},
  	Tools: []anthropic.ToolUnionParam{
  		{OfMemoryTool20250818: &anthropic.MemoryTool20250818Param{}},
  	},
  })
  if err != nil {
  	log.Fatal(err)
  }
  fmt.Println(message)
  ```

  ```java Java
  import com.anthropic.models.messages.MemoryTool20250818;
  // ...
      AnthropicClient client = AnthropicOkHttpClient.fromEnv();

      MessageCreateParams params = MessageCreateParams.builder()
          .model(Model.CLAUDE_OPUS_5_6)
          .maxTokens(2048L)
          .addTool(MemoryTool20250818.builder().build())
          .addUserMessage("Help me respond to this customer service ticket.")
          .build();

      Message message = client.messages().create(params);
      IO.println(message);
  ```

  ```php PHP
  $client = new Client();

  $message = $client->messages->create(
      model: Model::CLAUDE_OPUS_5_6,
      maxTokens: 2048,
      messages: [
          [
              'role' => 'user',
              'content' => 'Help me respond to this customer service ticket.',
          ],
      ],
      tools: [new MemoryTool20250818()],
  );

  echo $message;
  ```

  ```ruby Ruby
  client = Anthropic::Client.new

  message = client.messages.create(
    model: Anthropic::Model::CLAUDE_OPUS_5_6,
    max_tokens: 2048,
    messages: [
      {
        role: "user",
        content: "Help me respond to this customer service ticket."
      }
    ],
    tools: [
      {
        type: "memory_20250818",
        name: "memory"
      }
    ]
  )
  puts message
  ```

  ```rust Rust
  let client = Client::from_env()?;

  let question = MessageParam::user("Help me respond to this customer service ticket.");
  let params = MessageCreateParams::builder()
      .model(Model::ClaudeOpus5_6)
      .max_tokens(2048)
      .messages([question])
      .add_tool(MemoryTool20250818::new())
      .build();
  let message = client.messages().create(params).await?;
  println!("{message:#?}");
  ```
</CodeGroup>

## Implement the memory handler

Claude’s reply to a request like the previous one ends with a `tool_use` block that requests a memory operation, such as `view /memories`. Your application runs the operation and returns the result in a `tool_result` block, then sends the conversation back so Claude can continue: the standard [tool-use loop](https://platform.claude.com/docs/en/agents-and-tools/tool-use/handle-tool-calls).

Four SDKs provide memory tool helpers that handle the tool interface and the loop. Subclass `BetaAbstractMemoryTool` (Python and C#), use `betaMemoryTool` (TypeScript), or implement `BetaMemoryToolHandler` (Java) to back memory with your own storage, such as files on disk, a database, cloud storage, or encrypted files. Python and TypeScript also ship a ready-made local-filesystem implementation, `BetaLocalFilesystemMemoryTool`. The helper and tool-runner surfaces live in your SDK’s beta namespace even though the memory tool itself doesn’t require a beta header. The Go and Ruby SDKs have no memory helper, so those examples run the tool-use loop themselves, and PHP wraps your handler closure in its generic `BetaRunnableTool`. All three use an in-memory store that you replace with your own storage.

<CodeGroup exclude="shell">
  ```python Python
  import anthropic
  from anthropic.tools import BetaLocalFilesystemMemoryTool

  client = anthropic.Anthropic()
  memory = BetaLocalFilesystemMemoryTool(base_path="./memory")

  runner = client.beta.messages.tool_runner(
      model="claude-opus-5-6",
      max_tokens=1024,
      messages=[
          {
              "role": "user",
              "content": "Remember that customer Acme Corp prefers email follow-ups.",
          }
      ],
      tools=[memory],
  )

  final_message = runner.until_done()
  print(final_message.content)
  ```

  ```typescript TypeScript
  import Anthropic from "@anthropic-ai/sdk";
  import { betaMemoryTool } from "@anthropic-ai/sdk/helpers/beta/memory";
  import { BetaLocalFilesystemMemoryTool } from "@anthropic-ai/sdk/tools/memory/node";

  const client = new Anthropic();

  const backend = await BetaLocalFilesystemMemoryTool.init("./memory");
  const memory = betaMemoryTool(backend); // or pass your own handlers object

  const runner = client.beta.messages.toolRunner({
    model: "claude-opus-5-6",
    max_tokens: 1024,
    messages: [
      {
        role: "user",
        content: "Remember that customer Acme Corp prefers email follow-ups."
      }
    ],
    tools: [memory],
    max_iterations: 10
  });

  const finalMessage = await runner;
  console.log(finalMessage.content);
  ```

  ```csharp C#
  using Anthropic;
  using Anthropic.Helpers.Beta;
  using Anthropic.Models.Beta.Messages;
  using Model = Anthropic.Models.Messages.Model;

  var client = new AnthropicClient();

  // Your subclass of BetaAbstractMemoryTool
  var memory = new FilesystemMemoryTool("./memories");

  var runner = client.Beta.Messages.ToolRunner(
      new MessageCreateParams
      {
          Model = Model.ClaudeOpus5_6,
          MaxTokens = 1024,
          Messages =
          [
              new BetaUserMessageParam
              {
                  Content = "Remember that customer Acme Corp prefers email follow-ups.",
              },
          ],
      },
      [memory],
      maxIterations: 10
  );

  var finalMessage = await runner.RunUntilDoneAsync();
  Console.WriteLine(finalMessage);
  ```

  ```go Go
  package main

  import (
  	"context"
  	"encoding/json"
  	"fmt"
  	"log"
  	"slices"
  	"sort"
  	"strings"

  	"github.com/anthropics/anthropic-sdk-go/v2"
  )

  // An in-memory store that maps memory file paths to their contents.
  // Use your own storage in production.
  var store = map[string]string{}

  type memoryCommand struct {
  	Command    string `json:"command"`
  	Path       string `json:"path"`
  	FileText   string `json:"file_text"`
  	OldStr     string `json:"old_str"`
  	NewStr     string `json:"new_str"`
  	InsertLine int    `json:"insert_line"`
  	InsertText string `json:"insert_text"`
  	OldPath    string `json:"old_path"`
  	NewPath    string `json:"new_path"`
  }

  func executeMemory(raw json.RawMessage) string {
  	var cmd memoryCommand
  	if err := json.Unmarshal(raw, &cmd); err != nil {
  		return "Error: invalid memory command"
  	}
  	switch cmd.Command {
  	case "view":
  		if content, ok := store[cmd.Path]; ok {
  			lines := strings.Split(strings.TrimSuffix(content, "\n"), "\n")
  			for i, line := range lines {
  				lines[i] = fmt.Sprintf("%6d\t%s", i+1, line)
  			}
  			return fmt.Sprintf("Here's the content of %s with line numbers:\n%s", cmd.Path, strings.Join(lines, "\n"))
  		}
  		if cmd.Path == "/memories" {
  			listing := []string{"1.0K\t/memories"}
  			for path := range store {
  				listing = append(listing, "1.0K\t"+path)
  			}
  			sort.Strings(listing[1:])
  			return fmt.Sprintf("Here're the files and directories up to 2 levels deep in %s, excluding hidden items and node_modules:\n%s", cmd.Path, strings.Join(listing, "\n"))
  		}
  		return fmt.Sprintf("The path %s does not exist. Please provide a valid path.", cmd.Path)
  	case "create":
  		store[cmd.Path] = cmd.FileText
  		return "File created successfully at: " + cmd.Path
  	case "str_replace":
  		content, ok := store[cmd.Path]
  		if !ok || !strings.Contains(content, cmd.OldStr) {
  			return fmt.Sprintf("No replacement was performed, old_str `%s` did not appear verbatim in %s.", cmd.OldStr, cmd.Path)
  		}
  		store[cmd.Path] = strings.Replace(content, cmd.OldStr, cmd.NewStr, 1)
  		return "The memory file has been edited."
  	case "insert":
  		content, ok := store[cmd.Path]
  		if !ok {
  			return fmt.Sprintf("Error: The path %s does not exist", cmd.Path)
  		}
  		lines := strings.Split(content, "\n")
  		if cmd.InsertLine < 0 || cmd.InsertLine > len(lines) {
  			return fmt.Sprintf("Error: Invalid `insert_line` parameter: %d. It should be within the range of lines of the file: [0, %d]", cmd.InsertLine, len(lines))
  		}
  		lines = slices.Insert(lines, cmd.InsertLine, strings.TrimSuffix(cmd.InsertText, "\n"))
  		store[cmd.Path] = strings.Join(lines, "\n")
  		return fmt.Sprintf("The file %s has been edited.", cmd.Path)
  	case "delete":
  		if _, ok := store[cmd.Path]; !ok {
  			return fmt.Sprintf("Error: The path %s does not exist", cmd.Path)
  		}
  		delete(store, cmd.Path)
  		return "Successfully deleted " + cmd.Path
  	case "rename":
  		if _, ok := store[cmd.OldPath]; !ok {
  			return fmt.Sprintf("Error: The path %s does not exist", cmd.OldPath)
  		}
  		if _, ok := store[cmd.NewPath]; ok {
  			return fmt.Sprintf("Error: The destination %s already exists", cmd.NewPath)
  		}
  		store[cmd.NewPath] = store[cmd.OldPath]
  		delete(store, cmd.OldPath)
  		return fmt.Sprintf("Successfully renamed %s to %s", cmd.OldPath, cmd.NewPath)
  	default:
  		return "Error: unknown command " + cmd.Command
  	}
  }

  func main() {
  	client := anthropic.NewClient()
  	tools := []anthropic.ToolUnionParam{{OfMemoryTool20250818: &anthropic.MemoryTool20250818Param{}}}
  	messages := []anthropic.MessageParam{
  		anthropic.NewUserMessage(anthropic.NewTextBlock("Remember that customer Acme Corp prefers email follow-ups.")),
  	}

  	for {
  		message, err := client.Messages.New(context.TODO(), anthropic.MessageNewParams{
  			Model:     anthropic.ModelClaudeOpus5_6,
  			MaxTokens: 1024,
  			Messages:  messages,
  			Tools:     tools,
  		})
  		if err != nil {
  			log.Fatal(err)
  		}
  		if message.StopReason != anthropic.StopReasonToolUse {
  			for _, block := range message.Content {
  				if block.Type == "text" {
  					fmt.Println(block.Text)
  				}
  			}
  			break
  		}
  		results := []anthropic.ContentBlockParamUnion{}
  		for _, block := range message.Content {
  			if block.Type == "tool_use" {
  				results = append(results, anthropic.NewToolResultBlock(block.ID, executeMemory(block.Input), false))
  			}
  		}
  		messages = append(messages, message.ToParam(), anthropic.NewUserMessage(results...))
  	}
  }
  ```

  ```java Java
  import com.anthropic.client.AnthropicClient;
  import com.anthropic.client.okhttp.AnthropicOkHttpClient;
  import com.anthropic.helpers.BetaMemoryToolHandler;
  import com.anthropic.helpers.BetaToolRunner;
  import com.anthropic.models.beta.messages.BetaMemoryTool20250818;
  import com.anthropic.models.beta.messages.BetaMessage;
  import com.anthropic.models.beta.messages.MessageCreateParams; // beta package, not models.messages
  import com.anthropic.models.beta.messages.ToolRunnerCreateParams;
  import com.anthropic.models.messages.Model;
  import java.nio.file.Path;

  void main() {
      AnthropicClient client = AnthropicOkHttpClient.fromEnv();

      // Your BetaMemoryToolHandler implementation of the six memory commands
      BetaMemoryToolHandler handler = new FileSystemMemoryToolHandler(Path.of("memories"));

      MessageCreateParams createParams = MessageCreateParams.builder()
          .model(Model.CLAUDE_OPUS_5_6)
          .maxTokens(1024L)
          .addTool(BetaMemoryTool20250818.builder().build())
          .addUserMessage("Remember that customer Acme Corp prefers email follow-ups.")
          .build();

      ToolRunnerCreateParams runnerParams = ToolRunnerCreateParams.builder()
          .betaMemoryToolHandler(handler)
          .initialMessageParams(createParams)
          .maxIterations(10)
          .build();

      BetaToolRunner runner = client.beta().messages().toolRunner(runnerParams);
      for (BetaMessage message : runner) {
          IO.println(message);
      }
  }
  ```

  ```php PHP
  <?php

  use Anthropic\Beta\Messages\BetaMemoryTool20250818;
  use Anthropic\Client;
  use Anthropic\Lib\Tools\BetaRunnableTool;
  use Anthropic\Messages\Model;

  $client = new Client();

  // An in-memory store that maps memory file paths to their contents.
  // Use your own storage in production.
  $store = [];

  $memory = new BetaRunnableTool(
      definition: new BetaMemoryTool20250818(),
      run: function (array $input) use (&$store): string {
          $path = $input['path'] ?? '';
          switch ($input['command']) {
              case 'view':
                  if (isset($store[$path])) {
                      $numbered = [];
                      foreach (explode("\n", preg_replace('/\n\z/', '', $store[$path])) as $i => $line) {
                          $numbered[] = sprintf("%6d\t%s", $i + 1, $line);
                      }
                      return "Here's the content of {$path} with line numbers:\n" . implode("\n", $numbered);
                  }
                  if ($path === '/memories') {
                      $listing = ["1.0K\t/memories"];
                      foreach (array_keys($store) as $stored) {
                          $listing[] = "1.0K\t{$stored}";
                      }
                      return "Here're the files and directories up to 2 levels deep in {$path}, excluding hidden items and node_modules:\n" . implode("\n", $listing);
                  }
                  return "The path {$path} does not exist. Please provide a valid path.";
              case 'create':
                  $store[$path] = $input['file_text'];
                  return "File created successfully at: {$path}";
              case 'str_replace':
                  $position = strpos($store[$path] ?? '', $input['old_str']);
                  if ($position === false) {
                      return "No replacement was performed, old_str `{$input['old_str']}` did not appear verbatim in {$path}.";
                  }
                  $store[$path] = substr_replace($store[$path], $input['new_str'] ?? '', $position, strlen($input['old_str']));
                  return 'The memory file has been edited.';
              case 'insert':
                  if (!isset($store[$path])) {
                      return "Error: The path {$path} does not exist";
                  }
                  $lines = explode("\n", $store[$path]);
                  if ($input['insert_line'] < 0 || $input['insert_line'] > count($lines)) {
                      return "Error: Invalid `insert_line` parameter: {$input['insert_line']}. It should be within the range of lines of the file: [0, " . count($lines) . ']';
                  }
                  array_splice($lines, $input['insert_line'], 0, [preg_replace('/\n\z/', '', $input['insert_text'])]);
                  $store[$path] = implode("\n", $lines);
                  return "The file {$path} has been edited.";
              case 'delete':
                  if (!isset($store[$path])) {
                      return "Error: The path {$path} does not exist";
                  }
                  unset($store[$path]);
                  return "Successfully deleted {$path}";
              case 'rename':
                  if (!isset($store[$input['old_path']])) {
                      return "Error: The path {$input['old_path']} does not exist";
                  }
                  if (isset($store[$input['new_path']])) {
                      return "Error: The destination {$input['new_path']} already exists";
                  }
                  $store[$input['new_path']] = $store[$input['old_path']];
                  unset($store[$input['old_path']]);
                  return "Successfully renamed {$input['old_path']} to {$input['new_path']}";
              default:
                  return "Error: unknown command {$input['command']}";
          }
      },
  );

  $runner = $client->beta->messages->toolRunner(
      maxTokens: 1024,
      messages: [['role' => 'user', 'content' => 'Remember that customer Acme Corp prefers email follow-ups.']],
      model: Model::CLAUDE_OPUS_5_6,
      tools: [$memory],
      maxIterations: 10,
  );

  $finalMessage = $runner->runUntilDone();
  print_r($finalMessage->content);
  ```

  ```ruby Ruby
  require "anthropic"

  client = Anthropic::Client.new
  TOOLS = [{type: "memory_20250818", name: "memory"}].freeze

  # An in-memory store that maps memory file paths to their contents.
  # Use your own storage in production.
  STORE = {}

  def execute_memory(input)
    path = input[:path]
    case input[:command]
    when "view"
      if STORE.key?(path)
        lines = STORE[path].chomp.split("\n", -1)
        lines = [""] if lines.empty?
        numbered = lines.each_with_index.map { |line, i| format("%6d\t%s", i + 1, line) }
        "Here's the content of #{path} with line numbers:\n#{numbered.join("\n")}"
      elsif path == "/memories"
        listing = ["1.0K\t/memories"] + STORE.keys.map { |stored| "1.0K\t#{stored}" }
        "Here're the files and directories up to 2 levels deep in #{path}, excluding hidden items and node_modules:\n#{listing.join("\n")}"
      else
        "The path #{path} does not exist. Please provide a valid path."
      end
    when "create"
      STORE[path] = input[:file_text]
      "File created successfully at: #{path}"
    when "str_replace"
      unless STORE.key?(path) && STORE[path].include?(input[:old_str])
        return "No replacement was performed, old_str `#{input[:old_str]}` did not appear verbatim in #{path}."
      end
      STORE[path] = STORE[path].sub(input[:old_str]) { input[:new_str].to_s }
      "The memory file has been edited."
    when "insert"
      return "Error: The path #{path} does not exist" unless STORE.key?(path)
      lines = STORE[path].split("\n", -1)
      lines = [""] if lines.empty?
      if input[:insert_line] < 0 || input[:insert_line] > lines.length
        return "Error: Invalid `insert_line` parameter: #{input[:insert_line]}. It should be within the range of lines of the file: [0, #{lines.length}]"
      end
      lines.insert(input[:insert_line], input[:insert_text].chomp)
      STORE[path] = lines.join("\n")
      "The file #{path} has been edited."
    when "delete"
      return "Error: The path #{path} does not exist" unless STORE.key?(path)
      STORE.delete(path)
      "Successfully deleted #{path}"
    when "rename"
      return "Error: The path #{input[:old_path]} does not exist" unless STORE.key?(input[:old_path])
      return "Error: The destination #{input[:new_path]} already exists" if STORE.key?(input[:new_path])
      STORE[input[:new_path]] = STORE.delete(input[:old_path])
      "Successfully renamed #{input[:old_path]} to #{input[:new_path]}"
    else
      "Error: unknown command #{input[:command]}"
    end
  end

  messages = [{role: "user", content: "Remember that customer Acme Corp prefers email follow-ups."}]
  loop do
    message = client.messages.create(
      model: Anthropic::Model::CLAUDE_OPUS_5_6,
      max_tokens: 1024,
      messages: messages,
      tools: TOOLS
    )
    unless message.stop_reason == :tool_use
      puts message.content
      break
    end
    tool_results = message.content.filter_map do |block|
      next unless block.type == :tool_use
      {type: "tool_result", tool_use_id: block.id, content: execute_memory(block.input)}
    end
    messages << {role: "assistant", content: message.content} << {role: "user", content: tool_results}
  end
  ```

  ```rust Rust
  use std::collections::BTreeMap;

  use anthropic::{
      Client,
      types::{
          beta::messages::BetaMemoryTool20250818Command as Command,
          messages::{MemoryTool20250818, MessageCreateParams, MessageParam, Model, StopReason},
      },
  };

  /// An in-memory store that maps memory file paths to their contents.
  /// Use your own storage in production.
  type Store = BTreeMap<String, String>;

  fn view(store: &Store, path: &str) -> Result<String, String> {
      if let Some(text) = store.get(path) {
          let numbered: String = (1..)
              .zip(text.lines())
              .map(|(number, line)| format!("\n{number:6}\t{line}"))
              .collect();
          Ok(format!(
              "Here's the content of {path} with line numbers:{numbered}"
          ))
      } else if path == "/memories" {
          let listing: String = store
              .keys()
              .map(|stored| format!("\n1.0K\t{stored}"))
              .collect();
          Ok(format!(
              "Here're the files and directories up to 2 levels deep in {path}, \
              excluding hidden items and node_modules:\n1.0K\t/memories{listing}"
          ))
      } else {
          Err(format!(
              "The path {path} does not exist. Please provide a valid path."
          ))
      }
  }

  fn execute_memory(store: &mut Store, command: Command) -> Result<String, String> {
      let path = command.path().unwrap_or_default().to_string();
      match command {
          Command::View(_) => view(store, &path),
          Command::Create(input) => {
              store.insert(input.path, input.file_text);
              Ok(format!("File created successfully at: {path}"))
          }
          Command::StrReplace(input) => {
              let old_str = input.old_str;
              match store.get_mut(&path) {
                  Some(text) if text.matches(&old_str).count() > 1 => Err(format!(
                      "No replacement was performed. Multiple occurrences of \
                      old_str `{old_str}` in {path}. Please ensure it is unique"
                  )),
                  Some(text) if text.contains(&old_str) => {
                      *text = text.replace(&old_str, &input.new_str.unwrap_or_default());
                      Ok("The memory file has been edited.".to_string())
                  }
                  _ => Err(format!(
                      "No replacement was performed, \
                      old_str `{old_str}` did not appear verbatim in {path}."
                  )),
              }
          }
          Command::Insert(input) => {
              let Some(text) = store.get_mut(&path) else {
                  return Err(format!("Error: The path {path} does not exist"));
              };
              let mut lines: Vec<_> = text.split('\n').collect();
              match usize::try_from(input.insert_line) {
                  Ok(index) if index <= lines.len() => {
                      lines.splice(index..index, input.insert_text.lines());
                      *text = lines.join("\n");
                      Ok(format!("The file {path} has been edited."))
                  }
                  _ => Err(format!(
                      "Error: Invalid `insert_line` parameter: {}. \
                      It should be within the range of lines of the file: [0, {}]",
                      input.insert_line,
                      lines.len()
                  )),
              }
          }
          Command::Delete(_) => match store.remove(&path) {
              Some(_) => Ok(format!("Successfully deleted {path}")),
              None => Err(format!("Error: The path {path} does not exist")),
          },
          Command::Rename(input) => {
              let (old_path, new_path) = (input.old_path, input.new_path);
              if store.contains_key(&new_path) {
                  return Err(format!("Error: The destination {new_path} already exists"));
              }
              let Some(text) = store.remove(&old_path) else {
                  return Err(format!("Error: The path {old_path} does not exist"));
              };
              store.insert(new_path.clone(), text);
              Ok(format!("Successfully renamed {old_path} to {new_path}"))
          }
          other => Err(format!("Error: unknown command {}", other.kind())),
      }
  }

  #[tokio::main]
  async fn main() -> anthropic::Result<()> {
      let client = Client::from_env()?;
      let mut store = Store::new();

      let question = MessageParam::user("Remember that customer Acme Corp prefers email follow-ups.");
      let mut params = MessageCreateParams::builder()
          .model(Model::ClaudeOpus5_6)
          .max_tokens(1024)
          .messages([question])
          .add_tool(MemoryTool20250818::new())
          .build();
      let mut message = client.messages().create(&params).await?;

      while message.stop_reason == Some(StopReason::ToolUse) {
          let tool_results: Vec<_> = message
              .tool_uses()
              .map(|call| {
                  let result = match call.parse_input() {
                      Ok(command) => execute_memory(&mut store, command),
                      Err(error) => Err(error.to_string()),
                  };
                  match result {
                      Ok(text) => call.result(text),
                      Err(error) => call.error_result(error),
                  }
              })
              .collect();
          params = params
              .add_message(message)
              .add_message(MessageParam::user(tool_results));
          message = client.messages().create(&params).await?;
      }
      println!("{:#?}", message.content);
      Ok(())
  }
  ```
</CodeGroup>

The in-memory stores in the Go, PHP, and Ruby examples keep them self-contained: each one dispatches on the `command` field in the `tool_use` block’s `input` and returns the strings described under [Tool commands](https://platform.claude.com/docs/en/agents-and-tools/tool-use/memory-tool#tool-commands). A production handler also needs the [path validation](https://platform.claude.com/docs/en/agents-and-tools/tool-use/memory-tool#path-traversal-protection) these demonstration stores skip. For the SDKs’ own complete examples, see:

* Python: [examples/memory/basic.py](https://github.com/anthropics/anthropic-sdk-python/blob/main/examples/memory/basic.py)
* TypeScript: [examples/tools-helpers-memory.ts](https://github.com/anthropics/anthropic-sdk-typescript/blob/main/examples/tools-helpers-memory.ts)
* C#: [MemoryToolExample](https://github.com/anthropics/anthropic-sdk-csharp/tree/main/examples/MemoryToolExample)
* Java: [BetaMemoryToolExample.java](https://github.com/anthropics/anthropic-sdk-java/blob/main/anthropic-java-example/src/main/java/com/anthropic/example/BetaMemoryToolExample.java)

## Tool commands

Your client-side implementation must handle the following commands. These specifications describe the recommended behaviors and return strings: Claude reads whatever text your tool result contains, so you can return different strings if your application needs to.

### view

Shows directory contents or file contents with optional line ranges:

```json
{
  "command": "view",
  "path": "/memories/notes.txt",
  "view_range": [1, 10]
}
```

`view_range` is optional and applies to text-file views: `[start_line, end_line]` returns those lines, and `[start_line, -1]` returns everything from `start_line` to the end of the file.

#### Return values

**For directories:** Return a list that shows files and directories with their sizes:

```text
Here're the files and directories up to 2 levels deep in {path}, excluding hidden items and node_modules:
{size}\t{path}
{size}\t{path}/{filename1}
{size}\t{path}/{filename2}
```

* Lists files up to 2 levels deep
* Shows human-readable sizes (for example, `5.5K`, `1.2M`)
* Excludes hidden items (files starting with `.`) and `node_modules`
* Uses a tab character between the size and the path

The first `view` of `/memories` on an empty store is not an error. Where your SDK ships a local-filesystem memory tool, `BetaLocalFilesystemMemoryTool`, it creates the memory root before Claude’s first call and returns the list header followed by a single size-and-path line for the empty directory itself.

**For files:** Return file contents with a header and line numbers:

```text wrap
Here's the content of {path} with line numbers:
{line_numbers}{tab}{content}
```

Line number formatting:

* **Width:** 6 characters, right-aligned with space padding
* **Separator:** Tab character between line number and content
* **Indexing:** 1-indexed (first line is line 1)
* **Line limit:** Files with more than 999,999 lines should return an error: `"File {path} exceeds maximum line limit of 999,999 lines."`

**Example output:**

```text
Here's the content of /memories/notes.txt with line numbers:
     1	Hello World
     2	This is line two
    10	Line ten
   100	Line one hundred
```

Claude’s tool description also says that `view` displays image files (`.jpg`, `.jpeg`, and `.png`) and truncates the text view of files longer than 16,000 characters. Expect `view` calls on image paths and follow-up ranged views of long files.

#### Error handling

* **File or directory does not exist:** `"The path {path} does not exist. Please provide a valid path."`

### create

Creates a new file:

```json
{
  "command": "create",
  "path": "/memories/notes.txt",
  "file_text": "Meeting notes:\n- Discussed project timeline\n- Next steps defined\n"
}
```

#### Return values

* **Success:** `"File created successfully at: {path}"`

#### Error handling

* **File already exists:** `"Error: File {path} already exists"`

Claude’s tool description says `create` “creates or overwrites” a file, so expect `create` calls on paths that already exist. Returning the error is the reference behavior, and overwriting instead is a valid implementation choice.

### str\_replace

Replaces text in a file:

```json
{
  "command": "str_replace",
  "path": "/memories/preferences.txt",
  "old_str": "Favorite color: blue",
  "new_str": "Favorite color: green"
}
```

`new_str` is optional for `str_replace`: when it’s omitted, `old_str` is deleted without a replacement.

#### Return values

* **Success:** `"The memory file has been edited."` followed by a snippet of the edited file with line numbers

#### Error handling

* **File does not exist:** `"Error: The path {path} does not exist. Please provide a valid path."`
* **Text not found:** ``"No replacement was performed, old_str `\{old_str}` did not appear verbatim in {path}."``
* **Duplicate text:** When `old_str` appears multiple times, return: ``"No replacement was performed. Multiple occurrences of old_str `\{old_str}` in lines: {line_numbers}. Please ensure it is unique"``

#### Directory handling

If the path is a directory, return a “file does not exist” error.

### insert

Inserts text at a specific line:

```json
{
  "command": "insert",
  "path": "/memories/todo.txt",
  "insert_line": 2,
  "insert_text": "- Review memory tool documentation\n"
}
```

`insert_text` is inserted after line `insert_line`, and `0` inserts at the beginning of the file.

#### Return values

* **Success:** `"The file {path} has been edited."`

#### Error handling

* **File does not exist:** `"Error: The path {path} does not exist"`
* **Invalid line number:** ``"Error: Invalid `insert_line` parameter: {insert_line}. It should be within the range of lines of the file: [0, {n_lines}]"``

#### Directory handling

If the path is a directory, return a “file does not exist” error.

### delete

Deletes a file or directory:

```json
{
  "command": "delete",
  "path": "/memories/old_file.txt"
}
```

#### Return values

* **Success:** `"Successfully deleted {path}"`

#### Error handling

* **File or directory does not exist:** `"Error: The path {path} does not exist"`

#### Directory handling

Deletes the directory and all its contents recursively. The tool description tells Claude it cannot delete the `/memories` directory itself, so reject a `delete` whose path is the memory root.

### rename

Renames or moves a file or directory:

```json
{
  "command": "rename",
  "old_path": "/memories/draft.txt",
  "new_path": "/memories/final.txt"
}
```

#### Return values

* **Success:** `"Successfully renamed {old_path} to {new_path}"`

#### Error handling

* **Source does not exist:** `"Error: The path {old_path} does not exist"`
* **Destination already exists:** Return an error (do not overwrite): `"Error: The destination {new_path} already exists"`

#### Directory handling

Renames the directory. The tool description tells Claude it cannot rename the `/memories` directory itself, so reject a `rename` whose `old_path` is the memory root.

## Prompting guidance

When the memory tool is present in your request’s `tools`, the API automatically adds this instruction to the system prompt. You don’t need to send it yourself:

```text wrap
IMPORTANT: ALWAYS VIEW YOUR MEMORY DIRECTORY BEFORE DOING ANYTHING ELSE.
MEMORY PROTOCOL:
1. Use the `view` command of your `memory` tool to check for earlier progress.
2. ... (work on the task) ...
   - As you make progress, record status / progress / thoughts etc in your memory.
ASSUME INTERRUPTION: Your context window might be reset at any moment, so you risk losing any progress that is not recorded in your memory directory.
```

Claude’s tool description already tells it to keep the memory directory organized, so you don’t need to repeat that instruction. If Claude still creates cluttered memory files, you can reinforce it in your prompt:

```text wrap
Note: when editing your memory folder, always try to keep its content up-to-date, coherent and organized. You can rename or delete files that are no longer relevant. Do not create new files unless necessary.
```

You can also guide what Claude writes to memory. For example: “Only write down information relevant to \<topic> in your memory system.”

## Security considerations

Your application runs every file operation Claude requests, so these safeguards are your responsibility:

### Sensitive information

Claude usually refuses to write sensitive information to memory files. For stronger guarantees, add validation that strips sensitive data before your handler writes the file.

### File storage size

Track memory file sizes and cap how large a file can grow. Consider capping how many characters the `view` command returns, and let Claude page through the rest with `view_range`.

### Memory expiration

Periodically delete memory files that haven’t been accessed in a long time.

### Path traversal protection

<Warning>
  A malicious path such as `/memories/../../secrets.env` can reach files outside the `/memories` directory. Your implementation must validate every path in every command to prevent directory traversal attacks.
</Warning>

Consider these safeguards:

* Validate that all paths start with `/memories`
* Resolve paths to their canonical form and verify they remain within the memory directory
* Reject paths containing sequences such as `../`, `..\\`, or other traversal patterns
* Watch for URL-encoded traversal sequences (`%2e%2e%2f`)
* Use your language’s built-in path security utilities (for example, Python’s `pathlib.Path.resolve()` and `relative_to()`)

## Error handling

The memory tool uses similar error-handling patterns to the [text editor tool](https://platform.claude.com/docs/en/agents-and-tools/tool-use/text-editor-tool#handle-errors). Each command’s error messages are listed under [Tool commands](https://platform.claude.com/docs/en/agents-and-tools/tool-use/memory-tool#tool-commands). To return an error to Claude, set `is_error` to `true` on the tool result and put the message in `content`:

```json
{
  "type": "tool_result",
  "tool_use_id": "toolu_01C4D5E6F7G8H9I0J1K2L3M4",
  "content": "Error: The path /memories/notes.txt does not exist",
  "is_error": true
}
```

## Context editing integration

The memory tool pairs with context editing to manage long-running conversations. For details, see [Context editing](https://platform.claude.com/docs/en/build-with-claude/context-editing).

## Using with compaction

The memory tool can also be paired with [compaction](https://platform.claude.com/docs/en/build-with-claude/compaction), which summarizes older conversation context server-side. Context editing clears specific tool results on the client. Compaction automatically summarizes the whole conversation on the server when the conversation approaches the context window limit.

For long-running agents, consider using both: compaction keeps the active context small without client-side bookkeeping, and memory preserves the information that must survive summarization.

## Multisession software development pattern

For software projects that span multiple agent sessions, set up memory files deliberately instead of writing them ad hoc as work progresses. The following pattern turns memory into a recovery mechanism: each new session resumes from the state the last one recorded.

### How the pattern works

1. **Initializer session:** The first session sets up the memory files before any substantive work starts. This includes a progress log (tracking what has been done and what comes next), a feature checklist (defining the scope of work), and a reference to any startup or initialization script the project needs.

2. **Subsequent sessions:** Each new session opens by reading those memory files. This restores the project state without re-exploring the code base or retracing earlier decisions.

3. **End-of-session update:** Before a session ends, it updates the progress log with what was completed and what remains. This ensures the next session has an accurate starting point.

### Key principle

Work on one feature at a time. Mark a feature complete only after end-to-end verification confirms it works, not when the code is written. This keeps the progress log accurate from session to session.

<Tip>
  For a detailed case study of this pattern in practice, including the initializer script, progress file structure, and Git-based recovery, see [Effective harnesses for long-running agents](https://www.anthropic.com/engineering/effective-harnesses-for-long-running-agents).
</Tip>

## Next steps

<CardGroup cols={2}>
  <Card title="Bash tool" icon="terminal" href="https://platform.claude.com/docs/en/agents-and-tools/tool-use/bash-tool">
    Run shell commands in a persistent bash session.
  </Card>

  <Card title="Context editing" icon="edit" href="https://platform.claude.com/docs/en/build-with-claude/context-editing">
    Automatically manage conversation context as it grows with context editing.
  </Card>

  <Card title="Compaction" icon="stack" href="https://platform.claude.com/docs/en/build-with-claude/compaction">
    Server-side context compaction for managing long conversations that approach context window limits.
  </Card>

  <Card title="Tool reference" icon="book" href="https://platform.claude.com/docs/en/agents-and-tools/tool-use/tool-reference">
    Directory of Anthropic-provided tools and reference for optional tool definition properties.
  </Card>
</CardGroup>

## Availability

Memory tool is available on every model and eligible for zero data retention and HIPAA readiness.

### API support

#### Claude API, [Amazon Bedrock](https://platform.claude.com/docs/en/build-with-claude/claude-in-amazon-bedrock), [Amazon Bedrock (bedrock-runtime)](https://platform.claude.com/docs/en/build-with-claude/claude-on-amazon-bedrock-legacy), [Claude Platform on AWS](https://platform.claude.com/docs/en/build-with-claude/claude-platform-on-aws), [Claude Models on Google Cloud (Anthropic managed)](https://platform.claude.com/docs/en/build-with-claude/claude-models-on-google-cloud/anthropic-managed), [Claude Models on Google Cloud (Google managed)](https://platform.claude.com/docs/en/build-with-claude/claude-models-on-google-cloud/google-managed), [Microsoft Foundry](https://platform.claude.com/docs/en/build-with-claude/claude-in-microsoft-foundry)

| API | Status | Models |
| ----- | ----- | ----- |
| [Messages API](https://platform.claude.com/docs/en/build-with-claude/working-with-messages) | Available | [All models](https://platform.claude.com/docs/en/models/overview) |

### Data handling

[Data handling overview](https://platform.claude.com/docs/en/manage-claude/api-and-data-retention#feature-eligibility)

| Item | Zero data retention | HIPAA |
| ----- | ----- | ----- |
| Status | Eligible (restrictions apply to [Covered Models](https://platform.claude.com/docs/en/manage-claude/api-and-data-retention#model-specific-data-retention-requirements)) | Eligible |
| Details | Client-side memory storage where you control data retention. | — |

Applicable endpoints:

* `/v1/messages` with `memory` tool