---
title: Parallel tool use
url: https://platform.claude.com/docs/en/agents-and-tools/tool-use/parallel-tool-use
description: Enable, format, and disable parallel tool calls, with message-history guidance and troubleshooting.
featureMetadata:
  supportedModels:
    - claude-fable-5-2
    - claude-mythos-5-2
    - claude-fable-5-1
    - claude-mythos-5-1
    - claude-fable-5
    - claude-mythos-5
    - claude-mythos-preview
    - claude-opus-5-6
    - claude-opus-5-5
    - claude-opus-5
    - claude-sonnet-5-6
    - claude-sonnet-5-5
    - claude-sonnet-5
    - claude-haiku-5-5
    - claude-haiku-4-5-20251001
    - claude-opus-4-8
    - claude-opus-4-7
    - claude-opus-4-6
    - claude-sonnet-4-6
    - claude-opus-4-5-20251101
  supportedPlatforms:
    Claude API: stable
    Amazon Bedrock: stable
    Amazon Bedrock (bedrock-runtime): stable
    Claude Platform on AWS: stable
    Claude Models on Google Cloud (Anthropic managed): stable
    Claude Models on Google Cloud (Google managed): stable
    Microsoft Foundry: stable
---

By default, Claude may call multiple tools in a single response. This page covers how to run those calls, how to format the message history so parallelism keeps working, and how to disable parallel tool use when you need to. For the single-call flow, see [Handle tool calls](https://platform.claude.com/docs/en/agents-and-tools/tool-use/handle-tool-calls).

## Execution semantics

When Claude calls tools, the response has a `stop_reason` of `tool_use` and can contain several `tool_use` blocks in a single assistant turn. How you run those calls is your decision. The API doesn’t prescribe an execution order: you can run the calls concurrently (`Promise.all`, `asyncio.gather`), sequentially in the order they appear, or in any combination that suits your tools.

Choose the strategy based on what your tools do. Independent, read-only operations are usually safe to run in parallel for lower latency. Tools with side effects, shared state, or ordering requirements might be better run sequentially.

Whichever strategy you use, return one `tool_result` for each `tool_use` block, all together in the next user message. Match each result to its call with `tool_use_id`, and put every `tool_result` block before any text content in that message. See [Handle tool calls](https://platform.claude.com/docs/en/agents-and-tools/tool-use/handle-tool-calls) for the full formatting rules. If you choose not to run a particular call (for example, because you ran the batch sequentially and an earlier call failed), still return a `tool_result` for it with `is_error: true` and a brief explanation.

```json
{
  "type": "tool_result",
  "tool_use_id": "toolu_02",
  "is_error": true,
  "content": "Not executed: the preceding write_file call failed."
}
```

The [computer use tool](https://platform.claude.com/docs/en/agents-and-tools/tool-use/computer-use-tool#batch-actions) and the [browser use tool](https://platform.claude.com/docs/en/agents-and-tools/tool-use/browser-use-tool#batch-actions) are stricter. When Claude returns several of their member tool calls in one turn (a batch action), run them sequentially in the order they appear and stop at the first failure; each tool defines the exact text to return for the calls you skip.

With [async tools](https://platform.claude.com/docs/en/agents-and-tools/tool-use/async-tools), an optional feature for slow custom tools, a call’s `tool_result` block in the next user message can have `status: "running"`. Send the tool’s output in later messages.

## Test parallel tool calls

<Note>
  **Use the Tool Runner for most applications:** the SDK [Tool Runner](https://platform.claude.com/docs/en/agents-and-tools/tool-use/tool-runner) handles responses with multiple tool calls and formats the results for you, so you don’t write this handling yourself. Use the manual pattern on this page when you need direct control over how the calls run, such as custom batching, ordering, or error handling.
</Note>

The following script sends a request that should trigger parallel tool calls, verifies the response contains them, and formats the tool results so parallelism keeps working. Run it with `ANTHROPIC_API_KEY` set in your environment:

<CodeGroup exclude="shell">
  <CodeGroupItem language="cURL">
    This end-to-end test needs more logic than a single shell command. Use the [Anthropic SDK](https://platform.claude.com/docs/en/cli-sdks-libraries/overview) to run it. The request it sends is a standard tool use request with two tools defined.
  </CodeGroupItem>

  <CodeGroupItem language="CLI">
    This end-to-end test needs more logic than a single shell command. Use the [Anthropic SDK](https://platform.claude.com/docs/en/cli-sdks-libraries/overview) to run it.
  </CodeGroupItem>

  ```python Python
  client = Anthropic()

  # Define tools
  tools = [
      {
          "name": "get_weather",
          "description": "Get the current weather in a given location",
          "input_schema": {
              "type": "object",
              "properties": {
                  "location": {
                      "type": "string",
                      "description": "The city and state, e.g. San Francisco, CA",
                  }
              },
              "required": ["location"],
          },
      },
      {
          "name": "get_time",
          "description": "Get the current time in a given timezone",
          "input_schema": {
              "type": "object",
              "properties": {
                  "timezone": {
                      "type": "string",
                      "description": "The timezone, e.g. America/New_York",
                  }
              },
              "required": ["timezone"],
          },
      },
  ]

  # Test conversation with parallel tool calls
  messages = [
      {
          "role": "user",
          "content": "What's the weather in SF and NYC, and what time is it there?",
      }
  ]

  # Make initial request
  print("Requesting parallel tool calls...")
  response = client.messages.create(
      model="claude-opus-5-6", max_tokens=1024, messages=messages, tools=tools
  )

  # Check for parallel tool calls
  tool_uses = [block for block in response.content if block.type == "tool_use"]
  print(f"\n✓ Claude made {len(tool_uses)} tool calls")

  if len(tool_uses) > 1:
      print("✓ Parallel tool calls detected!")
      for tool in tool_uses:
          print(f"  - {tool.name}: {tool.input}")
  else:
      print("✗ No parallel tool calls detected")

  # Simulate tool execution and format results correctly
  tool_results = []
  for tool_use in tool_uses:
      if tool_use.name == "get_weather":
          if "San Francisco" in str(tool_use.input):
              result = "San Francisco: 68°F, partly cloudy"
          else:
              result = "New York: 45°F, clear skies"
      else:  # get_time
          if "Los_Angeles" in str(tool_use.input):
              result = "2:30 PM PST"
          else:
              result = "5:30 PM EST"

      tool_results.append(
          {"type": "tool_result", "tool_use_id": tool_use.id, "content": result}
      )

  # Continue conversation with tool results
  messages.extend(
      [
          {"role": "assistant", "content": response.content},
          {"role": "user", "content": tool_results},  # All results in one message!
      ]
  )

  # Get final response
  print("\nGetting final response...")
  final_response = client.messages.create(
      model="claude-opus-5-6", max_tokens=1024, messages=messages, tools=tools
  )

  final_text = next(
      block.text for block in final_response.content if block.type == "text"
  )
  print(f"\nClaude's response:\n{final_text}")

  # Verify formatting
  print("\n--- Verification ---")
  print(f"✓ Tool results sent in single user message: {len(tool_results)} results")
  print("✓ No text before tool results in content array")
  print("✓ Conversation formatted correctly for future parallel tool use")
  ```

  ```typescript TypeScript
  const client = new Anthropic();

  // Define tools
  const tools: Anthropic.Tool[] = [
    {
      name: "get_weather",
      description: "Get the current weather in a given location",
      input_schema: {
        type: "object" as const,
        properties: {
          location: {
            type: "string",
            description: "The city and state, e.g. San Francisco, CA"
          }
        },
        required: ["location"]
      }
    },
    {
      name: "get_time",
      description: "Get the current time in a given timezone",
      input_schema: {
        type: "object" as const,
        properties: {
          timezone: {
            type: "string",
            description: "The timezone, e.g. America/New_York"
          }
        },
        required: ["timezone"]
      }
    }
  ];

  // Make initial request
  console.log("Requesting parallel tool calls...");
  const response = await client.messages.create({
    model: "claude-opus-5-6",
    max_tokens: 1024,
    messages: [
      {
        role: "user",
        content: "What's the weather in SF and NYC, and what time is it there?"
      }
    ],
    tools: tools
  });

  // Check for parallel tool calls
  const toolUses = response.content.filter((block) => block.type === "tool_use");
  console.log(`\n✓ Claude made ${toolUses.length} tool calls`);

  if (toolUses.length > 1) {
    console.log("✓ Parallel tool calls detected!");
    for (const tool of toolUses) {
      if (tool.type === "tool_use") {
        console.log(`  - ${tool.name}: ${JSON.stringify(tool.input)}`);
      }
    }
  } else {
    console.log("✗ No parallel tool calls detected");
  }

  // Simulate tool execution and format results correctly
  const toolResults: Anthropic.ToolResultBlockParam[] = toolUses
    .filter((block) => block.type === "tool_use")
    .map((toolUse) => {
      const input = toolUse.input as Record<string, string>;
      let result: string;
      if (toolUse.name === "get_weather") {
        result = input.location?.includes("San Francisco")
          ? "San Francisco: 68F, partly cloudy"
          : "New York: 45F, clear skies";
      } else {
        result = input.timezone?.includes("Los_Angeles") ? "2:30 PM PST" : "5:30 PM EST";
      }

      return {
        type: "tool_result" as const,
        tool_use_id: toolUse.id,
        content: result
      };
    });

  // Get final response with correct formatting
  console.log("\nGetting final response...");
  const finalResponse = await client.messages.create({
    model: "claude-opus-5-6",
    max_tokens: 1024,
    messages: [
      {
        role: "user",
        content: "What's the weather in SF and NYC, and what time is it there?"
      },
      { role: "assistant", content: response.content },
      { role: "user", content: toolResults }
    ],
    tools: tools
  });

  for (const block of finalResponse.content) {
    if (block.type === "text") {
      console.log(`\nClaude's response:\n${block.text}`);
    }
  }

  // Verify formatting
  console.log("\n--- Verification ---");
  console.log(`✓ Tool results sent in single user message: ${toolResults.length} results`);
  console.log("✓ No text before tool results in content array");
  console.log("✓ Conversation formatted correctly for future parallel tool use");
  ```

  ```csharp C#
  AnthropicClient client = new();

  var tools = new List<ToolUnion>
  {
      new ToolUnion(new Tool()
      {
          Name = "get_weather",
          Description = "Get the current weather in a given location",
          InputSchema = new InputSchema()
          {
              Properties = new Dictionary<string, JsonElement>
              {
                  ["location"] = JsonSerializer.SerializeToElement(new { type = "string", description = "The city and state, e.g. San Francisco, CA" }),
              },
              Required = ["location"],
          },
      }),
      new ToolUnion(new Tool()
      {
          Name = "get_time",
          Description = "Get the current time in a given timezone",
          InputSchema = new InputSchema()
          {
              Properties = new Dictionary<string, JsonElement>
              {
                  ["timezone"] = JsonSerializer.SerializeToElement(new { type = "string", description = "The timezone, e.g. America/New_York" }),
              },
              Required = ["timezone"],
          },
      }),
  };

  Console.WriteLine("Requesting parallel tool calls...");
  var parameters = new MessageCreateParams
  {
      Model = Model.ClaudeOpus5_6,
      MaxTokens = 1024,
      Messages = [new UserMessageParam { Content = "What's the weather in SF and NYC, and what time is it there?" }],
      Tools = tools
  };

  var response = await client.Messages.Create(parameters);

  var toolUses = new List<ToolUseBlock>();
  foreach (var block in response.Content)
  {
      if (block.TryPickToolUse(out var toolUse))
      {
          toolUses.Add(toolUse);
      }
  }
  Console.WriteLine($"\n✓ Claude made {toolUses.Count} tool calls");

  if (toolUses.Count > 1)
  {
      Console.WriteLine("✓ Parallel tool calls detected!");
      foreach (var tool in toolUses)
      {
          Console.WriteLine($"  - {tool.Name}: {JsonSerializer.Serialize(tool.Input)}");
      }
  }
  else
  {
      Console.WriteLine("✗ No parallel tool calls detected");
  }

  var toolResults = new List<ContentBlockParam>();
  foreach (var toolUse in toolUses)
  {
      string result;
      if (toolUse.Name == "get_weather")
      {
          result = JsonSerializer.Serialize(toolUse.Input).Contains("San Francisco")
              ? "San Francisco: 68°F, partly cloudy"
              : "New York: 45°F, clear skies";
      }
      else
      {
          result = JsonSerializer.Serialize(toolUse.Input).Contains("Los_Angeles")
              ? "2:30 PM PST"
              : "5:30 PM EST";
      }

      toolResults.Add(new ContentBlockParam(new ToolResultBlockParam()
      {
          ToolUseID = toolUse.ID,
          Content = result,
      }));
  }

  Console.WriteLine("\nGetting final response...");
  var finalParameters = new MessageCreateParams
  {
      Model = Model.ClaudeOpus5_6,
      MaxTokens = 1024,
      Messages = [
          new UserMessageParam { Content = "What's the weather in SF and NYC, and what time is it there?" },
          new AssistantMessageParam { Content = response.Content.Select(block => new ContentBlockParam(block.Json)).ToList() },
          new UserMessageParam { Content = toolResults }
      ],
      Tools = tools
  };

  var finalResponse = await client.Messages.Create(finalParameters);
  var text = finalResponse.Content.Select(block => block.Value).OfType<TextBlock>().FirstOrDefault();
  Console.WriteLine($"\nClaude's response:\n{text?.Text}");

  Console.WriteLine("\n--- Verification ---");
  Console.WriteLine($"✓ Tool results sent in single user message: {toolResults.Count} results");
  Console.WriteLine("✓ No text before tool results in content array");
  Console.WriteLine("✓ Conversation formatted correctly for future parallel tool use");
  ```

  ```go Go
  client := anthropic.NewClient()

  tools := []anthropic.ToolUnionParam{
  	{OfTool: &anthropic.ToolParam{
  		Name:        "get_weather",
  		Description: anthropic.String("Get the current weather in a given location"),
  		InputSchema: anthropic.ToolInputSchemaParam{
  			Properties: map[string]any{
  				"location": map[string]any{
  					"type":        "string",
  					"description": "The city and state, e.g. San Francisco, CA",
  				},
  			},
  			Required: []string{"location"},
  		},
  	}},
  	{OfTool: &anthropic.ToolParam{
  		Name:        "get_time",
  		Description: anthropic.String("Get the current time in a given timezone"),
  		InputSchema: anthropic.ToolInputSchemaParam{
  			Properties: map[string]any{
  				"timezone": map[string]any{
  					"type":        "string",
  					"description": "The timezone, e.g. America/New_York",
  				},
  			},
  			Required: []string{"timezone"},
  		},
  	}},
  }

  fmt.Println("Requesting parallel tool calls...")
  response, err := client.Messages.New(context.TODO(), anthropic.MessageNewParams{
  	Model:     anthropic.ModelClaudeOpus5_6,
  	MaxTokens: 1024,
  	Messages: []anthropic.MessageParam{
  		anthropic.NewUserMessage(anthropic.NewTextBlock("What's the weather in SF and NYC, and what time is it there?")),
  	},
  	Tools: tools,
  })
  if err != nil {
  	log.Fatal(err)
  }

  // Find tool use blocks using type switch
  type toolUseInfo struct {
  	ID    string
  	Name  string
  	Input json.RawMessage
  }
  var toolUses []toolUseInfo
  for _, block := range response.Content {
  	switch variant := block.AsAny().(type) {
  	case anthropic.ToolUseBlock:
  		toolUses = append(toolUses, toolUseInfo{
  			ID:    variant.ID,
  			Name:  variant.Name,
  			Input: variant.Input,
  		})
  	}
  }

  fmt.Printf("\n✓ Claude made %d tool calls\n", len(toolUses))

  if len(toolUses) > 1 {
  	fmt.Println("✓ Parallel tool calls detected!")
  	for _, tool := range toolUses {
  		fmt.Printf("  - %s: %s\n", tool.Name, string(tool.Input))
  	}
  } else {
  	fmt.Println("✗ No parallel tool calls detected")
  }

  // Build tool results
  var toolResults []anthropic.ContentBlockParamUnion
  for _, toolUse := range toolUses {
  	var result string
  	inputStr := string(toolUse.Input)

  	if toolUse.Name == "get_weather" {
  		if strings.Contains(inputStr, "San Francisco") {
  			result = "San Francisco: 68°F, partly cloudy"
  		} else {
  			result = "New York: 45°F, clear skies"
  		}
  	} else {
  		if strings.Contains(inputStr, "Los_Angeles") {
  			result = "2:30 PM PST"
  		} else {
  			result = "5:30 PM EST"
  		}
  	}

  	toolResults = append(toolResults, anthropic.NewToolResultBlock(toolUse.ID, result, false))
  }

  fmt.Println("\nGetting final response...")
  finalResponse, err := client.Messages.New(context.TODO(), anthropic.MessageNewParams{
  	Model:     anthropic.ModelClaudeOpus5_6,
  	MaxTokens: 1024,
  	Messages: []anthropic.MessageParam{
  		anthropic.NewUserMessage(anthropic.NewTextBlock("What's the weather in SF and NYC, and what time is it there?")),
  		response.ToParam(),
  		anthropic.NewUserMessage(toolResults...),
  	},
  	Tools: tools,
  })
  if err != nil {
  	log.Fatal(err)
  }

  var finalText string
  for _, block := range finalResponse.Content {
  	if textBlock, ok := block.AsAny().(anthropic.TextBlock); ok {
  		finalText = textBlock.Text
  		break
  	}
  }

  fmt.Printf("\nClaude's response:\n%s\n", finalText)

  fmt.Println("\n--- Verification ---")
  fmt.Printf("✓ Tool results sent in single user message: %d results\n", len(toolResults))
  fmt.Println("✓ No text before tool results in content array")
  fmt.Println("✓ Conversation formatted correctly for future parallel tool use")
  ```

  ```java Java
  AnthropicClient client = AnthropicOkHttpClient.fromEnv();

  Tool weatherTool = Tool.builder()
      .name("get_weather")
      .description("Get the current weather in a given location")
      .inputSchema(InputSchema.builder()
          .properties(JsonValue.from(Map.of(
              "location", Map.of(
                  "type", "string",
                  "description", "The city and state, e.g. San Francisco, CA"
              )
          )))
          .putAdditionalProperty("required", JsonValue.from(List.of("location")))
          .build())
      .build();

  Tool timeTool = Tool.builder()
      .name("get_time")
      .description("Get the current time in a given timezone")
      .inputSchema(InputSchema.builder()
          .properties(JsonValue.from(Map.of(
              "timezone", Map.of(
                  "type", "string",
                  "description", "The timezone, e.g. America/New_York"
              )
          )))
          .putAdditionalProperty("required", JsonValue.from(List.of("timezone")))
          .build())
      .build();

  MessageCreateParams params = MessageCreateParams.builder()
      .model(Model.CLAUDE_OPUS_5_6)
      .maxTokens(1024L)
      .addTool(weatherTool)
      .addTool(timeTool)
      .addUserMessage("What's the weather in SF and NYC, and what time is it there?")
      .build();

  IO.println("Requesting parallel tool calls...");
  Message response = client.messages().create(params);

  List<ToolUseBlock> toolUses = new ArrayList<>();
  for (ContentBlock block : response.content()) {
      if (block.toolUse().isPresent()) {
          toolUses.add(block.toolUse().get());
      }
  }

  IO.println("\n✓ Claude made " + toolUses.size() + " tool calls");

  if (toolUses.size() > 1) {
      IO.println("✓ Parallel tool calls detected!");
      for (ToolUseBlock tool : toolUses) {
          IO.println("  - " + tool.name() + ": " + tool._input());
      }
  } else {
      IO.println("✗ No parallel tool calls detected");
  }

  List<ContentBlockParam> toolResults = new ArrayList<>();
  for (ToolUseBlock toolUse : toolUses) {
      String result;
      if (toolUse.name().equals("get_weather")) {
          String location = toolUse._input().toString();
          result = location.contains("San Francisco")
              ? "San Francisco: 68°F, partly cloudy"
              : "New York: 45°F, clear skies";
      } else {
          String timezone = toolUse._input().toString();
          result = timezone.contains("Los_Angeles")
              ? "2:30 PM PST"
              : "5:30 PM EST";
      }
      toolResults.add(ContentBlockParam.ofToolResult(
          ToolResultBlockParam.builder()
              .toolUseId(toolUse.id())
              .content(result)
              .build()
      ));
  }

  IO.println("\nGetting final response...");
  MessageCreateParams finalParams = MessageCreateParams.builder()
      .model(Model.CLAUDE_OPUS_5_6)
      .maxTokens(1024L)
      .addTool(weatherTool)
      .addTool(timeTool)
      .addUserMessage("What's the weather in SF and NYC, and what time is it there?")
      .addMessage(response)
      .addUserMessageOfContentBlockParams(toolResults)
      .build();

  Message finalResponse = client.messages().create(finalParams);
  finalResponse.content().stream()
      .flatMap(block -> block.text().stream())
      .forEach(textBlock -> IO.println("\nClaude's response:\n" + textBlock.text()));

  IO.println("\n--- Verification ---");
  IO.println("✓ Tool results sent in single user message: " + toolResults.size() + " results");
  IO.println("✓ No text before tool results in content array");
  IO.println("✓ Conversation formatted correctly for future parallel tool use");
  ```

  ```php PHP
  $client = new Client();

  $tools = [
      [
          'name' => 'get_weather',
          'description' => 'Get the current weather in a given location',
          'input_schema' => [
              'type' => 'object',
              'properties' => [
                  'location' => [
                      'type' => 'string',
                      'description' => 'The city and state, e.g. San Francisco, CA'
                  ]
              ],
              'required' => ['location']
          ]
      ],
      [
          'name' => 'get_time',
          'description' => 'Get the current time in a given timezone',
          'input_schema' => [
              'type' => 'object',
              'properties' => [
                  'timezone' => [
                      'type' => 'string',
                      'description' => 'The timezone, e.g. America/New_York'
                  ]
              ],
              'required' => ['timezone']
          ]
      ]
  ];

  echo "Requesting parallel tool calls...\n";
  $response = $client->messages->create(
      maxTokens: 1024,
      messages: [
          ['role' => 'user', 'content' => "What's the weather in SF and NYC, and what time is it there?"]
      ],
      model: 'claude-opus-5-6',
      tools: $tools,
  );

  $toolUses = array_filter($response->content, fn($block) => $block->type === 'tool_use');
  echo "\n✓ Claude made " . count($toolUses) . " tool calls\n";

  if (count($toolUses) > 1) {
      echo "✓ Parallel tool calls detected!\n";
      foreach ($toolUses as $tool) {
          echo "  - {$tool->name}: " . json_encode($tool->input) . "\n";
      }
  } else {
      echo "✗ No parallel tool calls detected\n";
  }

  $toolResults = [];
  foreach ($toolUses as $toolUse) {
      if ($toolUse->name === 'get_weather') {
          $result = str_contains(json_encode($toolUse->input), 'San Francisco')
              ? 'San Francisco: 68°F, partly cloudy'
              : 'New York: 45°F, clear skies';
      } else {
          $result = str_contains(json_encode($toolUse->input), 'Los_Angeles')
              ? '2:30 PM PST'
              : '5:30 PM EST';
      }

      $toolResults[] = [
          'type' => 'tool_result',
          'tool_use_id' => $toolUse->id,
          'content' => $result
      ];
  }

  echo "\nGetting final response...\n";
  $finalResponse = $client->messages->create(
      maxTokens: 1024,
      messages: [
          ['role' => 'user', 'content' => "What's the weather in SF and NYC, and what time is it there?"],
          ['role' => 'assistant', 'content' => $response->content],
          ['role' => 'user', 'content' => $toolResults]
      ],
      model: 'claude-opus-5-6',
      tools: $tools,
  );

  $textBlock = array_find($finalResponse->content, static fn ($block): bool => $block->type === 'text');
  echo "\nClaude's response:\n{$textBlock->text}\n";

  echo "\n--- Verification ---\n";
  echo '✓ Tool results sent in single user message: ' . count($toolResults) . " results\n";
  echo "✓ No text before tool results in content array\n";
  echo "✓ Conversation formatted correctly for future parallel tool use\n";
  ```

  ```ruby Ruby
  client = Anthropic::Client.new

  tools = [
    {
      name: "get_weather",
      description: "Get the current weather in a given location",
      input_schema: {
        type: "object",
        properties: {
          location: {
            type: "string",
            description: "The city and state, e.g. San Francisco, CA"
          }
        },
        required: ["location"]
      }
    },
    {
      name: "get_time",
      description: "Get the current time in a given timezone",
      input_schema: {
        type: "object",
        properties: {
          timezone: {
            type: "string",
            description: "The timezone, e.g. America/New_York"
          }
        },
        required: ["timezone"]
      }
    }
  ]

  puts "Requesting parallel tool calls..."
  response = client.messages.create(
    model: Anthropic::Model::CLAUDE_OPUS_5_6,
    max_tokens: 1024,
    messages: [
      { role: "user", content: "What's the weather in SF and NYC, and what time is it there?" }
    ],
    tools: tools
  )

  tool_uses = response.content.select { |block| block.type == :tool_use }
  puts "\n✓ Claude made #{tool_uses.length} tool calls"

  if tool_uses.length > 1
    puts "✓ Parallel tool calls detected!"
    tool_uses.each do |tool|
      puts "  - #{tool.name}: #{tool.input}"
    end
  else
    puts "✗ No parallel tool calls detected"
  end

  tool_results = tool_uses.map do |tool_use|
    result = if tool_use.name == "get_weather"
      location = tool_use.input[:location].to_s
      location.include?("San Francisco") ? "San Francisco: 68°F, partly cloudy" : "New York: 45°F, clear skies"
    else
      timezone = tool_use.input[:timezone].to_s
      timezone.include?("Los_Angeles") ? "2:30 PM PST" : "5:30 PM EST"
    end

    {
      type: "tool_result",
      tool_use_id: tool_use.id,
      content: result
    }
  end

  puts "\nGetting final response..."
  final_response = client.messages.create(
    model: Anthropic::Model::CLAUDE_OPUS_5_6,
    max_tokens: 1024,
    messages: [
      { role: "user", content: "What's the weather in SF and NYC, and what time is it there?" },
      { role: "assistant", content: response.content },
      { role: "user", content: tool_results }
    ],
    tools: tools
  )

  final_text = final_response.content.find { |block| block.type == :text }
  puts "\nClaude's response:\n#{final_text.text}"

  puts "\n--- Verification ---"
  puts "✓ Tool results sent in single user message: #{tool_results.length} results"
  puts "✓ No text before tool results in content array"
  puts "✓ Conversation formatted correctly for future parallel tool use"
  ```

  ```rust Rust
  // cargo add anthropic schemars serde --features anthropic/schemars,serde/derive
  #[derive(Deserialize, JsonSchema)]
  struct GetWeather {
      /// The city and state, e.g. San Francisco, CA
      location: String,
  }

  #[derive(Deserialize, JsonSchema)]
  struct GetTime {
      /// The timezone, e.g. America/New_York
      timezone: String,
  }

  #[tokio::main]
  async fn main() -> anthropic::Result<()> {
      let client = Client::from_env()?;

      // Define tools
      let get_weather = Tool::for_type::<GetWeather>("get_weather")
          .description("Get the current weather in a given location");

      let get_time = Tool::for_type::<GetTime>("get_time")
          .description("Get the current time in a given timezone");

      // Test conversation with parallel tool calls
      let question =
          MessageParam::user("What's the weather in SF and NYC, and what time is it there?");
      let params = MessageCreateParams::builder()
          .model(Model::ClaudeOpus5_6)
          .max_tokens(1024)
          .messages([question])
          .tools([get_weather, get_time])
          .build();

      // Make initial request
      println!("Requesting parallel tool calls...");
      let response = client.messages().create(&params).await?;

      // Check for parallel tool calls
      let call_count = response.tool_uses().count();
      println!("\n✓ Claude made {call_count} tool calls");

      if call_count > 1 {
          println!("✓ Parallel tool calls detected!");
          for call in response.tool_uses() {
              println!("  - {}: {}", call.name, call.input);
          }
      } else {
          println!("✗ No parallel tool calls detected");
      }

      // Simulate tool execution and format results correctly
      let tool_results = response
          .tool_uses()
          .map(|call| -> anthropic::Result<_> {
              let result = if call.name == "get_weather" {
                  let GetWeather { location } = call.parse_input()?;
                  if location.contains("San Francisco") {
                      "San Francisco: 68°F, partly cloudy"
                  } else {
                      "New York: 45°F, clear skies"
                  }
              } else {
                  let GetTime { timezone } = call.parse_input()?;
                  if timezone.contains("Los_Angeles") {
                      "2:30 PM PST"
                  } else {
                      "5:30 PM EST"
                  }
              };
              Ok(call.result(result))
          })
          .collect::<anthropic::Result<Vec<_>>>()?;

      // Continue conversation with tool results
      let params = params
          .add_message(response)
          .add_message(MessageParam::user(tool_results)); // All results in one message!

      // Get final response
      println!("\nGetting final response...");
      let final_response = client.messages().create(params).await?;
      println!("\nClaude's response:\n{}", final_response.text());

      // Verify formatting
      println!("\n--- Verification ---");
      println!("✓ Tool results sent in single user message: {call_count} results");
      println!("✓ No text before tool results in content array");
      println!("✓ Conversation formatted correctly for future parallel tool use");
      Ok(())
  }
  ```
</CodeGroup>

The summary lines at the end restate the two formatting rules that keep parallelism working: every tool result returns in a single user message, and no text content appears before the tool results in that message.

## Maximizing parallel tool use

Claude 4 and later models make parallel tool calls by default when a request benefits from multiple tools. For all models, you can increase the likelihood of parallel tool calls with targeted prompting:

<AccordionGroup>
  <Accordion title="System prompts for parallel tool use">
    For Claude 4 and later models, add this to your system prompt:

    ```text wrap
    For maximum efficiency, whenever you need to perform multiple independent operations, invoke all relevant tools simultaneously rather than sequentially.
    ```

    For even stronger parallel tool use (recommended if the default isn’t sufficient), use:

    ```text wrap
    <use_parallel_tool_calls>
    For maximum efficiency, whenever you perform multiple independent operations, invoke all relevant tools simultaneously rather than sequentially. Prioritize calling tools in parallel whenever possible. For example, when reading 3 files, run 3 tool calls in parallel to read all 3 files into context at the same time. When running multiple read-only commands like `ls` or `list_dir`, always run all of the commands in parallel. Err on the side of maximizing parallel tool calls rather than running too many tools sequentially.
    </use_parallel_tool_calls>
    ```
  </Accordion>

  <Accordion title="User message prompting">
    You can also encourage parallel tool use within specific user messages:

    ```text wrap
    Instead of:
    "What's the weather in Paris? Also check London."

    Use:
    "Check the weather in Paris and London simultaneously."

    Or be explicit:
    "Please use parallel tool calls to get the weather for Paris, London, and Tokyo at the same time."
    ```
  </Accordion>
</AccordionGroup>

<Note>
  **Claude Fable 5.1 in long agent loops**

  Claude Fable 5.1 may issue fewer parallel tool calls than earlier models, most noticeably in long agent loops where the next reads are only implied (custom coding agents, bash and text editor harnesses, computer use). Standard function calling is unaffected. For the batching instruction to add and where to put it, see [Batch independent tool calls in agent loops](https://platform.claude.com/docs/en/build-with-claude/prompt-engineering/prompting-claude-fable-5-1#batch-independent-tool-calls-in-agent-loops).
</Note>

## Disable parallel tool use

Parallel tool use is on by default. To turn it off, set `disable_parallel_tool_use: true` inside the [`tool_choice`](https://platform.claude.com/docs/en/agents-and-tools/tool-use/define-tools#forcing-tool-use) object. It is not a top-level request parameter. The effect depends on the `tool_choice` type.

### At most one tool call

When the `tool_choice` type is `auto` (the default), setting `disable_parallel_tool_use: true` means Claude calls at most one tool in each response. Claude can still answer in plain text without calling any tool. The highlighted lines are the only change from a standard tool use request:

<CodeGroup>
  ```bash cURL
  curl https://api.anthropic.com/v1/messages \
    -H "content-type: application/json" \
    -H "x-api-key: $ANTHROPIC_API_KEY" \
    -H "anthropic-version: 2026-10-21" \
    -d '{
      "model": "claude-opus-5-6",
      "max_tokens": 1024,
      "tools": [{
        "name": "get_weather",
        "description": "Get the current weather in a given location",
        "input_schema": {
          "type": "object",
          "properties": {
            "location": {
              "type": "string",
              "description": "The city and state, e.g. San Francisco, CA"
            }
          },
          "required": ["location"]
        }
      }],
      "tool_choice": {"type": "auto", "disable_parallel_tool_use": true},
      "messages": [
        {"role": "user", "content": "What is the weather in San Francisco and New York?"}
      ]
    }'
  ```

  ```bash CLI
  ant messages create <<'YAML'
  model: claude-opus-5-6
  max_tokens: 1024
  tools:
    - name: get_weather
      description: Get the current weather in a given location
      input_schema:
        type: object
        properties:
          location:
            type: string
            description: The city and state, e.g. San Francisco, CA
        required: [location]
  tool_choice:
    type: auto
    disable_parallel_tool_use: true
  messages:
    - role: user
      content: What is the weather in San Francisco and New York?
  YAML
  ```

  ```python Python
  client = Anthropic()

  response = client.messages.create(
      model="claude-opus-5-6",
      max_tokens=1024,
      tools=[
          {
              "name": "get_weather",
              "description": "Get the current weather in a given location",
              "input_schema": {
                  "type": "object",
                  "properties": {
                      "location": {
                          "type": "string",
                          "description": "The city and state, e.g. San Francisco, CA",
                      }
                  },
                  "required": ["location"],
              },
          }
      ],
      tool_choice={"type": "auto", "disable_parallel_tool_use": True},
      messages=[
          {
              "role": "user",
              "content": "What is the weather in San Francisco and New York?",
          }
      ],
  )
  print(response.content)
  ```

  ```typescript TypeScript
  const client = new Anthropic();

  const response = await client.messages.create({
    model: "claude-opus-5-6",
    max_tokens: 1024,
    tools: [
      {
        name: "get_weather",
        description: "Get the current weather in a given location",
        input_schema: {
          type: "object",
          properties: {
            location: {
              type: "string",
              description: "The city and state, e.g. San Francisco, CA"
            }
          },
          required: ["location"]
        }
      }
    ],
    tool_choice: { type: "auto", disable_parallel_tool_use: true },
    messages: [{ role: "user", content: "What is the weather in San Francisco and New York?" }]
  });
  console.log(response.content);
  ```

  ```csharp C#
  AnthropicClient client = new();

  var parameters = new MessageCreateParams
  {
      Model = Model.ClaudeOpus5_6,
      MaxTokens = 1024,
      Tools = [
          new ToolUnion(new Tool()
          {
              Name = "get_weather",
              Description = "Get the current weather in a given location",
              InputSchema = new InputSchema()
              {
                  Properties = new Dictionary<string, JsonElement>
                  {
                      ["location"] = JsonSerializer.SerializeToElement(new { type = "string", description = "The city and state, e.g. San Francisco, CA" }),
                  },
                  Required = ["location"],
              },
          }),
      ],
      ToolChoice = new ToolChoiceAuto { DisableParallelToolUse = true },
      Messages = [new UserMessageParam { Content = "What is the weather in San Francisco and New York?" }]
  };

  var response = await client.Messages.Create(parameters);
  Console.WriteLine(response);
  ```

  ```go Go
  client := anthropic.NewClient()

  response, err := client.Messages.New(context.TODO(), anthropic.MessageNewParams{
  	Model:     anthropic.ModelClaudeOpus5_6,
  	MaxTokens: 1024,
  	Tools: []anthropic.ToolUnionParam{
  		{OfTool: &anthropic.ToolParam{
  			Name:        "get_weather",
  			Description: anthropic.String("Get the current weather in a given location"),
  			InputSchema: anthropic.ToolInputSchemaParam{
  				Properties: map[string]any{
  					"location": map[string]any{
  						"type":        "string",
  						"description": "The city and state, e.g. San Francisco, CA",
  					},
  				},
  				Required: []string{"location"},
  			},
  		}},
  	},
  	ToolChoice: anthropic.ToolChoiceUnionParam{
  		OfAuto: &anthropic.ToolChoiceAutoParam{
  			DisableParallelToolUse: anthropic.Bool(true),
  		},
  	},
  	Messages: []anthropic.MessageParam{
  		anthropic.NewUserMessage(anthropic.NewTextBlock("What is the weather in San Francisco and New York?")),
  	},
  })
  if err != nil {
  	log.Fatal(err)
  }
  fmt.Println(response.Content)
  ```

  ```java Java
  AnthropicClient client = AnthropicOkHttpClient.fromEnv();

  InputSchema schema = InputSchema.builder()
      .properties(
          JsonValue.from(
              Map.of(
                  "location", Map.of(
                      "type", "string",
                      "description", "The city and state, e.g. San Francisco, CA"
                  )
              )
          )
      )
      .putAdditionalProperty("required", JsonValue.from(List.of("location")))
      .build();

  MessageCreateParams params = MessageCreateParams.builder()
      .model(Model.CLAUDE_OPUS_5_6)
      .maxTokens(1024L)
      .addTool(
          Tool.builder()
              .name("get_weather")
              .description("Get the current weather in a given location")
              .inputSchema(schema)
              .build()
      )
      .toolChoice(ToolChoiceAuto.builder()
          .disableParallelToolUse(true)
          .build())
      .addUserMessage("What is the weather in San Francisco and New York?")
      .build();

  Message response = client.messages().create(params);
  IO.println(response.content());
  ```

  ```php PHP
  $client = new Client();

  $response = $client->messages->create(
      maxTokens: 1024,
      messages: [
          ['role' => 'user', 'content' => 'What is the weather in San Francisco and New York?']
      ],
      model: Model::CLAUDE_OPUS_5_6,
      toolChoice: ['type' => 'auto', 'disableParallelToolUse' => true],
      tools: [
          [
              'name' => 'get_weather',
              'description' => 'Get the current weather in a given location',
              'input_schema' => [
                  'type' => 'object',
                  'properties' => [
                      'location' => [
                          'type' => 'string',
                          'description' => 'The city and state, e.g. San Francisco, CA'
                      ]
                  ],
                  'required' => ['location']
              ]
          ]
      ],
  );

  echo $response;
  ```

  ```ruby Ruby
  client = Anthropic::Client.new

  response = client.messages.create(
    model: Anthropic::Model::CLAUDE_OPUS_5_6,
    max_tokens: 1024,
    tools: [
      {
        name: "get_weather",
        description: "Get the current weather in a given location",
        input_schema: {
          type: "object",
          properties: {
            location: {
              type: "string",
              description: "The city and state, e.g. San Francisco, CA"
            }
          },
          required: ["location"]
        }
      }
    ],
    tool_choice: { type: "auto", disable_parallel_tool_use: true },
    messages: [
      { role: "user", content: "What is the weather in San Francisco and New York?" }
    ]
  )
  puts response.content
  ```

  ```rust Rust
  // cargo add anthropic schemars --features anthropic/schemars
  #[derive(JsonSchema)]
  struct GetWeather {
      /// The city and state, e.g. San Francisco, CA
      location: String,
  }

  #[tokio::main]
  async fn main() -> anthropic::Result<()> {
      let client = Client::from_env()?;

      let get_weather = Tool::for_type::<GetWeather>("get_weather")
          .description("Get the current weather in a given location");

      let question = MessageParam::user("What is the weather in San Francisco and New York?");
      let params = MessageCreateParams::builder()
          .model(Model::ClaudeOpus5_6)
          .max_tokens(1024)
          .messages([question])
          .add_tool(get_weather)
          .tool_choice(ToolChoiceAuto::new().disable_parallel_tool_use(true))
          .build();
      let response = client.messages().create(params).await?;
      println!("{:#?}", response.content);
      Ok(())
  }
  ```
</CodeGroup>

### Exactly one tool call

When the `tool_choice` type is `any` or `tool`, setting `disable_parallel_tool_use` (java, php: `disableParallelToolUse`; csharp, go: `DisableParallelToolUse`) to `true` means Claude calls exactly one tool. [Models without forced tool use](https://platform.claude.com/docs/en/agents-and-tools/tool-use/define-tools#forcing-tool-use) return a 400 error for these types. On those models, allow [at most one tool call](https://platform.claude.com/docs/en/agents-and-tools/tool-use/parallel-tool-use#at-most-one-tool-call) instead.

The following example uses `any` on Claude Opus 5, which supports forced tool use:

<CodeGroup>
  ```bash cURL
  curl https://api.anthropic.com/v1/messages \
    -H "content-type: application/json" \
    -H "x-api-key: $ANTHROPIC_API_KEY" \
    -H "anthropic-version: 2026-10-21" \
    -d '{
      "model": "claude-opus-5",
      "max_tokens": 1024,
      "tools": [{
        "name": "get_weather",
        "description": "Get the current weather in a given location",
        "input_schema": {
          "type": "object",
          "properties": {
            "location": {
              "type": "string",
              "description": "The city and state, e.g. San Francisco, CA"
            }
          },
          "required": ["location"]
        }
      }],
      "tool_choice": {"type": "any", "disable_parallel_tool_use": true},
      "messages": [
        {"role": "user", "content": "What is the weather in San Francisco and New York?"}
      ]
    }'
  ```

  ```bash CLI
  ant messages create <<'YAML'
  model: claude-opus-5
  max_tokens: 1024
  tools:
    - name: get_weather
      description: Get the current weather in a given location
      input_schema:
        type: object
        properties:
          location:
            type: string
            description: The city and state, e.g. San Francisco, CA
        required: [location]
  tool_choice:
    type: any
    disable_parallel_tool_use: true
  messages:
    - role: user
      content: What is the weather in San Francisco and New York?
  YAML
  ```

  ```python Python
  client = Anthropic()

  response = client.messages.create(
      model="claude-opus-5",
      max_tokens=1024,
      tools=[
          {
              "name": "get_weather",
              "description": "Get the current weather in a given location",
              "input_schema": {
                  "type": "object",
                  "properties": {
                      "location": {
                          "type": "string",
                          "description": "The city and state, e.g. San Francisco, CA",
                      }
                  },
                  "required": ["location"],
              },
          }
      ],
      tool_choice={"type": "any", "disable_parallel_tool_use": True},
      messages=[
          {
              "role": "user",
              "content": "What is the weather in San Francisco and New York?",
          }
      ],
  )
  print(response.content)
  ```

  ```typescript TypeScript
  const client = new Anthropic();

  const response = await client.messages.create({
    model: "claude-opus-5",
    max_tokens: 1024,
    tools: [
      {
        name: "get_weather",
        description: "Get the current weather in a given location",
        input_schema: {
          type: "object",
          properties: {
            location: {
              type: "string",
              description: "The city and state, e.g. San Francisco, CA"
            }
          },
          required: ["location"]
        }
      }
    ],
    tool_choice: { type: "any", disable_parallel_tool_use: true },
    messages: [{ role: "user", content: "What is the weather in San Francisco and New York?" }]
  });
  console.log(response.content);
  ```

  ```csharp C#
  AnthropicClient client = new();

  var parameters = new MessageCreateParams
  {
      Model = Model.ClaudeOpus5,
      MaxTokens = 1024,
      Tools = [
          new ToolUnion(new Tool()
          {
              Name = "get_weather",
              Description = "Get the current weather in a given location",
              InputSchema = new InputSchema()
              {
                  Properties = new Dictionary<string, JsonElement>
                  {
                      ["location"] = JsonSerializer.SerializeToElement(new { type = "string", description = "The city and state, e.g. San Francisco, CA" }),
                  },
                  Required = ["location"],
              },
          }),
      ],
      ToolChoice = new ToolChoiceAny { DisableParallelToolUse = true },
      Messages = [new UserMessageParam { Content = "What is the weather in San Francisco and New York?" }]
  };

  var response = await client.Messages.Create(parameters);
  Console.WriteLine(response);
  ```

  ```go Go
  client := anthropic.NewClient()

  response, err := client.Messages.New(context.TODO(), anthropic.MessageNewParams{
  	Model:     anthropic.ModelClaudeOpus5,
  	MaxTokens: 1024,
  	Tools: []anthropic.ToolUnionParam{
  		{OfTool: &anthropic.ToolParam{
  			Name:        "get_weather",
  			Description: anthropic.String("Get the current weather in a given location"),
  			InputSchema: anthropic.ToolInputSchemaParam{
  				Properties: map[string]any{
  					"location": map[string]any{
  						"type":        "string",
  						"description": "The city and state, e.g. San Francisco, CA",
  					},
  				},
  				Required: []string{"location"},
  			},
  		}},
  	},
  	ToolChoice: anthropic.ToolChoiceUnionParam{
  		OfAny: &anthropic.ToolChoiceAnyParam{
  			DisableParallelToolUse: anthropic.Bool(true),
  		},
  	},
  	Messages: []anthropic.MessageParam{
  		anthropic.NewUserMessage(anthropic.NewTextBlock("What is the weather in San Francisco and New York?")),
  	},
  })
  if err != nil {
  	log.Fatal(err)
  }
  fmt.Println(response.Content)
  ```

  ```java Java
  AnthropicClient client = AnthropicOkHttpClient.fromEnv();

  InputSchema schema = InputSchema.builder()
      .properties(
          JsonValue.from(
              Map.of(
                  "location", Map.of(
                      "type", "string",
                      "description", "The city and state, e.g. San Francisco, CA"
                  )
              )
          )
      )
      .putAdditionalProperty("required", JsonValue.from(List.of("location")))
      .build();

  MessageCreateParams params = MessageCreateParams.builder()
      .model(Model.CLAUDE_OPUS_5)
      .maxTokens(1024L)
      .addTool(
          Tool.builder()
              .name("get_weather")
              .description("Get the current weather in a given location")
              .inputSchema(schema)
              .build()
      )
      .toolChoice(ToolChoiceAny.builder()
          .disableParallelToolUse(true)
          .build())
      .addUserMessage("What is the weather in San Francisco and New York?")
      .build();

  Message response = client.messages().create(params);
  IO.println(response.content());
  ```

  ```php PHP
  $client = new Client();

  $response = $client->messages->create(
      maxTokens: 1024,
      messages: [
          ['role' => 'user', 'content' => 'What is the weather in San Francisco and New York?']
      ],
      model: Model::CLAUDE_OPUS_5,
      toolChoice: ['type' => 'any', 'disableParallelToolUse' => true],
      tools: [
          [
              'name' => 'get_weather',
              'description' => 'Get the current weather in a given location',
              'input_schema' => [
                  'type' => 'object',
                  'properties' => [
                      'location' => [
                          'type' => 'string',
                          'description' => 'The city and state, e.g. San Francisco, CA'
                      ]
                  ],
                  'required' => ['location']
              ]
          ]
      ],
  );

  echo $response;
  ```

  ```ruby Ruby
  client = Anthropic::Client.new

  response = client.messages.create(
    model: Anthropic::Model::CLAUDE_OPUS_5,
    max_tokens: 1024,
    tools: [
      {
        name: "get_weather",
        description: "Get the current weather in a given location",
        input_schema: {
          type: "object",
          properties: {
            location: {
              type: "string",
              description: "The city and state, e.g. San Francisco, CA"
            }
          },
          required: ["location"]
        }
      }
    ],
    tool_choice: { type: "any", disable_parallel_tool_use: true },
    messages: [
      { role: "user", content: "What is the weather in San Francisco and New York?" }
    ]
  )
  puts response.content
  ```

  ```rust Rust
  // cargo add anthropic schemars --features anthropic/schemars
  #[derive(JsonSchema)]
  struct GetWeather {
      /// The city and state, e.g. San Francisco, CA
      location: String,
  }

  #[tokio::main]
  async fn main() -> anthropic::Result<()> {
      let client = Client::from_env()?;

      let get_weather = Tool::for_type::<GetWeather>("get_weather")
          .description("Get the current weather in a given location");

      let question = MessageParam::user("What is the weather in San Francisco and New York?");
      let params = MessageCreateParams::builder()
          .model(Model::ClaudeOpus5)
          .max_tokens(1024)
          .messages([question])
          .add_tool(get_weather)
          .tool_choice(ToolChoiceAny::new().disable_parallel_tool_use(true))
          .build();
      let response = client.messages().create(params).await?;
      println!("{:#?}", response.content);
      Ok(())
  }
  ```
</CodeGroup>

## Troubleshooting

If Claude isn’t making parallel tool calls when expected, check these common issues:

**1. Incorrect tool result formatting**

The most common issue is formatting tool results incorrectly in the conversation history. This “teaches” Claude to avoid parallel calls.

Specifically for parallel tool use:

* **Wrong:** a separate user message for each tool result
* **Correct:** all tool results together in a single user message

With [async tools](https://platform.claude.com/docs/en/agents-and-tools/tool-use/async-tools), this rule applies to each call’s first `tool_result` block. The later blocks of a running call go in later messages.

```json
// Wrong: separate user messages reduce parallel tool use
[
  {"role": "assistant", "content": [tool_use_1, tool_use_2]},
  {"role": "user", "content": [tool_result_1]},
  {"role": "user", "content": [tool_result_2]}  // Separate message
]

// Correct: one user message with all results maintains parallel tool use
[
  {"role": "assistant", "content": [tool_use_1, tool_use_2]},
  {"role": "user", "content": [tool_result_1, tool_result_2]}  // Single message
]
```

See [Handle tool calls](https://platform.claude.com/docs/en/agents-and-tools/tool-use/handle-tool-calls) for other formatting rules.

**2. Weak prompting**

Default prompting might not be sufficient. Use the stronger system prompt from [Maximizing parallel tool use](https://platform.claude.com/docs/en/agents-and-tools/tool-use/parallel-tool-use#maximizing-parallel-tool-use).

**3. Measuring parallel tool usage**

To verify parallel tool calls are working:

<CodeGroup exclude="shell">
  <CodeGroupItem language="cURL">
    To measure parallel tool use, your code analyzes the responses that it already collected. This needs more logic than a single shell command. Use the [Anthropic SDK](https://platform.claude.com/docs/en/cli-sdks-libraries/overview) for this.
  </CodeGroupItem>

  <CodeGroupItem language="CLI">
    To measure parallel tool use, your code analyzes the responses that it already collected. This needs more logic than a single shell command. Use the [Anthropic SDK](https://platform.claude.com/docs/en/cli-sdks-libraries/overview) for this.
  </CodeGroupItem>

  ```python Python
  messages = []  # Message objects returned by client.messages.create across your run

  tool_call_messages = [
      msg for msg in messages if any(block.type == "tool_use" for block in msg.content)
  ]
  total_tool_calls = sum(
      len([block for block in msg.content if block.type == "tool_use"])
      for msg in tool_call_messages
  )
  avg_tools_per_message = (
      total_tool_calls / len(tool_call_messages) if tool_call_messages else 0.0
  )
  print(f"Average tools per message: {avg_tools_per_message}")
  # Should be > 1.0 if parallel calls are working
  ```

  ```typescript TypeScript
  const messages: Anthropic.Message[] = []; // Message objects returned by client.messages.create across your run

  const toolCallMessages = messages.filter((message) =>
    message.content.some((block) => block.type === "tool_use")
  );
  const totalToolCalls = toolCallMessages.reduce(
    (sum, message) => sum + message.content.filter((block) => block.type === "tool_use").length,
    0
  );
  const avgToolsPerMessage =
    toolCallMessages.length > 0 ? totalToolCalls / toolCallMessages.length : 0;
  console.log(`Average tools per message: ${avgToolsPerMessage}`);
  // Should be > 1.0 if parallel calls are working
  ```

  ```csharp C#
  List<Message> messages = []; // Message objects returned by client.Messages.Create across your run

  var toolCallMessages = messages
      .Where(message => message.Content.Any(block => block.TryPickToolUse(out _)))
      .ToList();
  var totalToolCalls = toolCallMessages
      .Sum(message => message.Content.Count(block => block.TryPickToolUse(out _)));
  var avgToolsPerMessage = toolCallMessages.Count > 0 ? (double)totalToolCalls / toolCallMessages.Count : 0.0;
  Console.WriteLine($"Average tools per message: {avgToolsPerMessage}");
  // Should be > 1.0 if parallel calls are working
  ```

  ```go Go
  var messages []anthropic.Message // Message values returned by client.Messages.New across your run

  toolCallMessageCount := 0
  totalToolCalls := 0
  for _, message := range messages {
  	callsInMessage := 0
  	for _, block := range message.Content {
  		if block.Type == "tool_use" {
  			callsInMessage++
  		}
  	}
  	if callsInMessage > 0 {
  		toolCallMessageCount++
  		totalToolCalls += callsInMessage
  	}
  }

  avgToolsPerMessage := 0.0
  if toolCallMessageCount > 0 {
  	avgToolsPerMessage = float64(totalToolCalls) / float64(toolCallMessageCount)
  }
  fmt.Println("Average tools per message:", avgToolsPerMessage)
  // Should be > 1.0 if parallel calls are working
  ```

  ```java Java
  List<Message> messages = List.of(); // Message objects returned by client.messages().create() across your run

  List<Message> toolCallMessages = messages.stream()
      .filter(message -> message.content().stream().anyMatch(ContentBlock::isToolUse))
      .toList();
  long totalToolCalls = toolCallMessages.stream()
      .mapToLong(message -> message.content().stream().filter(ContentBlock::isToolUse).count())
      .sum();
  double avgToolsPerMessage = toolCallMessages.isEmpty() ? 0.0 : (double) totalToolCalls / toolCallMessages.size();
  IO.println("Average tools per message: " + avgToolsPerMessage);
  // Should be > 1.0 if parallel calls are working
  ```

  ```php PHP
  // $messages: Message objects returned by $client->messages->create() across your run
  $messages = [];

  $toolCallMessages = array_values(array_filter(
      $messages,
      fn ($message) => count(array_filter($message->content, fn ($block) => $block->type === 'tool_use')) > 0
  ));
  $totalToolCalls = array_sum(array_map(
      fn ($message) => count(array_filter($message->content, fn ($block) => $block->type === 'tool_use')),
      $toolCallMessages
  ));
  $avgToolsPerMessage = count($toolCallMessages) > 0 ? $totalToolCalls / count($toolCallMessages) : 0.0;
  echo "Average tools per message: {$avgToolsPerMessage}\n";
  // Should be > 1.0 if parallel calls are working
  ```

  ```ruby Ruby
  messages = [] # Message objects returned by client.messages.create across your run

  tool_call_messages = messages.select { |message| message.content.any? { |block| block.type == :tool_use } }
  total_tool_calls = tool_call_messages.sum { |message| message.content.count { |block| block.type == :tool_use } }
  avg_tools_per_message = tool_call_messages.empty? ? 0.0 : total_tool_calls.to_f / tool_call_messages.size
  puts "Average tools per message: #{avg_tools_per_message}"
  # Should be > 1.0 if parallel calls are working
  ```

  ```rust Rust
  // Messages returned by client.messages().create() across your run
  let messages: Vec<Message> = Vec::new();

  let calls_per_message: Vec<_> = messages
      .iter()
      .map(|message| message.tool_uses().count())
      .filter(|&count| count > 0)
      .collect();
  let total_tool_calls: usize = calls_per_message.iter().sum();
  let average = total_tool_calls as f64 / calls_per_message.len().max(1) as f64;
  println!("Average tools per message: {average}");
  // Should be > 1.0 if parallel calls are working
  ```
</CodeGroup>

**4. Calls in a batch appear to depend on each other**

Execution order is your choice. If your tools have ordering dependencies, running the batch sequentially and stopping on the first failure is a valid strategy (and the required one for the [computer use](https://platform.claude.com/docs/en/agents-and-tools/tool-use/computer-use-tool#batch-actions) and [browser use](https://platform.claude.com/docs/en/agents-and-tools/tool-use/browser-use-tool#batch-actions) tools): return `is_error: true` for any call you didn’t run. If you run in parallel and a call fails because its prerequisite hadn’t completed, return `is_error: true` with the natural error message. Claude will reissue the call on the next turn. To reduce dependent calls appearing together, add this to your system prompt: “Only batch tool calls that are independent of each other.”

## Next steps

<CardGroup cols={3}>
  <Card title="Tool runner (SDK)" icon="wrench" href="https://platform.claude.com/docs/en/agents-and-tools/tool-use/tool-runner">
    Use the SDK’s tool runner abstraction to handle the agentic loop, error wrapping, and type safety automatically.
  </Card>

  <Card title="Handle tool calls" icon="arrows-left-right" href="https://platform.claude.com/docs/en/agents-and-tools/tool-use/handle-tool-calls">
    Parse `tool_use` blocks, format `tool_result` responses, and handle errors with `is_error`.
  </Card>

  <Card title="Define tools" icon="hammer" href="https://platform.claude.com/docs/en/agents-and-tools/tool-use/define-tools">
    Specify tool schemas, write effective descriptions, and control when Claude calls your tools.
  </Card>
</CardGroup>

## Availability

Parallel tool use is available or in beta, depending on the API.

### API support

* **[Messages API](https://platform.claude.com/docs/en/build-with-claude/working-with-messages)**: On by default. To turn it off, set `disable_parallel_tool_use: true` inside `tool_choice`.
* **[Managed Agents](https://platform.claude.com/docs/en/managed-agents/overview)**: Always on.

#### Claude API, [Claude Platform on AWS](https://platform.claude.com/docs/en/build-with-claude/claude-platform-on-aws), [Claude Models on Google Cloud (Anthropic managed)](https://platform.claude.com/docs/en/build-with-claude/claude-models-on-google-cloud/anthropic-managed)

| API | Status | Models |
| ----- | ----- | ----- |
| [Messages API](https://platform.claude.com/docs/en/build-with-claude/working-with-messages) | Available | [All models](https://platform.claude.com/docs/en/models/overview) |
| [Managed Agents](https://platform.claude.com/docs/en/managed-agents/overview) | Beta | All models |

#### [Amazon Bedrock](https://platform.claude.com/docs/en/build-with-claude/claude-in-amazon-bedrock), [Amazon Bedrock (bedrock-runtime)](https://platform.claude.com/docs/en/build-with-claude/claude-on-amazon-bedrock-legacy), [Claude Models on Google Cloud (Google managed)](https://platform.claude.com/docs/en/build-with-claude/claude-models-on-google-cloud/google-managed), [Microsoft Foundry](https://platform.claude.com/docs/en/build-with-claude/claude-in-microsoft-foundry)

| API | Status | Models |
| ----- | ----- | ----- |
| [Messages API](https://platform.claude.com/docs/en/build-with-claude/working-with-messages) | Available | All models |