---
title: Server tools
url: https://platform.claude.com/docs/en/agents-and-tools/tool-use/server-tools
description: "Work with tools that Anthropic runs: server_tool_use blocks, pause_turn continuation, mixed server and client tool turns, and domain filtering."
---

Server-executed tools share these mechanics: the `server_tool_use` block, `pause_turn` continuation, turns that mix server and client tools, Zero Data Retention (ZDR) eligibility, and domain filtering. For individual tools, see the [Tool reference](https://platform.claude.com/docs/en/agents-and-tools/tool-use/tool-reference).

## The server\_tool\_use block

The `server_tool_use` block appears in Claude’s response when a server-executed tool runs. Its `id` field uses the `srvtoolu_` prefix to distinguish it from client tool calls:

```json
{
  "type": "server_tool_use",
  "id": "srvtoolu_01A2B3C4D5E6F7G8H9",
  "name": "web_search",
  "input": { "query": "latest quantum computing breakthroughs" }
}
```

The API runs the tool internally. You see the call and its result in the response, but you don’t handle execution. Unlike client `tool_use` blocks, you don’t need to respond with a `tool_result`. The tool’s result block (for example, `web_search_tool_result` for web search) follows the `server_tool_use` block in the same assistant turn, paired by `tool_use_id`. If Claude calls one of your client tools at the same time, the `server_tool_use` block appears without its result, and the response ends with `stop_reason: "tool_use"`. The API runs the tool when you return the client `tool_result` blocks in your next request.

## The server-side loop and pause\_turn

When you use server tools such as web search, the API executes tool calls in a server-side agentic loop. On a long-running turn, the API might pause that loop and return a `pause_turn` stop reason.

Here’s how to handle the `pause_turn` stop reason:

<CodeGroup>
  ```bash cURL
  # Initial request. If "stop_reason" in the response is "pause_turn", continue
  # the turn by re-sending the request with the assistant content appended to messages.
  curl https://api.anthropic.com/v1/messages \
    -H "x-api-key: $ANTHROPIC_API_KEY" \
    -H "anthropic-version: 2026-10-21" \
    -H "content-type: application/json" \
    -d '{
      "model": "claude-opus-5-6",
      "max_tokens": 4096,
      "messages": [
        {
          "role": "user",
          "content": "Search for comprehensive information about quantum computing breakthroughs in 2025"
        }
      ],
      "tools": [{"type": "web_search_20250305", "name": "web_search", "max_uses": 10}]
    }'
  ```

  ```bash CLI
  # Initial request. If "stop_reason" in the output is "pause_turn", re-run with
  # the assistant content appended to messages.
  ant messages create <<'YAML'
  model: claude-opus-5-6
  max_tokens: 4096
  tools:
    - {type: web_search_20250305, name: web_search, max_uses: 10}
  messages:
    - {role: user, content: "Search for comprehensive information about quantum computing breakthroughs in 2025"}
  YAML
  ```

  ```python Python
  client = anthropic.Anthropic()

  # Initial request with web search
  response = client.messages.create(
      model="claude-opus-5-6",
      max_tokens=4096,
      messages=[
          {
              "role": "user",
              "content": "Search for comprehensive information about quantum computing breakthroughs in 2025",
          }
      ],
      tools=[{"type": "web_search_20250305", "name": "web_search", "max_uses": 10}],
  )

  # Check if the response has a pause_turn stop reason
  if response.stop_reason == "pause_turn":
      # Continue the conversation with the paused content
      messages = [
          {
              "role": "user",
              "content": "Search for comprehensive information about quantum computing breakthroughs in 2025",
          },
          {"role": "assistant", "content": response.content},
      ]

      # Send the continuation request
      continuation = client.messages.create(
          model="claude-opus-5-6",
          max_tokens=4096,
          messages=messages,
          tools=[{"type": "web_search_20250305", "name": "web_search", "max_uses": 10}],
      )

      print(continuation)
  else:
      print(response)
  ```

  ```typescript TypeScript
  const client = new Anthropic();

  // Initial request with web search
  const response = await client.messages.create({
    model: "claude-opus-5-6",
    max_tokens: 4096,
    messages: [
      {
        role: "user",
        content:
          "Search for comprehensive information about quantum computing breakthroughs in 2025"
      }
    ],
    tools: [
      {
        type: "web_search_20250305",
        name: "web_search",
        max_uses: 10
      }
    ]
  });

  // Check if the response has a pause_turn stop reason
  if (response.stop_reason === "pause_turn") {
    // Continue the conversation with the paused content
    const messages: Anthropic.MessageParam[] = [
      {
        role: "user",
        content:
          "Search for comprehensive information about quantum computing breakthroughs in 2025"
      },
      { role: "assistant", content: response.content }
    ];

    // Send the continuation request
    const continuation = await client.messages.create({
      model: "claude-opus-5-6",
      max_tokens: 4096,
      messages,
      tools: [
        {
          type: "web_search_20250305",
          name: "web_search",
          max_uses: 10
        }
      ]
    });

    console.log(continuation);
  } else {
    console.log(response);
  }
  ```

  ```csharp C#
  AnthropicClient client = new();

  var parameters = new MessageCreateParams
  {
      Model = Model.ClaudeOpus5_6,
      MaxTokens = 4096,
      Messages = [
          new UserMessageParam
          {
              Content = "Search for comprehensive information about quantum computing breakthroughs in 2025"
          }
      ],
      Tools = [new ToolUnion(new WebSearchTool20250305 { MaxUses = 10 })]
  };

  var response = await client.Messages.Create(parameters);

  if (response.StopReason?.Value() == StopReason.PauseTurn)
  {
      // Continue the conversation with the paused content
      var continuationParams = new MessageCreateParams
      {
          Model = Model.ClaudeOpus5_6,
          MaxTokens = 4096,
          Messages = [
              new UserMessageParam
              {
                  Content = "Search for comprehensive information about quantum computing breakthroughs in 2025"
              },
              new AssistantMessageParam
              {
                  Content = response.Content.Select(block => new ContentBlockParam(block.Json)).ToList()
              }
          ],
          Tools = [new ToolUnion(new WebSearchTool20250305 { MaxUses = 10 })]
      };

      var continuation = await client.Messages.Create(continuationParams);
      Console.WriteLine(continuation);
  }
  else
  {
      Console.WriteLine(response);
  }
  ```

  ```go Go
  client := anthropic.NewClient()

  webSearchTool := []anthropic.ToolUnionParam{
  	{OfWebSearchTool20250305: &anthropic.WebSearchTool20250305Param{
  		MaxUses: anthropic.Int(10),
  	}},
  }

  response, err := client.Messages.New(context.TODO(), anthropic.MessageNewParams{
  	Model:     anthropic.ModelClaudeOpus5_6,
  	MaxTokens: 4096,
  	Messages: []anthropic.MessageParam{
  		anthropic.NewUserMessage(anthropic.NewTextBlock("Search for comprehensive information about quantum computing breakthroughs in 2025")),
  	},
  	Tools: webSearchTool,
  })
  if err != nil {
  	log.Fatal(err)
  }

  if response.StopReason == anthropic.StopReasonPauseTurn {
  	// Pass the paused response back as-is so Claude can continue the turn
  	continuation, err := client.Messages.New(context.TODO(), anthropic.MessageNewParams{
  		Model:     anthropic.ModelClaudeOpus5_6,
  		MaxTokens: 4096,
  		Messages: []anthropic.MessageParam{
  			anthropic.NewUserMessage(anthropic.NewTextBlock("Search for comprehensive information about quantum computing breakthroughs in 2025")),
  			response.ToParam(),
  		},
  		Tools: webSearchTool,
  	})
  	if err != nil {
  		log.Fatal(err)
  	}
  	fmt.Println(continuation)
  } else {
  	fmt.Println(response)
  }
  ```

  ```java Java
  import com.anthropic.models.messages.StopReason;
  import com.anthropic.models.messages.WebSearchTool20250305;

  void main() {
      AnthropicClient client = AnthropicOkHttpClient.fromEnv();

      MessageCreateParams params = MessageCreateParams.builder()
          .model(Model.CLAUDE_OPUS_5_6)
          .maxTokens(4096L)
          .addUserMessage("Search for comprehensive information about quantum computing breakthroughs in 2025")
          .addTool(WebSearchTool20250305.builder()
              .maxUses(10L)
              .build())
          .build();

      Message response = client.messages().create(params);

      if (response.stopReason().map(StopReason.PAUSE_TURN::equals).orElse(false)) {
          MessageCreateParams continuationParams = MessageCreateParams.builder()
              .model(Model.CLAUDE_OPUS_5_6)
              .maxTokens(4096L)
              .addUserMessage("Search for comprehensive information about quantum computing breakthroughs in 2025")
              .addMessage(response)
              .addTool(WebSearchTool20250305.builder()
                  .maxUses(10L)
                  .build())
              .build();

          Message continuation = client.messages().create(continuationParams);
          IO.println(continuation);
      } else {
          IO.println(response);
      }
  }
  ```

  ```php PHP
  $client = new Client();

  $response = $client->messages->create(
      maxTokens: 4096,
      messages: [
          [
              'role' => 'user',
              'content' => 'Search for comprehensive information about quantum computing breakthroughs in 2025'
          ]
      ],
      model: 'claude-opus-5-6',
      tools: [
          [
              'type' => 'web_search_20250305',
              'name' => 'web_search',
              'max_uses' => 10
          ]
      ],
  );

  if ($response->stopReason === 'pause_turn') {
      $messages = [
          [
              'role' => 'user',
              'content' => 'Search for comprehensive information about quantum computing breakthroughs in 2025'
          ],
          [
              'role' => 'assistant',
              'content' => $response->content
          ]
      ];

      $continuation = $client->messages->create(
          maxTokens: 4096,
          messages: $messages,
          model: 'claude-opus-5-6',
          tools: [
              [
                  'type' => 'web_search_20250305',
                  'name' => 'web_search',
                  'max_uses' => 10
              ]
          ],
      );

      echo $continuation;
  } else {
      echo $response;
  }
  ```

  ```ruby Ruby
  client = Anthropic::Client.new

  response = client.messages.create(
    model: Anthropic::Model::CLAUDE_OPUS_5_6,
    max_tokens: 4096,
    messages: [
      {
        role: "user",
        content:
          "Search for comprehensive information about quantum computing breakthroughs in 2025"
      }
    ],
    tools: [
      {
        type: "web_search_20250305",
        name: "web_search",
        max_uses: 10
      }
    ]
  )

  if response.stop_reason == :pause_turn
    messages = [
      {
        role: "user",
        content: "Search for comprehensive information about quantum computing breakthroughs in 2025"
      },
      {
        role: "assistant",
        content: response.content
      }
    ]

    continuation = client.messages.create(
      model: Anthropic::Model::CLAUDE_OPUS_5_6,
      max_tokens: 4096,
      messages: messages,
      tools: [
        {
          type: "web_search_20250305",
          name: "web_search",
          max_uses: 10
        }
      ]
    )

    puts continuation
  else
    puts response
  end
  ```

  ```rust Rust
  let client = Client::from_env()?;

  // Initial request with web search
  let question = MessageParam::user(
      "Search for comprehensive information about quantum computing breakthroughs in 2025",
  );
  let params = MessageCreateParams::builder()
      .model(Model::ClaudeOpus5_6)
      .max_tokens(4096)
      .messages([question])
      .add_tool(WebSearchTool20250305::new().max_uses(10))
      .build();
  let response = client.messages().create(&params).await?;

  // Check if the response has a pause_turn stop reason
  if response.stop_reason == Some(StopReason::PauseTurn) {
      // Continue the conversation with the paused content
      let params = params.add_message(response);

      // Send the continuation request
      let continuation = client.messages().create(params).await?;
      println!("{continuation:#?}");
  } else {
      println!("{response:#?}");
  }
  ```
</CodeGroup>

When handling `pause_turn`:

* **Continue the conversation:** Pass the paused response back as-is in a subsequent request to let Claude continue its turn.
* **Preserve tool state:** Include the same tools in the continuation request. A paused turn can end with a `server_tool_use` block whose tool has not run yet, and the API returns a validation error if that tool is missing from the continuation.
* **Keep the container:** If the response includes a `container`, as it does with the [code execution tool](https://platform.claude.com/docs/en/agents-and-tools/tool-use/code-execution-tool), send its ID back in the continuation request. Without it, the request runs in a new container, and files from earlier in the turn are lost.
* **Repeat as needed:** A continued turn can pause again. Check `stop_reason` on each response and continue until you get a different stop reason, capping the number of continuations as you would any retry loop. Keep every paused response in `messages`, in order. A continuation holds only new content, so a request that leaves out an earlier paused response loses that work and can return a 400 error.

If the request enables Resumable Messages, which are in beta, continue a `pause_turn` response with its resumption token. A continuation request that enables Resumable Messages and has no token can return a 400 error. For the steps, see [Server tools](https://platform.claude.com/docs/en/build-with-claude/resumption-special-cases#server-tools) in Resumable Messages with other features.

For the other `stop_reason` values and general handling patterns, see [Stop reasons and fallback](https://platform.claude.com/docs/en/build-with-claude/handling-stop-reasons).

## Mixing server tools and client tools in one turn

Claude can call a server tool and a client tool in the same group of parallel tool calls, for example, `web_fetch` together with a user-defined tool. A client tool is any tool that your code runs and that produces a `tool_use` block, whether it is user-defined or an Anthropic-schema client tool such as the [Bash tool](https://platform.claude.com/docs/en/agents-and-tools/tool-use/bash-tool). When that occurs, the API does not run the server tool. It returns immediately so that you can run the client tool first:

* `stop_reason` is `"tool_use"`, not `"pause_turn"`.
* `content` contains the `server_tool_use` block and the client `tool_use` block, but no result block for the server tool: that call is not complete.
* There is no other marker. Detect the state by looking for a `server_tool_use` block whose `id` has no matching result block in the response. An `mcp_tool_use` block from the [MCP connector](https://platform.claude.com/docs/en/agents-and-tools/mcp-connector) behaves the same way. Server tool calls that already have their result block in the same response are complete and need nothing from you.

<Note>
  With [programmatic tool calling](https://platform.claude.com/docs/en/agents-and-tools/tool-use/programmatic-tool-calling), the same response shape means something different. The client `tool_use` block comes from code that is running in the `code_execution` tool rather than from Claude directly, and its `caller` field names the `code_execution` block that called it. That code has already started: it is paused waiting for your `tool_result` blocks, and sending them resumes the execution instead of starting a deferred tool. The `code_execution` block’s own result block arrives once the code completes, which can take more than one round of tool results. The follow-up user message itself is the same in both cases; with programmatic tool calling, also pass back the `id` from the response’s `container` field, as that page shows.
</Note>

```json
{
  "stop_reason": "tool_use",
  "content": [
    {
      "type": "text",
      "text": "I'll fetch the article and check your system at the same time."
    },
    {
      "type": "server_tool_use",
      "id": "srvtoolu_01HxbWnMRmbWyMfUtJKC45rA",
      "name": "web_fetch",
      "input": { "url": "https://example.com/article" }
    },
    {
      "type": "tool_use",
      "id": "toolu_01PjgRJLbXrXEMZwDNYLnBqk",
      "name": "run_command",
      "input": { "command": "uname -a" }
    }
  ]
}
```

To continue the turn, run the client tools and send a user message whose content is only the `tool_result` blocks, one for each `tool_use` block in that response. Keep the same `tools` array: a resume request that no longer defines the waiting server tool fails with a 400 whose message ends ``but no `web_fetch` tool was provided``.

```json
{
  "role": "user",
  "content": [
    {
      "type": "tool_result",
      "tool_use_id": "toolu_01PjgRJLbXrXEMZwDNYLnBqk",
      "content": "Linux demo-host 6.8.0-52-generic x86_64 GNU/Linux"
    }
  ]
}
```

The API attaches your results to the still-open assistant turn, runs the deferred server tool (for paused code execution, resumes it), and then lets Claude continue. For a server tool Claude called directly, the next response starts with the result block that answers the previous response’s `server_tool_use` `id`, followed by the newly generated content and a fresh `stop_reason`:

```json
{
  "stop_reason": "end_turn",
  "content": [
    {
      "type": "web_fetch_tool_result",
      "tool_use_id": "srvtoolu_01HxbWnMRmbWyMfUtJKC45rA",
      "content": {
        "type": "web_fetch_result",
        "url": "https://example.com/article",
        "content": {
          "type": "document",
          "source": {
            "type": "text",
            "media_type": "text/plain",
            "data": "Full text content of the article..."
          }
        }
      }
    },
    {
      "type": "text",
      "text": "The article argues that... and your machine is running Linux..."
    }
  ]
}
```

A `server_tool_use` block and its result block pair up by `tool_use_id`, not by position: in this flow they arrive in two different responses, and the `server_tool_use` block is not repeated in the second one. On later requests, keep the whole exchange in your `messages` array in order: the first response as an `assistant` message, the `tool_result` user message, and then the next response as another `assistant` message, the same way you accumulate any other tool-use exchange.

<Warning>
  The follow-up user message must contain nothing except `tool_result` blocks. A block added after the results, such as text, tells the API that the assistant turn is over. For a server tool Claude called directly, that leaves the turn with an unresolved server tool call, and the request fails with a 400 `invalid_request_error`:

  ```text wrap
  `web_fetch` tool use with id `srvtoolu_01HxbWnMRmbWyMfUtJKC45rA` was found without a corresponding `web_fetch_tool_result` block
  ```

  A follow-up that puts content before the results, answers only some of the client `tool_use` IDs, or contains no `tool_result` blocks at all fails earlier, with the client tool error described in [Handle tool calls](https://platform.claude.com/docs/en/agents-and-tools/tool-use/handle-tool-calls):

  ```text wrap
  `tool_use` ids were found without `tool_result` blocks immediately after: toolu_01PjgRJLbXrXEMZwDNYLnBqk. Each `tool_use` block must have a corresponding `tool_result` block in the next message.
  ```

  To give Claude more input, send it as a separate user message after the turn completes.
</Warning>

**How this differs from `pause_turn`:** A [`pause_turn` response](https://platform.claude.com/docs/en/agents-and-tools/tool-use/server-tools#the-server-side-loop-and-pause-turn) can also end with a `server_tool_use` block that has not run, but it never leaves a client `tool_use` block waiting on you, so you continue it by re-sending the assistant content as-is. A response that leaves a client `tool_use` block waiting on you never has a `stop_reason` of `pause_turn`: when Claude stops to call your tools, `stop_reason` is `tool_use`, and you continue it by sending the response back with a new user message that holds the client `tool_result` blocks. In both cases the API runs the pending server tool at the start of the next request.

The following example enables web fetch together with a user-defined `run_command` tool and handles the mixed response:

<CodeGroup>
  ```bash cURL
  # If "stop_reason" is "tool_use" and a server_tool_use block has no matching
  # result block, that call is not finished. Run the client tools, then POST
  # again with the assistant content, one more user message containing only their
  # tool_result blocks, and the same tools array.
  curl https://api.anthropic.com/v1/messages \
    -H "x-api-key: $ANTHROPIC_API_KEY" \
    -H "anthropic-version: 2026-10-21" \
    -H "content-type: application/json" \
    -d '{
      "model": "claude-opus-5-6",
      "max_tokens": 4096,
      "messages": [
        {
          "role": "user",
          "content": "Summarize https://example.com/article and run uname -a to tell me what system this is on."
        }
      ],
      "tools": [
        {"type": "web_fetch_20250910", "name": "web_fetch", "max_uses": 5},
        {
          "name": "run_command",
          "description": "Run a shell command on this computer and return its output.",
          "input_schema": {
            "type": "object",
            "properties": {"command": {"type": "string", "description": "The command to run"}},
            "required": ["command"]
          }
        }
      ]
    }'
  ```

  ```bash CLI
  # If "stop_reason" is "tool_use" and a server_tool_use block has no matching
  # result block, run the client tools and re-run with the assistant content and
  # a user message of only their tool_result blocks appended.
  ant messages create <<'YAML'
  model: claude-opus-5-6
  max_tokens: 4096
  messages:
    - role: user
      content: "Summarize https://example.com/article and run uname -a to tell me what system this is on."
  tools:
    - {type: web_fetch_20250910, name: web_fetch, max_uses: 5}
    - name: run_command
      description: Run a shell command on this computer and return its output.
      input_schema:
        type: object
        properties:
          command: {type: string, description: The command to run}
        required: [command]
  YAML
  ```

  ```python Python
  client = anthropic.Anthropic()

  tools = [
      {"type": "web_fetch_20250910", "name": "web_fetch", "max_uses": 5},
      {
          "name": "run_command",
          "description": "Run a shell command on this computer and return its output.",
          "input_schema": {
              "type": "object",
              "properties": {
                  "command": {"type": "string", "description": "The command to run"}
              },
              "required": ["command"],
          },
      },
  ]
  messages = [
      {
          "role": "user",
          "content": "Summarize https://example.com/article and run uname -a to tell me what system this is on.",
      }
  ]

  response = client.messages.create(
      model="claude-opus-5-6", max_tokens=4096, tools=tools, messages=messages
  )

  tool_results = [
      {
          "type": "tool_result",
          "tool_use_id": block.id,
          # Run your tool here. This example returns a fixed string.
          "content": "Linux demo-host 6.8.0-52-generic x86_64 GNU/Linux",
      }
      for block in response.content
      if block.type == "tool_use"
  ]

  if response.stop_reason == "tool_use" and tool_results:
      # A server_tool_use block with no result block in this response is not finished; its result arrives in a later response.
      # Send back only the client tool_result blocks, with the same tools.
      continuation = client.messages.create(
          model="claude-opus-5-6",
          max_tokens=4096,
          tools=tools,
          messages=[
              *messages,
              {"role": "assistant", "content": response.content},
              {"role": "user", "content": tool_results},
          ],
      )
      # If a web_fetch was deferred, it runs on this request and its
      # web_fetch_tool_result is the first block of continuation.content.
      print(continuation)
  else:
      print(response)
  ```

  ```typescript TypeScript
  const client = new Anthropic();

  const webFetchTool = {
    type: "web_fetch_20250910",
    name: "web_fetch",
    max_uses: 5
  } as const;
  const runCommandTool: Anthropic.Tool = {
    name: "run_command",
    description: "Run a shell command on this computer and return its output.",
    input_schema: {
      type: "object" as const,
      properties: {
        command: { type: "string", description: "The command to run" }
      },
      required: ["command"]
    }
  };
  const messages: Anthropic.MessageParam[] = [
    {
      role: "user",
      content:
        "Summarize https://example.com/article and run uname -a to tell me what system this is on."
    }
  ];

  const response = await client.messages.create({
    model: "claude-opus-5-6",
    max_tokens: 4096,
    tools: [webFetchTool, runCommandTool],
    messages
  });

  const toolResults: Anthropic.ToolResultBlockParam[] = [];
  for (const block of response.content) {
    if (block.type === "tool_use") {
      toolResults.push({
        type: "tool_result",
        tool_use_id: block.id,
        // Run your tool here. This example returns a fixed string.
        content: "Linux demo-host 6.8.0-52-generic x86_64 GNU/Linux"
      });
    }
  }

  if (response.stop_reason === "tool_use" && toolResults.length > 0) {
    // A server_tool_use block with no result block in this response is not finished; its result arrives in a later response.
    // Send back only the client tool_result blocks, with the same tools.
    const continuation = await client.messages.create({
      model: "claude-opus-5-6",
      max_tokens: 4096,
      tools: [webFetchTool, runCommandTool],
      messages: [
        ...messages,
        { role: "assistant", content: response.content },
        { role: "user", content: toolResults }
      ]
    });
    // If a web_fetch was deferred, it runs on this request and its
    // web_fetch_tool_result is the first block of continuation.content.
    console.log(continuation);
  } else {
    console.log(response);
  }
  ```

  ```csharp C#
  AnthropicClient client = new();

  List<ToolUnion> tools =
  [
      new ToolUnion(new WebFetchTool20250910() { MaxUses = 5 }),
      new ToolUnion(new Tool()
      {
          Name = "run_command",
          Description = "Run a shell command on this computer and return its output.",
          InputSchema = new InputSchema()
          {
              Properties = new Dictionary<string, JsonElement>
              {
                  ["command"] = JsonSerializer.SerializeToElement(
                      new { type = "string", description = "The command to run" }
                  ),
              },
              Required = ["command"],
          },
      }),
  ];
  MessageParam userMessage = new UserMessageParam
  {
      Content = "Summarize https://example.com/article and run uname -a to tell me what system this is on."
  };

  var response = await client.Messages.Create(new MessageCreateParams
  {
      Model = Model.ClaudeOpus5_6,
      MaxTokens = 4096,
      Tools = tools,
      Messages = [userMessage]
  });

  var toolResults = new List<ContentBlockParam>();
  foreach (var block in response.Content)
  {
      if (block.TryPickToolUse(out var toolUse))
      {
          toolResults.Add(new ContentBlockParam(new ToolResultBlockParam()
          {
              ToolUseID = toolUse.ID,
              // Run your tool here. This example returns a fixed string.
              Content = "Linux demo-host 6.8.0-52-generic x86_64 GNU/Linux",
          }));
      }
  }

  if (response.StopReason?.Value() == StopReason.ToolUse && toolResults.Count > 0)
  {
      // A server_tool_use block with no result block in this response is not finished; its result arrives in a later response.
      // Send back only the client tool_result blocks, with the same tools.
      var continuation = await client.Messages.Create(new MessageCreateParams
      {
          Model = Model.ClaudeOpus5_6,
          MaxTokens = 4096,
          Tools = tools,
          Messages =
          [
              userMessage,
              new AssistantMessageParam
              {
                  Content = response.Content.Select(block => new ContentBlockParam(block.Json)).ToList()
              },
              new UserMessageParam { Content = toolResults }
          ]
      });
      // If a web_fetch was deferred, it runs on this request and its
      // web_fetch_tool_result is the first block of continuation.Content.
      Console.WriteLine(continuation);
  }
  else
  {
      Console.WriteLine(response);
  }
  ```

  ```go Go
  client := anthropic.NewClient()

  tools := []anthropic.ToolUnionParam{
  	{OfWebFetchTool20250910: &anthropic.WebFetchTool20250910Param{
  		MaxUses: anthropic.Int(5),
  	}},
  	{OfTool: &anthropic.ToolParam{
  		Name:        "run_command",
  		Description: anthropic.String("Run a shell command on this computer and return its output."),
  		InputSchema: anthropic.ToolInputSchemaParam{
  			Properties: map[string]any{
  				"command": map[string]any{
  					"type":        "string",
  					"description": "The command to run",
  				},
  			},
  			Required: []string{"command"},
  		},
  	}},
  }
  userMessage := anthropic.NewUserMessage(anthropic.NewTextBlock("Summarize https://example.com/article and run uname -a to tell me what system this is on."))

  response, err := client.Messages.New(context.TODO(), anthropic.MessageNewParams{
  	Model:     anthropic.ModelClaudeOpus5_6,
  	MaxTokens: 4096,
  	Tools:     tools,
  	Messages:  []anthropic.MessageParam{userMessage},
  })
  if err != nil {
  	log.Fatal(err)
  }

  var toolResults []anthropic.ContentBlockParamUnion
  for _, block := range response.Content {
  	if toolUse, ok := block.AsAny().(anthropic.ToolUseBlock); ok {
  		// Run your tool here. This example returns a fixed string.
  		output := "Linux demo-host 6.8.0-52-generic x86_64 GNU/Linux"
  		toolResults = append(toolResults, anthropic.NewToolResultBlock(toolUse.ID, output, false))
  	}
  }

  if response.StopReason == anthropic.StopReasonToolUse && len(toolResults) > 0 {
  	// A server_tool_use block with no result block in this response is not finished; its result arrives in a later response.
  	// Send back only the client tool_result blocks, with the same tools.
  	continuation, err := client.Messages.New(context.TODO(), anthropic.MessageNewParams{
  		Model:     anthropic.ModelClaudeOpus5_6,
  		MaxTokens: 4096,
  		Tools:     tools,
  		Messages: []anthropic.MessageParam{
  			userMessage,
  			response.ToParam(),
  			anthropic.NewUserMessage(toolResults...),
  		},
  	})
  	if err != nil {
  		log.Fatal(err)
  	}
  	// If a web_fetch was deferred, it runs on this request and its
  	// web_fetch_tool_result is the first block of continuation.Content.
  	fmt.Println(continuation)
  } else {
  	fmt.Println(response)
  }
  ```

  ```java Java
  void main() {
      AnthropicClient client = AnthropicOkHttpClient.fromEnv();

      Tool runCommandTool = Tool.builder()
          .name("run_command")
          .description("Run a shell command on this computer and return its output.")
          .inputSchema(Tool.InputSchema.builder()
              .properties(JsonValue.from(Map.of(
                  "command", Map.of("type", "string", "description", "The command to run")
              )))
              .putAdditionalProperty("required", JsonValue.from(List.of("command")))
              .build())
          .build();
      String prompt = "Summarize https://example.com/article and run uname -a to tell me what system this is on.";

      Message response = client.messages().create(MessageCreateParams.builder()
          .model(Model.CLAUDE_OPUS_5_6)
          .maxTokens(4096L)
          .addTool(WebFetchTool20250910.builder()
              .maxUses(5L)
              .build())
          .addTool(runCommandTool)
          .addUserMessage(prompt)
          .build());

      List<ContentBlockParam> toolResults = new ArrayList<>();
      for (ContentBlock block : response.content()) {
          block.toolUse().ifPresent(toolUse -> toolResults.add(ContentBlockParam.ofToolResult(
              ToolResultBlockParam.builder()
                  .toolUseId(toolUse.id())
                  // Run your tool here. This example returns a fixed string.
                  .content("Linux demo-host 6.8.0-52-generic x86_64 GNU/Linux")
                  .build()
          )));
      }

      boolean isToolUse = response.stopReason()
          .map(StopReason.TOOL_USE::equals)
          .orElse(false);
      if (isToolUse && !toolResults.isEmpty()) {
          // A server_tool_use block with no result block in this response is not finished; its result arrives in a later response.
          // Send back only the client tool_result blocks, with the same tools.
          Message continuation = client.messages().create(MessageCreateParams.builder()
              .model(Model.CLAUDE_OPUS_5_6)
              .maxTokens(4096L)
              .addTool(WebFetchTool20250910.builder()
                  .maxUses(5L)
                  .build())
              .addTool(runCommandTool)
              .addUserMessage(prompt)
              .addMessage(response)
              .addUserMessageOfContentBlockParams(toolResults)
              .build());
          // If a web_fetch was deferred, it runs on this request and its
          // web_fetch_tool_result is the first block of continuation.content().
          IO.println(continuation);
      } else {
          IO.println(response);
      }
  }
  ```

  ```php PHP
  $client = new Client();

  $tools = [
      ['type' => 'web_fetch_20250910', 'name' => 'web_fetch', 'max_uses' => 5],
      [
          'name' => 'run_command',
          'description' => 'Run a shell command on this computer and return its output.',
          'input_schema' => [
              'type' => 'object',
              'properties' => [
                  'command' => ['type' => 'string', 'description' => 'The command to run']
              ],
              'required' => ['command']
          ]
      ]
  ];
  $userMessage = ['role' => 'user', 'content' => 'Summarize https://example.com/article and run uname -a to tell me what system this is on.'];

  $response = $client->messages->create(
      maxTokens: 4096,
      messages: [$userMessage],
      model: 'claude-opus-5-6',
      tools: $tools,
  );

  $toolResults = [];
  foreach ($response->content as $block) {
      if ($block->type === 'tool_use') {
          $toolResults[] = [
              'type' => 'tool_result',
              'tool_use_id' => $block->id,
              // Run your tool here. This example returns a fixed string.
              'content' => 'Linux demo-host 6.8.0-52-generic x86_64 GNU/Linux'
          ];
      }
  }

  if ($response->stopReason === 'tool_use' && count($toolResults) > 0) {
      // A server_tool_use block with no result block in this response is not finished; its result arrives in a later response.
      // Send back only the client tool_result blocks, with the same tools.
      $continuation = $client->messages->create(
          maxTokens: 4096,
          messages: [
              $userMessage,
              ['role' => 'assistant', 'content' => $response->content],
              ['role' => 'user', 'content' => $toolResults],
          ],
          model: 'claude-opus-5-6',
          tools: $tools,
      );
      // If a web_fetch was deferred, it runs on this request and its
      // web_fetch_tool_result is the first block of $continuation->content.
      echo $continuation;
  } else {
      echo $response;
  }
  ```

  ```ruby Ruby
  client = Anthropic::Client.new

  tools = [
    { type: "web_fetch_20250910", name: "web_fetch", max_uses: 5 },
    {
      name: "run_command",
      description: "Run a shell command on this computer and return its output.",
      input_schema: {
        type: "object",
        properties: {
          command: { type: "string", description: "The command to run" }
        },
        required: ["command"]
      }
    }
  ]
  user_message = {
    role: "user",
    content: "Summarize https://example.com/article and run uname -a to tell me what system this is on."
  }

  response = client.messages.create(
    model: Anthropic::Model::CLAUDE_OPUS_5_6,
    max_tokens: 4096,
    tools: tools,
    messages: [user_message]
  )

  tool_results = []
  response.content.each do |block|
    next unless block.type == :tool_use

    tool_results << {
      type: "tool_result",
      tool_use_id: block.id,
      # Run your tool here. This example returns a fixed string.
      content: "Linux demo-host 6.8.0-52-generic x86_64 GNU/Linux"
    }
  end

  if response.stop_reason == :tool_use && !tool_results.empty?
    # A server_tool_use block with no result block in this response is not finished; its result arrives in a later response.
    # Send back only the client tool_result blocks, with the same tools.
    continuation = client.messages.create(
      model: Anthropic::Model::CLAUDE_OPUS_5_6,
      max_tokens: 4096,
      tools: tools,
      messages: [
        user_message,
        { role: "assistant", content: response.content },
        { role: "user", content: tool_results }
      ]
    )
    # If a web_fetch was deferred, it runs on this request and its
    # web_fetch_tool_result is the first block of continuation.content.
    puts continuation
  else
    puts response
  end
  ```

  ```rust Rust
  // cargo add anthropic schemars --features anthropic/schemars
  #[derive(JsonSchema)]
  struct RunCommand {
      /// The command to run
      command: String,
  }

  #[tokio::main]
  async fn main() -> anthropic::Result<()> {
      let client = Client::from_env()?;

      let run_command = Tool::for_type::<RunCommand>("run_command")
          .description("Run a shell command on this computer and return its output.");

      let prompt = "Summarize https://example.com/article and run uname -a to tell me what system \
          this is on.";
      let question = MessageParam::user(prompt);
      let params = MessageCreateParams::builder()
          .model(Model::ClaudeOpus5_6)
          .max_tokens(4096)
          .messages([question])
          .add_tool(WebFetchTool20250910::new().max_uses(5))
          .add_tool(run_command)
          .build();
      let response = client.messages().create(&params).await?;

      let tool_results: Vec<_> = response
          .tool_uses()
          // Run your tool here. This example returns a fixed string.
          .map(|call| call.result("Linux demo-host 6.8.0-52-generic x86_64 GNU/Linux"))
          .collect();

      if response.stop_reason == Some(StopReason::ToolUse) && !tool_results.is_empty() {
          // A server_tool_use block with no result block in this response is not finished;
          // its result arrives in a later response.
          // Send back only the client tool_result blocks, with the same tools.
          let params = params
              .add_message(response)
              .add_message(MessageParam::user(tool_results));
          let continuation = client.messages().create(params).await?;
          // If a web_fetch was deferred, it runs on this request and its
          // web_fetch_tool_result is the first block of continuation.content.
          println!("{continuation:#?}");
      } else {
          println!("{response:#?}");
      }
      Ok(())
  }
  ```
</CodeGroup>

This code is also correct when Claude does not mix the two kinds of call. A turn with only client `tool_use` blocks takes the same continuation path. A turn with only server tool calls needs no client `tool_result` blocks from you, because its result blocks are normally already present. If that turn comes back suspended, for example as a [`pause_turn` response](https://platform.claude.com/docs/en/agents-and-tools/tool-use/server-tools#the-server-side-loop-and-pause-turn), re-send it as-is instead.

## ZDR and allowed\_callers

The basic versions of web search (`web_search_20250305`) and web fetch (`web_fetch_20250910`) are eligible for [Zero Data Retention (ZDR)](https://platform.claude.com/docs/en/manage-claude/api-and-data-retention).

The `_20260209` and later versions with dynamic filtering are **not** ZDR-eligible by default because dynamic filtering relies on code execution internally.

To use a `_20260209` or later server tool with ZDR, disable dynamic filtering by setting `"allowed_callers": ["direct"]` on the tool:

```json
{
  "type": "web_search_20260209",
  "name": "web_search",
  "allowed_callers": ["direct"]
}
```

This restricts the tool to direct calls only, bypassing the internal code execution step.

`allowed_callers` controls how a tool can be called: directly by Claude (`"direct"`), from inside a code execution container (for example, `"code_execution_20260120"`), or both. The `_20260209` versions of the web tools default to the code execution caller only; earlier versions default to `["direct"]`. On [models that don’t support programmatic tool calling](https://platform.claude.com/docs/en/agents-and-tools/tool-use/programmatic-tool-calling#feature-availability), these versions require `allowed_callers: ["direct"]`; without it the API returns a validation error that says to set it.

<Note>
  Even when web fetch is used in a ZDR-eligible configuration, website publishers might retain any parameters passed to the URL if Claude fetches content from their site.
</Note>

## Domain filtering

Server tools that access the web accept `allowed_domains` and `blocked_domains` parameters to control which domains Claude can reach. Both are fields on the tool object:

```json
{
  "type": "web_search_20250305",
  "name": "web_search",
  "allowed_domains": ["example.com", "docs.python.org"]
}
```

When using domain filters:

* Domains should not include the HTTP/HTTPS scheme (use `example.com` instead of `https://example.com`).
* Subdomains are automatically included (`example.com` covers `docs.example.com`).
* Specific subdomains restrict results to only that subdomain (`docs.example.com` returns only results from that subdomain, not from `example.com` or `api.example.com`).
* Subpaths are supported for web search and match anything after the path (`example.com/blog` matches `example.com/blog/post-1`).
* Web fetch matches on the domain only: an entry that includes a path never matches a web fetch URL.
* You can use either `allowed_domains` or `blocked_domains`, but not both in the same request.

**Wildcard support:**

* Wildcards (`*`) are not allowed in the domain itself, only in the path after it.
* Valid: `example.com/*`, `example.com/*/articles`
* Invalid: `*.example.com`, `ex*.com`

Invalid domain formats are rejected at request time with a 400 `invalid_request_error`.

<Note>
  Request-level domain restrictions work together with any organization-level domain restrictions configured in the Claude Console. Request-level `allowed_domains` must be a subset of the organization-level allowed list; entries outside it cause the API to return a validation error. A request-level allowed list that includes a domain your organization blocks is rejected with a `400` error that names the conflicting entries.
</Note>

<Warning>
  Unicode characters in domain names can bypass domain filters through homograph attacks: `аmazon.com` (with a Cyrillic `а`) looks identical to `amazon.com` but is a different domain. Use ASCII-only domain names in allow and block lists, and audit existing entries for non-ASCII characters.
</Warning>

For domain lists and your organization’s settings in Claude Managed Agents sessions, see [Restrict web search and web fetch domains](https://platform.claude.com/docs/en/managed-agents/tools-web-restrictions).

## Dynamic filtering with code execution

The `_20260209` and later versions of web search and web fetch use code execution internally to apply dynamic filters against search results.

<Note>
  You don’t need to add a `code_execution` tool for these versions: when dynamic filtering runs, the API provisions code execution for the request automatically, and both tools share a single execution container. If you do include one, use `code_execution_20260120` or later; the API rejects older code execution versions alongside these web tool versions.
</Note>

## Streaming server-tool events

Server-tool events stream as part of the normal server-sent events (SSE) flow. A `server_tool_use` block that Claude calls directly streams like a client `tool_use` block: a `content_block_start` event followed by `input_json_delta` events. The result block arrives complete in a single `content_block_start` event, with no deltas.

See [Streaming messages](https://platform.claude.com/docs/en/build-with-claude/streaming) for the full event reference. Individual tool pages document tool-specific event names where they differ.

## Batch requests

All server tools support batch processing. In a batch, the agentic loop runs just as it does for synchronous requests, with a higher per-turn iteration limit. If the loop reaches that limit, the response ends with `stop_reason: "pause_turn"`; you can continue it by submitting a follow-up request with the returned content. See [Server tools and the agentic loop](https://platform.claude.com/docs/en/build-with-claude/batch-processing#server-tools-and-the-agentic-loop) for details.

If the request enables Resumable Messages, which are in beta, continue a `pause_turn` result in a later batch. Send its resumption token along with the paused content, as the [steps for Message Batches](https://platform.claude.com/docs/en/build-with-claude/resumption-special-cases#message-batches) describe.

Common batch workloads include enriching a dataset with information from the web, checking a large set of documents against current sources, and running analysis code over many files.

## Next steps

<CardGroup cols={2}>
  <Card title="Troubleshooting tool use" icon="wrench" href="https://platform.claude.com/docs/en/agents-and-tools/tool-use/troubleshooting-tool-use">
    Fix the most common tool-use errors with symptom-to-fix diagnostic tables.
  </Card>

  <Card title="Web search tool" icon="magnifying-glass" href="https://platform.claude.com/docs/en/agents-and-tools/tool-use/web-search-tool">
    Search the web and cite results.
  </Card>

  <Card title="Web fetch tool" icon="download" href="https://platform.claude.com/docs/en/agents-and-tools/tool-use/web-fetch-tool">
    Fetch and read content from specific URLs to augment Claude’s context with live web content.
  </Card>

  <Card title="Code execution tool" icon="terminal" href="https://platform.claude.com/docs/en/agents-and-tools/tool-use/code-execution-tool">
    Run Python and Bash code in a sandboxed container to analyze data, generate files, and iterate on solutions.
  </Card>

  <Card title="Tool search tool" icon="compass" href="https://platform.claude.com/docs/en/agents-and-tools/tool-use/tool-search-tool">
    Discover and load tools on demand.
  </Card>
</CardGroup>