---
title: Strict tool use
url: https://platform.claude.com/docs/en/agents-and-tools/tool-use/strict-tool-use
description: Enforce JSON Schema compliance on Claude's tool inputs.
featureMetadata:
  status: stable
  zdr:
    eligibility: qualified
    note: "Restrictions apply to [Covered Models](https://platform.claude.com/docs/en/manage-claude/api-and-data-retention#model-specific-data-retention-requirements). Your prompts and Claude's outputs are not stored. Only the JSON schema is cached, for up to 24 hours since last use. This also covers strict tool use (`strict: true` on tools), which uses the same grammar pipeline."
  supportedModels:
    - claude-fable-5-2
    - claude-mythos-5-2
    - claude-fable-5-1
    - claude-mythos-5-1
    - claude-fable-5
    - claude-mythos-5
    - claude-mythos-preview
    - claude-opus-5-6
    - claude-opus-5-5
    - claude-opus-5
    - claude-sonnet-5-6
    - claude-sonnet-5-5
    - claude-sonnet-5
    - claude-haiku-5-5
    - claude-haiku-4-5-20251001
    - claude-opus-4-8
    - claude-opus-4-7
    - claude-opus-4-6
    - claude-sonnet-4-6
    - claude-opus-4-5-20251101
  supportedPlatforms:
    Claude API: stable
    Amazon Bedrock: stable
    Amazon Bedrock (bedrock-runtime): stable
    Claude Platform on AWS: stable
    Claude Models on Google Cloud (Anthropic managed): stable
    Claude Models on Google Cloud (Google managed): stable
    Microsoft Foundry: stable
---

Setting `strict: true` on a tool definition makes Claude’s tool inputs follow your JSON Schema. This page covers why strict mode matters for agents, how to enable it, and common use cases. For the supported JSON Schema subset, see [JSON Schema limitations](https://platform.claude.com/docs/en/build-with-claude/structured-outputs/schema-rules#json-schema-limitations). For non-strict schema guidance, see [Define tools](https://platform.claude.com/docs/en/agents-and-tools/tool-use/define-tools).

Strict tool use validates tool parameters, so your functions get correctly typed arguments. Use strict tool use when you need to:

* Validate tool parameters
* Build agentic workflows
* Ensure type-safe function calls
* Handle complex tools with nested properties

## Why strict tool use matters for agents

Building reliable agentic systems requires guaranteed schema conformance. Without strict mode, Claude might return incompatible types (`"2"` instead of `2`) or omit required fields, breaking your functions and causing runtime errors.

Strict tool use guarantees type-safe parameters when the stop reason is `tool_use`.

For example, suppose a booking system needs `passengers: int`. Without strict mode, Claude might provide `passengers: "two"` or `passengers: "2"`. With `strict: true`, the response contains `passengers: 2`.

See also [When a call doesn’t match](https://platform.claude.com/docs/en/agents-and-tools/tool-use/strict-tool-use#when-a-call-does-not-match) and [Structured outputs considerations](https://platform.claude.com/docs/en/build-with-claude/structured-outputs#important-considerations). If you use Claude 5.5 or an earlier model, see [Structured outputs on Claude 5.5 and earlier](https://platform.claude.com/docs/en/build-with-claude/structured-outputs/earlier-models).

## Quick start

<CodeGroup>
  ```bash cURL
  curl https://api.anthropic.com/v1/messages \
    -H "content-type: application/json" \
    -H "x-api-key: $ANTHROPIC_API_KEY" \
    -H "anthropic-version: 2026-10-21" \
    -d '{
      "model": "claude-opus-5-6",
      "max_tokens": 1024,
      "messages": [
        {"role": "user", "content": "What is the weather in San Francisco?"}
      ],
      "tools": [{
        "name": "get_weather",
        "description": "Get the current weather in a given location",
        "strict": true,
        "input_schema": {
          "type": "object",
          "properties": {
            "location": {
              "type": "string",
              "description": "The city and state, e.g. San Francisco, CA"
            },
            "unit": {
              "type": "string",
              "enum": ["celsius", "fahrenheit"]
            }
          },
          "required": ["location"],
          "additionalProperties": false
        }
      }]
    }'
  ```

  ```bash CLI
  ant messages create <<'YAML'
  model: claude-opus-5-6
  max_tokens: 1024
  messages:
    - role: user
      content: What is the weather in San Francisco?
  tools:
    - name: get_weather
      description: Get the current weather in a given location
      strict: true
      input_schema:
        type: object
        properties:
          location:
            type: string
            description: The city and state, e.g. San Francisco, CA
          unit:
            type: string
            enum: [celsius, fahrenheit]
        required: [location]
        additionalProperties: false
  YAML
  ```

  ```python Python
  client = anthropic.Anthropic()

  response = client.messages.create(
      model="claude-opus-5-6",
      max_tokens=1024,
      messages=[{"role": "user", "content": "What's the weather like in San Francisco?"}],
      tools=[
          {
              "name": "get_weather",
              "description": "Get the current weather in a given location",
              "strict": True,  # Enable strict mode
              "input_schema": {
                  "type": "object",
                  "properties": {
                      "location": {
                          "type": "string",
                          "description": "The city and state, e.g. San Francisco, CA",
                      },
                      "unit": {
                          "type": "string",
                          "enum": ["celsius", "fahrenheit"],
                          "description": "The unit of temperature, either 'celsius' or 'fahrenheit'",
                      },
                  },
                  "required": ["location"],
                  "additionalProperties": False,
              },
          }
      ],
  )
  print(response.content)
  ```

  ```typescript TypeScript
  const client = new Anthropic({
    apiKey: process.env.ANTHROPIC_API_KEY
  });

  const response = await client.messages.create({
    model: "claude-opus-5-6",
    max_tokens: 1024,
    messages: [
      {
        role: "user",
        content: "What's the weather like in San Francisco?"
      }
    ],
    tools: [
      {
        name: "get_weather",
        description: "Get the current weather in a given location",
        strict: true, // Enable strict mode
        input_schema: {
          type: "object",
          properties: {
            location: {
              type: "string",
              description: "The city and state, e.g. San Francisco, CA"
            },
            unit: {
              type: "string",
              enum: ["celsius", "fahrenheit"]
            }
          },
          required: ["location"],
          additionalProperties: false
        }
      }
    ]
  });
  console.log(response.content);
  ```

  ```csharp C#
  using System.Text.Json;
  using Anthropic;
  using Anthropic.Models.Messages;

  AnthropicClient client = new();

  var parameters = new MessageCreateParams
  {
      Model = Model.ClaudeOpus5_6,
      MaxTokens = 1024,
      Messages = [new UserMessageParam { Content = "What's the weather like in San Francisco?" }],
      Tools = [
          new ToolUnion(new Tool()
          {
              Name = "get_weather",
              Description = "Get the current weather in a given location",
              Strict = true,
              InputSchema = new InputSchema(new Dictionary<string, JsonElement>
              {
                  ["properties"] = JsonSerializer.SerializeToElement(new Dictionary<string, object>
                  {
                      ["location"] = new { type = "string", description = "The city and state, e.g. San Francisco, CA" },
                      ["unit"] = new { type = "string", @enum = new[] { "celsius", "fahrenheit" } },
                  }),
                  ["required"] = JsonSerializer.SerializeToElement(new[] { "location" }),
                  ["additionalProperties"] = JsonSerializer.SerializeToElement(false),
              }),
          }),
      ]
  };

  var message = await client.Messages.Create(parameters);
  Console.WriteLine(message);
  ```

  ```go Go
  client := anthropic.NewClient()

  response, err := client.Messages.New(context.TODO(), anthropic.MessageNewParams{
  	Model:     anthropic.ModelClaudeOpus5_6,
  	MaxTokens: 1024,
  	Messages: []anthropic.MessageParam{
  		anthropic.NewUserMessage(anthropic.NewTextBlock("What's the weather like in San Francisco?")),
  	},
  	Tools: []anthropic.ToolUnionParam{
  		{OfTool: &anthropic.ToolParam{
  			Name:        "get_weather",
  			Description: anthropic.String("Get the current weather in a given location"),
  			Strict:      anthropic.Bool(true),
  			InputSchema: anthropic.ToolInputSchemaParam{
  				Properties: map[string]any{
  					"location": map[string]any{
  						"type":        "string",
  						"description": "The city and state, e.g. San Francisco, CA",
  					},
  					"unit": map[string]any{
  						"type": "string",
  						"enum": []string{"celsius", "fahrenheit"},
  					},
  				},
  				Required: []string{"location"},
  				ExtraFields: map[string]any{
  					"additionalProperties": false,
  				},
  			}}},
  	},
  })
  if err != nil {
  	log.Fatal(err)
  }
  fmt.Println(response.Content)
  ```

  ```java Java
  AnthropicClient client = AnthropicOkHttpClient.fromEnv();

  InputSchema schema = InputSchema.builder()
      .properties(
          JsonValue.from(
              Map.of(
                  "location", Map.of(
                      "type", "string",
                      "description", "The city and state, e.g. San Francisco, CA"
                  ),
                  "unit", Map.of(
                      "type", "string",
                      "enum", List.of("celsius", "fahrenheit")
                  )
              )
          )
      )
      .putAdditionalProperty("required", JsonValue.from(List.of("location")))
      .putAdditionalProperty("additionalProperties", JsonValue.from(false))
      .build();

  MessageCreateParams params = MessageCreateParams.builder()
      .model(Model.CLAUDE_OPUS_5_6)
      .maxTokens(1024L)
      .addUserMessage("What's the weather like in San Francisco?")
      .addTool(
          Tool.builder()
              .name("get_weather")
              .description("Get the current weather in a given location")
              .strict(true)
              .inputSchema(schema)
              .build()
      )
      .build();

  Message response = client.messages().create(params);
  IO.println(response.content());
  ```

  ```php PHP
  $client = new Client();

  $message = $client->messages->create(
      maxTokens: 1024,
      messages: [
          ['role' => 'user', 'content' => "What's the weather like in San Francisco?"]
      ],
      model: 'claude-opus-5-6',
      tools: [
          [
              'name' => 'get_weather',
              'description' => 'Get the current weather in a given location',
              'strict' => true,
              'input_schema' => [
                  'type' => 'object',
                  'properties' => [
                      'location' => [
                          'type' => 'string',
                          'description' => 'The city and state, e.g. San Francisco, CA'
                      ],
                      'unit' => [
                          'type' => 'string',
                          'enum' => ['celsius', 'fahrenheit']
                      ]
                  ],
                  'required' => ['location'],
                  'additionalProperties' => false
              ]
          ]
      ],
  );

  echo $message;
  ```

  ```ruby Ruby
  client = Anthropic::Client.new

  message = client.messages.create(
    model: Anthropic::Model::CLAUDE_OPUS_5_6,
    max_tokens: 1024,
    messages: [
      { role: "user", content: "What's the weather like in San Francisco?" }
    ],
    tools: [
      {
        name: "get_weather",
        description: "Get the current weather in a given location",
        strict: true,
        input_schema: {
          type: "object",
          properties: {
            location: {
              type: "string",
              description: "The city and state, e.g. San Francisco, CA"
            },
            unit: {
              type: "string",
              enum: ["celsius", "fahrenheit"]
            }
          },
          required: ["location"],
          additionalProperties: false
        }
      }
    ]
  )
  puts message.content
  ```

  ```rust Rust
  // cargo add anthropic schemars --features anthropic/schemars
  use anthropic::{
      Client,
      types::messages::{MessageCreateParams, MessageParam, Model, Tool},
  };
  use schemars::JsonSchema;

  #[derive(JsonSchema)]
  struct GetWeather {
      /// The city and state, e.g. San Francisco, CA
      location: String,
      /// The unit of temperature, either 'celsius' or 'fahrenheit'
      unit: Option<Unit>,
  }

  #[derive(JsonSchema)]
  #[serde(rename_all = "lowercase")]
  enum Unit {
      Celsius,
      Fahrenheit,
  }

  #[tokio::main]
  async fn main() -> anthropic::Result<()> {
      let client = Client::from_env()?;

      // strict_for_type() enables strict mode
      let get_weather = Tool::strict_for_type::<GetWeather>("get_weather")
          .description("Get the current weather in a given location");

      let question = MessageParam::user("What's the weather like in San Francisco?");
      let params = MessageCreateParams::builder()
          .model(Model::ClaudeOpus5_6)
          .max_tokens(1024)
          .messages([question])
          .add_tool(get_weather)
          .build();
      let response = client.messages().create(params).await?;
      println!("{:#?}", response.content);
      Ok(())
  }
  ```
</CodeGroup>

**Response format:** Tool use blocks with validated inputs in `response.content[x].input`

```json Output
{
  "type": "tool_use",
  "name": "get_weather",
  "input": {
    "location": "San Francisco, CA"
  }
}
```

**Guarantees when the stop reason is `tool_use`:**

* Tool `input` strictly follows the `input_schema`
* Tool `name` is always valid (from provided tools or server tools)

## How it works

<Steps>
  <Step title="Define your tool schema">
    Create a JSON schema for your tool’s `input_schema`. The schema uses standard JSON Schema format with some limitations (see [JSON Schema limitations](https://platform.claude.com/docs/en/build-with-claude/structured-outputs/schema-rules#json-schema-limitations)).
  </Step>

  <Step title="Add strict: true">
    Set `"strict": true` as a top-level property in your tool definition, alongside `name`, `description`, and `input_schema`.
  </Step>

  <Step title="Handle tool calls">
    When the stop reason is `tool_use`, the `input` field in the `tool_use` block strictly follows your `input_schema`, and the `name` is always valid.
  </Step>
</Steps>

The [computer use](https://platform.claude.com/docs/en/agents-and-tools/tool-use/computer-use-tool) and [browser use](https://platform.claude.com/docs/en/agents-and-tools/tool-use/browser-use-tool) toolset entries (`computer_toolset_20260801` and `browser_toolset_20260801`) don’t accept `strict: true`; a request that sets it on either entry is rejected.

### When a call doesn’t match

A strict tool call might not match its schema or might name a client tool that isn’t in the request. On models later than Claude 5.5, the response can then hold fewer tool calls than you expect, with no error. In rare cases, it stops with `schema_enforcement_failed`. Discard such a response, and don’t run its calls. To learn more, see [Troubleshooting structured outputs](https://platform.claude.com/docs/en/build-with-claude/structured-outputs/troubleshooting#schema-enforcement-failed).

Such a call can change the rest of the request:

* Thinking that the response doesn’t return can count toward your output token limit, and the response might include no more thinking blocks.
* [Compaction at a token threshold](https://platform.claude.com/docs/en/build-with-claude/compaction-threshold) and [tool result clearing](https://platform.claude.com/docs/en/build-with-claude/context-editing) might not run again until your next request.
* In requests that [Inference hooks](https://platform.claude.com/docs/en/manage-claude/inference-hooks) govern, the response can stop with `schema_enforcement_failed` instead of running server tools or MCP tools.

A strict server tool runs only on a call that matches. Code execution is the exception.

### Streaming strict tool calls

A strict tool’s input can arrive all at once when the call ends or one parameter at a time. For example, the whole call arrives at the end in requests with a [JSON output format](https://platform.claude.com/docs/en/build-with-claude/structured-outputs) and in requests that Inference hooks govern. Plan for both. The `tool_use` block starts when its first input is ready.

A call can end unfinished after you’ve received part of it. Then, the block stays open: it gets no `content_block_stop` event, its input is cut short, and no block follows it. The stream ends with `stop_reason: "schema_enforcement_failed"`, an early stop such as `max_tokens`, or an `error` event. Don’t send the open block back in your next request.

<Warning>
  Run the tool calls in a response only if the stream ends with `message_stop` and the stop reason is `tool_use`. After any other stop or an `error` event, the last call might be incomplete, and even a closed block isn’t safe to run.
</Warning>

## Common use cases

<AccordionGroup>
  <Accordion title="Validated tool inputs">
    Ensure tool parameters exactly match your schema:

    <CodeGroup>
      ```bash cURL
      curl https://api.anthropic.com/v1/messages \
        -H "content-type: application/json" \
        -H "x-api-key: $ANTHROPIC_API_KEY" \
        -H "anthropic-version: 2026-10-21" \
        -d '{
          "model": "claude-opus-5-6",
          "max_tokens": 1024,
          "messages": [
            {"role": "user", "content": "Search for flights to Tokyo departing June 1, 2026"}
          ],
          "tools": [{
            "name": "search_flights",
            "strict": true,
            "input_schema": {
              "type": "object",
              "properties": {
                "destination": {"type": "string"},
                "departure_date": {"type": "string", "format": "date"},
                "passengers": {"type": "integer", "enum": [1, 2, 3, 4, 5, 6, 7, 8, 9, 10]}
              },
              "required": ["destination", "departure_date"],
              "additionalProperties": false
            }
          }]
        }'
      ```

      ```bash CLI
      ant messages create <<'YAML'
      model: claude-opus-5-6
      max_tokens: 1024
      messages:
        - role: user
          content: Search for flights to Tokyo departing June 1, 2026
      tools:
        - name: search_flights
          strict: true
          input_schema:
            type: object
            properties:
              destination:
                type: string
              departure_date:
                type: string
                format: date
              passengers:
                type: integer
                enum: [1, 2, 3, 4, 5, 6, 7, 8, 9, 10]
            required: [destination, departure_date]
            additionalProperties: false
      YAML
      ```

      ```python Python
      client = Anthropic()
      response = client.messages.create(
          model="claude-opus-5-6",
          max_tokens=1024,
          messages=[
              {
                  "role": "user",
                  "content": "Search for flights to Tokyo departing June 1, 2026",
              }
          ],
          tools=[
              {
                  "name": "search_flights",
                  "strict": True,
                  "input_schema": {
                      "type": "object",
                      "properties": {
                          "destination": {"type": "string"},
                          "departure_date": {"type": "string", "format": "date"},
                          "passengers": {
                              "type": "integer",
                              "enum": [1, 2, 3, 4, 5, 6, 7, 8, 9, 10],
                          },
                      },
                      "required": ["destination", "departure_date"],
                      "additionalProperties": False,
                  },
              }
          ],
      )

      print(response)
      ```

      ```typescript TypeScript
      const client = new Anthropic();

      const searchFlightsTool: Anthropic.Tool = {
        name: "search_flights",
        strict: true,
        input_schema: {
          type: "object",
          properties: {
            destination: { type: "string" },
            departure_date: { type: "string", format: "date" },
            passengers: { type: "integer", enum: [1, 2, 3, 4, 5, 6, 7, 8, 9, 10] }
          },
          required: ["destination", "departure_date"],
          additionalProperties: false
        }
      };

      const response = await client.messages.create({
        model: "claude-opus-5-6",
        max_tokens: 1024,
        messages: [{ role: "user", content: "Search for flights to Tokyo departing June 1, 2026" }],
        tools: [searchFlightsTool]
      });

      console.log(response);
      ```

      ```csharp C#
      using System.Text.Json;
      using Anthropic;
      using Anthropic.Models.Messages;

      AnthropicClient client = new();

      var parameters = new MessageCreateParams
      {
          Model = Model.ClaudeOpus5_6,
          MaxTokens = 1024,
          Messages = [new UserMessageParam { Content = "Search for flights to Tokyo departing June 1, 2026" }],
          Tools = [
              new ToolUnion(new Tool()
              {
                  Name = "search_flights",
                  Strict = true,
                  InputSchema = new InputSchema(new Dictionary<string, JsonElement>
                  {
                      ["properties"] = JsonSerializer.SerializeToElement(new Dictionary<string, object>
                      {
                          ["destination"] = new { type = "string" },
                          ["departure_date"] = new { type = "string", format = "date" },
                          ["passengers"] = new { type = "integer", @enum = new[] { 1, 2, 3, 4, 5, 6, 7, 8, 9, 10 } },
                      }),
                      ["required"] = JsonSerializer.SerializeToElement(new[] { "destination", "departure_date" }),
                      ["additionalProperties"] = JsonSerializer.SerializeToElement(false),
                  }),
              }),
          ]
      };

      var message = await client.Messages.Create(parameters);
      Console.WriteLine(message);
      ```

      ```go Go
      client := anthropic.NewClient()

      response, err := client.Messages.New(context.TODO(), anthropic.MessageNewParams{
      	Model:     anthropic.ModelClaudeOpus5_6,
      	MaxTokens: 1024,
      	Messages: []anthropic.MessageParam{
      		anthropic.NewUserMessage(anthropic.NewTextBlock("Search for flights to Tokyo departing June 1, 2026")),
      	},
      	Tools: []anthropic.ToolUnionParam{
      		{OfTool: &anthropic.ToolParam{
      			Name:   "search_flights",
      			Strict: anthropic.Bool(true),
      			InputSchema: anthropic.ToolInputSchemaParam{
      				Properties: map[string]any{
      					"destination": map[string]any{
      						"type": "string",
      					},
      					"departure_date": map[string]any{
      						"type":   "string",
      						"format": "date",
      					},
      					"passengers": map[string]any{
      						"type": "integer",
      						"enum": []int{1, 2, 3, 4, 5, 6, 7, 8, 9, 10},
      					},
      				},
      				Required: []string{"destination", "departure_date"},
      				ExtraFields: map[string]any{
      					"additionalProperties": false,
      				},
      			}}},
      	},
      })
      if err != nil {
      	log.Fatal(err)
      }
      fmt.Println(response.RawJSON())
      ```

      ```java Java
      AnthropicClient client = AnthropicOkHttpClient.fromEnv();

      InputSchema schema = InputSchema.builder()
          .properties(
              JsonValue.from(
                  Map.of(
                      "destination", Map.of("type", "string"),
                      "departure_date", Map.of("type", "string", "format", "date"),
                      "passengers", Map.of(
                          "type", "integer",
                          "enum", List.of(1, 2, 3, 4, 5, 6, 7, 8, 9, 10)
                      )
                  )
              )
          )
          .putAdditionalProperty("required", JsonValue.from(List.of("destination", "departure_date")))
          .putAdditionalProperty("additionalProperties", JsonValue.from(false))
          .build();

      MessageCreateParams params = MessageCreateParams.builder()
          .model(Model.CLAUDE_OPUS_5_6)
          .maxTokens(1024L)
          .addUserMessage("Search for flights to Tokyo departing June 1, 2026")
          .addTool(
              Tool.builder()
                  .name("search_flights")
                  .strict(true)
                  .inputSchema(schema)
                  .build()
          )
          .build();

      Message response = client.messages().create(params);
      IO.println(response);
      ```

      ```php PHP
      $client = new Client();

      $message = $client->messages->create(
          maxTokens: 1024,
          messages: [
              ['role' => 'user', 'content' => 'Search for flights to Tokyo departing June 1, 2026']
          ],
          model: 'claude-opus-5-6',
          tools: [
              [
                  'name' => 'search_flights',
                  'strict' => true,
                  'input_schema' => [
                      'type' => 'object',
                      'properties' => [
                          'destination' => ['type' => 'string'],
                          'departure_date' => ['type' => 'string', 'format' => 'date'],
                          'passengers' => [
                              'type' => 'integer',
                              'enum' => [1, 2, 3, 4, 5, 6, 7, 8, 9, 10]
                          ]
                      ],
                      'required' => ['destination', 'departure_date'],
                      'additionalProperties' => false
                  ]
              ]
          ],
      );

      echo $message;
      ```

      ```ruby Ruby
      client = Anthropic::Client.new

      message = client.messages.create(
        model: Anthropic::Model::CLAUDE_OPUS_5_6,
        max_tokens: 1024,
        messages: [
          { role: "user", content: "Search for flights to Tokyo departing June 1, 2026" }
        ],
        tools: [
          {
            name: "search_flights",
            strict: true,
            input_schema: {
              type: "object",
              properties: {
                destination: { type: "string" },
                departure_date: { type: "string", format: "date" },
                passengers: {
                  type: "integer",
                  enum: [1, 2, 3, 4, 5, 6, 7, 8, 9, 10]
                }
              },
              required: ["destination", "departure_date"],
              additionalProperties: false
            }
          }
        ]
      )
      puts message
      ```

      ```rust Rust
      // cargo add anthropic schemars --features anthropic/schemars
      use anthropic::{
          Client,
          types::messages::{MessageCreateParams, MessageParam, Model, Tool},
      };
      use schemars::JsonSchema;

      #[derive(JsonSchema)]
      struct SearchFlights {
          destination: String,
          #[schemars(extend("format" = "date"))]
          departure_date: String,
          #[schemars(extend("type" = "integer", "enum" = [1, 2, 3, 4, 5, 6, 7, 8, 9, 10]))]
          passengers: Option<i32>,
      }

      #[tokio::main]
      async fn main() -> anthropic::Result<()> {
          let client = Client::from_env()?;

          let search_flights = Tool::strict_for_type::<SearchFlights>("search_flights");

          let question = MessageParam::user("Search for flights to Tokyo departing June 1, 2026");
          let params = MessageCreateParams::builder()
              .model(Model::ClaudeOpus5_6)
              .max_tokens(1024)
              .messages([question])
              .add_tool(search_flights)
              .build();
          let response = client.messages().create(params).await?;
          println!("{response:#?}");
          Ok(())
      }
      ```
    </CodeGroup>
  </Accordion>

  <Accordion title="Agentic workflow with multiple validated tools">
    Build reliable multistep agents with guaranteed tool parameters:

    <CodeGroup>
      ```bash cURL
      curl https://api.anthropic.com/v1/messages \
        -H "content-type: application/json" \
        -H "x-api-key: $ANTHROPIC_API_KEY" \
        -H "anthropic-version: 2026-10-21" \
        -d '{
          "model": "claude-opus-5-6",
          "max_tokens": 1024,
          "messages": [
            {"role": "user", "content": "Help me plan a trip from New York to Paris for 2 people, departing June 1, 2026"}
          ],
          "tools": [
            {
              "name": "search_flights",
              "strict": true,
              "input_schema": {
                "type": "object",
                "properties": {
                  "origin": {"type": "string"},
                  "destination": {"type": "string"},
                  "departure_date": {"type": "string", "format": "date"},
                  "travelers": {"type": "integer", "enum": [1, 2, 3, 4, 5, 6]}
                },
                "required": ["origin", "destination", "departure_date"],
                "additionalProperties": false
              }
            },
            {
              "name": "search_hotels",
              "strict": true,
              "input_schema": {
                "type": "object",
                "properties": {
                  "city": {"type": "string"},
                  "check_in": {"type": "string", "format": "date"},
                  "guests": {"type": "integer", "enum": [1, 2, 3, 4]}
                },
                "required": ["city", "check_in"],
                "additionalProperties": false
              }
            }
          ]
        }'
      ```

      ```bash CLI
      ant messages create <<'YAML'
      model: claude-opus-5-6
      max_tokens: 1024
      messages:
        - role: user
          content: >-
            Help me plan a trip from New York to Paris for 2 people,
            departing June 1, 2026
      tools:
        - name: search_flights
          strict: true
          input_schema:
            type: object
            properties:
              origin: {type: string}
              destination: {type: string}
              departure_date: {type: string, format: date}
              travelers: {type: integer, enum: [1, 2, 3, 4, 5, 6]}
            required: [origin, destination, departure_date]
            additionalProperties: false
        - name: search_hotels
          strict: true
          input_schema:
            type: object
            properties:
              city: {type: string}
              check_in: {type: string, format: date}
              guests: {type: integer, enum: [1, 2, 3, 4]}
            required: [city, check_in]
            additionalProperties: false
      YAML
      ```

      ```python Python
      client = Anthropic()
      response = client.messages.create(
          model="claude-opus-5-6",
          max_tokens=1024,
          messages=[
              {
                  "role": "user",
                  "content": "Help me plan a trip from New York to Paris for 2 people, departing June 1, 2026",
              }
          ],
          tools=[
              {
                  "name": "search_flights",
                  "strict": True,
                  "input_schema": {
                      "type": "object",
                      "properties": {
                          "origin": {"type": "string"},
                          "destination": {"type": "string"},
                          "departure_date": {"type": "string", "format": "date"},
                          "travelers": {"type": "integer", "enum": [1, 2, 3, 4, 5, 6]},
                      },
                      "required": ["origin", "destination", "departure_date"],
                      "additionalProperties": False,
                  },
              },
              {
                  "name": "search_hotels",
                  "strict": True,
                  "input_schema": {
                      "type": "object",
                      "properties": {
                          "city": {"type": "string"},
                          "check_in": {"type": "string", "format": "date"},
                          "guests": {"type": "integer", "enum": [1, 2, 3, 4]},
                      },
                      "required": ["city", "check_in"],
                      "additionalProperties": False,
                  },
              },
          ],
      )

      print(response)
      ```

      ```typescript TypeScript
      const client = new Anthropic();

      const tools: Anthropic.Tool[] = [
        {
          name: "search_flights",
          strict: true,
          input_schema: {
            type: "object",
            properties: {
              origin: { type: "string" },
              destination: { type: "string" },
              departure_date: { type: "string", format: "date" },
              travelers: { type: "integer", enum: [1, 2, 3, 4, 5, 6] }
            },
            required: ["origin", "destination", "departure_date"],
            additionalProperties: false
          }
        },
        {
          name: "search_hotels",
          strict: true,
          input_schema: {
            type: "object",
            properties: {
              city: { type: "string" },
              check_in: { type: "string", format: "date" },
              guests: { type: "integer", enum: [1, 2, 3, 4] }
            },
            required: ["city", "check_in"],
            additionalProperties: false
          }
        }
      ];

      const response = await client.messages.create({
        model: "claude-opus-5-6",
        max_tokens: 1024,
        messages: [
          {
            role: "user",
            content:
              "Help me plan a trip from New York to Paris for 2 people, departing June 1, 2026"
          }
        ],
        tools: tools
      });

      console.log(response);
      ```

      ```csharp C#
      using System.Text.Json;
      using Anthropic;
      using Anthropic.Models.Messages;

      AnthropicClient client = new();

      var parameters = new MessageCreateParams
      {
          Model = Model.ClaudeOpus5_6,
          MaxTokens = 1024,
          Messages = [new UserMessageParam { Content = "Help me plan a trip from New York to Paris for 2 people, departing June 1, 2026" }],
          Tools = [
              new ToolUnion(new Tool()
              {
                  Name = "search_flights",
                  Strict = true,
                  InputSchema = new InputSchema(new Dictionary<string, JsonElement>
                  {
                      ["properties"] = JsonSerializer.SerializeToElement(new Dictionary<string, object>
                      {
                          ["origin"] = new { type = "string" },
                          ["destination"] = new { type = "string" },
                          ["departure_date"] = new { type = "string", format = "date" },
                          ["travelers"] = new { type = "integer", @enum = new[] { 1, 2, 3, 4, 5, 6 } },
                      }),
                      ["required"] = JsonSerializer.SerializeToElement(new[] { "origin", "destination", "departure_date" }),
                      ["additionalProperties"] = JsonSerializer.SerializeToElement(false),
                  }),
              }),
              new ToolUnion(new Tool()
              {
                  Name = "search_hotels",
                  Strict = true,
                  InputSchema = new InputSchema(new Dictionary<string, JsonElement>
                  {
                      ["properties"] = JsonSerializer.SerializeToElement(new Dictionary<string, object>
                      {
                          ["city"] = new { type = "string" },
                          ["check_in"] = new { type = "string", format = "date" },
                          ["guests"] = new { type = "integer", @enum = new[] { 1, 2, 3, 4 } },
                      }),
                      ["required"] = JsonSerializer.SerializeToElement(new[] { "city", "check_in" }),
                      ["additionalProperties"] = JsonSerializer.SerializeToElement(false),
                  }),
              }),
          ]
      };

      var message = await client.Messages.Create(parameters);
      Console.WriteLine(message);
      ```

      ```go Go
      client := anthropic.NewClient()

      response, err := client.Messages.New(context.TODO(), anthropic.MessageNewParams{
      	Model:     anthropic.ModelClaudeOpus5_6,
      	MaxTokens: 1024,
      	Messages: []anthropic.MessageParam{
      		anthropic.NewUserMessage(anthropic.NewTextBlock("Help me plan a trip from New York to Paris for 2 people, departing June 1, 2026")),
      	},
      	Tools: []anthropic.ToolUnionParam{
      		{OfTool: &anthropic.ToolParam{
      			Name:   "search_flights",
      			Strict: anthropic.Bool(true),
      			InputSchema: anthropic.ToolInputSchemaParam{
      				Properties: map[string]any{
      					"origin":         map[string]any{"type": "string"},
      					"destination":    map[string]any{"type": "string"},
      					"departure_date": map[string]any{"type": "string", "format": "date"},
      					"travelers":      map[string]any{"type": "integer", "enum": []int{1, 2, 3, 4, 5, 6}},
      				},
      				Required: []string{"origin", "destination", "departure_date"},
      				ExtraFields: map[string]any{
      					"additionalProperties": false,
      				},
      			}}},
      		{OfTool: &anthropic.ToolParam{
      			Name:   "search_hotels",
      			Strict: anthropic.Bool(true),
      			InputSchema: anthropic.ToolInputSchemaParam{
      				Properties: map[string]any{
      					"city":     map[string]any{"type": "string"},
      					"check_in": map[string]any{"type": "string", "format": "date"},
      					"guests":   map[string]any{"type": "integer", "enum": []int{1, 2, 3, 4}},
      				},
      				Required: []string{"city", "check_in"},
      				ExtraFields: map[string]any{
      					"additionalProperties": false,
      				},
      			}}},
      	},
      })
      if err != nil {
      	log.Fatal(err)
      }
      fmt.Println(response.RawJSON())
      ```

      ```java Java
      AnthropicClient client = AnthropicOkHttpClient.fromEnv();

      InputSchema flightsSchema = InputSchema.builder()
          .properties(
              JsonValue.from(
                  Map.of(
                      "origin", Map.of("type", "string"),
                      "destination", Map.of("type", "string"),
                      "departure_date", Map.of("type", "string", "format", "date"),
                      "travelers", Map.of("type", "integer", "enum", List.of(1, 2, 3, 4, 5, 6))
                  )
              )
          )
          .putAdditionalProperty("required", JsonValue.from(List.of("origin", "destination", "departure_date")))
          .putAdditionalProperty("additionalProperties", JsonValue.from(false))
          .build();

      InputSchema hotelsSchema = InputSchema.builder()
          .properties(
              JsonValue.from(
                  Map.of(
                      "city", Map.of("type", "string"),
                      "check_in", Map.of("type", "string", "format", "date"),
                      "guests", Map.of("type", "integer", "enum", List.of(1, 2, 3, 4))
                  )
              )
          )
          .putAdditionalProperty("required", JsonValue.from(List.of("city", "check_in")))
          .putAdditionalProperty("additionalProperties", JsonValue.from(false))
          .build();

      MessageCreateParams params = MessageCreateParams.builder()
          .model(Model.CLAUDE_OPUS_5_6)
          .maxTokens(1024L)
          .addUserMessage("Help me plan a trip from New York to Paris for 2 people, departing June 1, 2026")
          .addTool(
              Tool.builder()
                  .name("search_flights")
                  .strict(true)
                  .inputSchema(flightsSchema)
                  .build()
          )
          .addTool(
              Tool.builder()
                  .name("search_hotels")
                  .strict(true)
                  .inputSchema(hotelsSchema)
                  .build()
          )
          .build();

      Message response = client.messages().create(params);
      IO.println(response);
      ```

      ```php PHP
      $client = new Client();

      $message = $client->messages->create(
          maxTokens: 1024,
          messages: [
              ['role' => 'user', 'content' => 'Help me plan a trip from New York to Paris for 2 people, departing June 1, 2026']
          ],
          model: 'claude-opus-5-6',
          tools: [
              [
                  'name' => 'search_flights',
                  'strict' => true,
                  'input_schema' => [
                      'type' => 'object',
                      'properties' => [
                          'origin' => ['type' => 'string'],
                          'destination' => ['type' => 'string'],
                          'departure_date' => ['type' => 'string', 'format' => 'date'],
                          'travelers' => ['type' => 'integer', 'enum' => [1, 2, 3, 4, 5, 6]]
                      ],
                      'required' => ['origin', 'destination', 'departure_date'],
                      'additionalProperties' => false
                  ]
              ],
              [
                  'name' => 'search_hotels',
                  'strict' => true,
                  'input_schema' => [
                      'type' => 'object',
                      'properties' => [
                          'city' => ['type' => 'string'],
                          'check_in' => ['type' => 'string', 'format' => 'date'],
                          'guests' => ['type' => 'integer', 'enum' => [1, 2, 3, 4]]
                      ],
                      'required' => ['city', 'check_in'],
                      'additionalProperties' => false
                  ]
              ]
          ],
      );

      echo $message;
      ```

      ```ruby Ruby
      client = Anthropic::Client.new

      message = client.messages.create(
        model: Anthropic::Model::CLAUDE_OPUS_5_6,
        max_tokens: 1024,
        messages: [
          { role: "user", content: "Help me plan a trip from New York to Paris for 2 people, departing June 1, 2026" }
        ],
        tools: [
          {
            name: "search_flights",
            strict: true,
            input_schema: {
              type: "object",
              properties: {
                origin: { type: "string" },
                destination: { type: "string" },
                departure_date: { type: "string", format: "date" },
                travelers: { type: "integer", enum: [1, 2, 3, 4, 5, 6] }
              },
              required: ["origin", "destination", "departure_date"],
              additionalProperties: false
            }
          },
          {
            name: "search_hotels",
            strict: true,
            input_schema: {
              type: "object",
              properties: {
                city: { type: "string" },
                check_in: { type: "string", format: "date" },
                guests: { type: "integer", enum: [1, 2, 3, 4] }
              },
              required: ["city", "check_in"],
              additionalProperties: false
            }
          }
        ]
      )
      puts message
      ```

      ```rust Rust
      // cargo add anthropic schemars --features anthropic/schemars
      use anthropic::{
          Client,
          types::messages::{MessageCreateParams, MessageParam, Model, Tool},
      };
      use schemars::JsonSchema;

      #[derive(JsonSchema)]
      struct SearchFlights {
          origin: String,
          destination: String,
          #[schemars(extend("format" = "date"))]
          departure_date: String,
          #[schemars(extend("type" = "integer", "enum" = [1, 2, 3, 4, 5, 6]))]
          travelers: Option<i32>,
      }

      #[derive(JsonSchema)]
      struct SearchHotels {
          city: String,
          #[schemars(extend("format" = "date"))]
          check_in: String,
          #[schemars(extend("type" = "integer", "enum" = [1, 2, 3, 4]))]
          guests: Option<i32>,
      }

      #[tokio::main]
      async fn main() -> anthropic::Result<()> {
          let client = Client::from_env()?;

          let search_flights = Tool::strict_for_type::<SearchFlights>("search_flights");

          let search_hotels = Tool::strict_for_type::<SearchHotels>("search_hotels");

          let question = MessageParam::user(
              "Help me plan a trip from New York to Paris for 2 people, departing June 1, 2026",
          );
          let params = MessageCreateParams::builder()
              .model(Model::ClaudeOpus5_6)
              .max_tokens(1024)
              .messages([question])
              .tools([search_flights, search_hotels])
              .build();
          let response = client.messages().create(params).await?;
          println!("{response:#?}");
          Ok(())
      }
      ```
    </CodeGroup>
  </Accordion>
</AccordionGroup>

## Data retention

Strict tool use compiles tool `input_schema` definitions into grammars using the same pipeline as [structured outputs](https://platform.claude.com/docs/en/build-with-claude/structured-outputs). Tool schemas are temporarily cached for up to 24 hours since last use. Prompts and responses are not retained beyond the API response unless a model’s own [data retention requirements](https://platform.claude.com/docs/en/manage-claude/api-and-data-retention#model-specific-data-retention-requirements) apply, or where needed to comply with law or combat misuse.

Strict tool use is HIPAA eligible, but **protected health information (PHI) must not be included in tool schema definitions**. The API caches compiled schemas separately from message content, and these cached schemas do not receive the same PHI protections as prompts and responses. Do not include PHI in `input_schema` property names, `enum` values, `const` values, or `pattern` regular expressions. PHI should only appear in message content (prompts and responses), where it is protected under HIPAA safeguards.

## Next steps

<CardGroup cols={2}>
  <Card title="Web fetch tool" icon="link" href="https://platform.claude.com/docs/en/agents-and-tools/tool-use/web-fetch-tool">
    Fetch and read content from specific URLs to bring live web content into Claude’s context.
  </Card>

  <Card title="Tool use with prompt caching" icon="database" href="https://platform.claude.com/docs/en/agents-and-tools/tool-use/tool-use-with-prompt-caching">
    Cache tool definitions across turns to reduce cost and latency.
  </Card>

  <Card title="Structured outputs" icon="code-brackets" href="https://platform.claude.com/docs/en/build-with-claude/structured-outputs">
    Get validated JSON responses.
  </Card>

  <Card title="Define tools" icon="hammer" href="https://platform.claude.com/docs/en/agents-and-tools/tool-use/define-tools">
    Specify tool schemas, write effective descriptions, and control when Claude calls your tools.
  </Card>
</CardGroup>

## Availability

Strict tool use is available on every model and eligible for HIPAA readiness.

### API support

#### Claude API, [Amazon Bedrock](https://platform.claude.com/docs/en/build-with-claude/claude-in-amazon-bedrock), [Amazon Bedrock (bedrock-runtime)](https://platform.claude.com/docs/en/build-with-claude/claude-on-amazon-bedrock-legacy), [Claude Platform on AWS](https://platform.claude.com/docs/en/build-with-claude/claude-platform-on-aws), [Claude Models on Google Cloud (Anthropic managed)](https://platform.claude.com/docs/en/build-with-claude/claude-models-on-google-cloud/anthropic-managed), [Claude Models on Google Cloud (Google managed)](https://platform.claude.com/docs/en/build-with-claude/claude-models-on-google-cloud/google-managed), [Microsoft Foundry](https://platform.claude.com/docs/en/build-with-claude/claude-in-microsoft-foundry)

| API | Status | Models |
| ----- | ----- | ----- |
| [Messages API](https://platform.claude.com/docs/en/build-with-claude/working-with-messages) | Available | [All models](https://platform.claude.com/docs/en/models/overview) |

### Data handling

[Data handling overview](https://platform.claude.com/docs/en/manage-claude/api-and-data-retention#feature-eligibility)

| Item | Zero data retention | HIPAA |
| ----- | ----- | ----- |
| Status | Eligible (qualified; restrictions apply to [Covered Models](https://platform.claude.com/docs/en/manage-claude/api-and-data-retention#model-specific-data-retention-requirements)) | Eligible |
| Details | Your prompts and Claude’s outputs are not stored. Only the JSON schema is cached, for up to 24 hours since last use. This also covers strict tool use (`strict: true` on tools), which uses the same grammar pipeline. [Learn more](https://platform.claude.com/docs/en/build-with-claude/structured-outputs#data-retention) | PHI must not be included in JSON schema definitions; see PHI handling guidelines. [Learn more](https://platform.claude.com/docs/en/manage-claude/api-and-data-retention#phi-handling-guidelines) |

Applicable endpoints:

* `/v1/messages`