---
title: Text editor tool
url: https://platform.claude.com/docs/en/agents-and-tools/tool-use/text-editor-tool
description: Give Claude the Anthropic-defined text editor tool to view, create, and edit files, and handle its view, str_replace, create, and insert commands.
featureMetadata:
  status: stable
  zdr:
    eligibility: eligible
    note: Restrictions apply to [Covered Models](https://platform.claude.com/docs/en/manage-claude/api-and-data-retention#model-specific-data-retention-requirements). Client-side tool run in your environment.
  supportedModels:
    - claude-fable-5-2
    - claude-mythos-5-2
    - claude-fable-5-1
    - claude-mythos-5-1
    - claude-fable-5
    - claude-mythos-5
    - claude-mythos-preview
    - claude-opus-5-6
    - claude-opus-5-5
    - claude-opus-5
    - claude-sonnet-5-6
    - claude-sonnet-5-5
    - claude-sonnet-5
    - claude-haiku-5-5
    - claude-haiku-4-5-20251001
    - claude-opus-4-8
    - claude-opus-4-7
    - claude-opus-4-6
    - claude-sonnet-4-6
    - claude-opus-4-5-20251101
  supportedPlatforms:
    Claude API: stable
    Amazon Bedrock: stable
    Amazon Bedrock (bedrock-runtime): stable
    Claude Platform on AWS: stable
    Claude Models on Google Cloud (Anthropic managed): stable
    Claude Models on Google Cloud (Google managed): stable
    Microsoft Foundry: stable
---

Claude can use an Anthropic-schema text editor tool to view and modify text files, helping you debug, fix, and improve your code or other text documents. This allows Claude to directly interact with your files, providing hands-on assistance rather than just suggesting changes.

For model support, see the [Tool reference](https://platform.claude.com/docs/en/agents-and-tools/tool-use/tool-reference).

## When to use the text editor tool

Some examples of when to use the text editor tool are:

* **Code debugging:** Have Claude identify and fix bugs in your code, from syntax errors to logic issues.
* **Code refactoring:** Let Claude improve your code structure, readability, and performance through targeted edits.
* **Documentation generation:** Ask Claude to add docstrings, comments, or README files to your code base.
* **Test creation:** Have Claude create unit tests for your code based on its analysis of the implementation.

## Use the text editor tool

Provide the text editor tool (named `str_replace_based_edit_tool`) to Claude using the Messages API.

You can optionally specify a `max_characters` parameter to control truncation when viewing large files.

<Note>
  `max_characters` is only compatible with `text_editor_20250728` and later versions of the text editor tool.
</Note>

<CodeGroup>
  ```bash cURL
  curl https://api.anthropic.com/v1/messages \
    -H "content-type: application/json" \
    -H "x-api-key: $ANTHROPIC_API_KEY" \
    -H "anthropic-version: 2026-10-21" \
    -d '{
      "model": "claude-opus-5-6",
      "max_tokens": 1024,
      "tools": [
        {
          "type": "text_editor_20250728",
          "name": "str_replace_based_edit_tool",
          "max_characters": 10000
        }
      ],
      "messages": [
        {
          "role": "user",
          "content": "There'\''s a syntax error in my primes.py file. Can you help me fix it?"
        }
      ]
    }'
  ```

  ```bash CLI
  ant messages create \
    --model claude-opus-5-6 \
    --max-tokens 1024 \
    --tool '{type: text_editor_20250728, name: str_replace_based_edit_tool, max_characters: 10000}' \
    --message '{role: user, content: There is a syntax error in my primes.py file. Can you help me fix it?}'
  ```

  ```python Python
  client = anthropic.Anthropic()

  response = client.messages.create(
      model="claude-opus-5-6",
      max_tokens=1024,
      tools=[
          {
              "type": "text_editor_20250728",
              "name": "str_replace_based_edit_tool",
              "max_characters": 10000,
          }
      ],
      messages=[
          {
              "role": "user",
              "content": "There's a syntax error in my primes.py file. Can you help me fix it?",
          }
      ],
  )

  print(response)
  ```

  ```typescript TypeScript
  const anthropic = new Anthropic();

  const response = await anthropic.messages.create({
    model: "claude-opus-5-6",
    max_tokens: 1024,
    tools: [
      {
        type: "text_editor_20250728",
        name: "str_replace_based_edit_tool",
        max_characters: 10000
      }
    ],
    messages: [
      {
        role: "user",
        content: "There's a syntax error in my primes.py file. Can you help me fix it?"
      }
    ]
  });

  console.log(response);
  ```

  ```csharp C#
  var client = new AnthropicClient();

  var response = await client.Messages.Create(
      new()
      {
          Model = Model.ClaudeOpus5_6,
          MaxTokens = 1024,
          Tools = [new ToolTextEditor20250728 { MaxCharacters = 10000 }],
          Messages =
          [
              new UserMessageParam
              {
                  Content = "There's a syntax error in my primes.py file. Can you help me fix it?",
              },
          ],
      }
  );

  Console.WriteLine(response);
  ```

  ```go Go
  client := anthropic.NewClient()

  response, err := client.Messages.New(context.TODO(), anthropic.MessageNewParams{
  	Model:     anthropic.ModelClaudeOpus5_6,
  	MaxTokens: 1024,
  	Tools: []anthropic.ToolUnionParam{
  		{OfTextEditor20250728: &anthropic.ToolTextEditor20250728Param{
  			MaxCharacters: anthropic.Int(10000),
  		}},
  	},
  	Messages: []anthropic.MessageParam{
  		anthropic.NewUserMessage(anthropic.NewTextBlock("There's a syntax error in my primes.py file. Can you help me fix it?")),
  	},
  })
  if err != nil {
  	log.Fatal(err)
  }
  fmt.Println(response)
  ```

  ```java Java
  import com.anthropic.models.messages.ToolTextEditor20250728;
  // ...
  void main() {
      AnthropicClient client = AnthropicOkHttpClient.fromEnv();

      ToolTextEditor20250728 editorTool =
          ToolTextEditor20250728.builder()
              .maxCharacters(10000L)
              .build();

      MessageCreateParams params = MessageCreateParams.builder()
          .model(Model.CLAUDE_OPUS_5_6)
          .maxTokens(1024)
          .addTool(editorTool)
          .addUserMessage("There's a syntax error in my primes.py file. Can you help me fix it?")
          .build();

      Message message = client.messages().create(params);
      IO.println(message);
  }
  ```

  ```php PHP
  $client = new Client();

  $response = $client->messages->create(
      model: Model::CLAUDE_OPUS_5_6,
      maxTokens: 1024,
      tools: [ToolTextEditor20250728::with(maxCharacters: 10000)],
      messages: [
          [
              'role' => 'user',
              'content' => "There's a syntax error in my primes.py file. Can you help me fix it?",
          ],
      ],
  );

  echo $response;
  ```

  ```ruby Ruby
  client = Anthropic::Client.new

  response = client.messages.create(
    model: Anthropic::Model::CLAUDE_OPUS_5_6,
    max_tokens: 1024,
    tools: [
      {
        type: "text_editor_20250728",
        name: "str_replace_based_edit_tool",
        max_characters: 10000
      }
    ],
    messages: [
      {
        role: "user",
        content: "There's a syntax error in my primes.py file. Can you help me fix it?"
      }
    ]
  )

  puts response
  ```

  ```rust Rust
  let client = Client::from_env()?;

  let question =
      MessageParam::user("There's a syntax error in my primes.py file. Can you help me fix it?");
  let params = MessageCreateParams::builder()
      .model(Model::ClaudeOpus5_6)
      .max_tokens(1024)
      .messages([question])
      .add_tool(ToolTextEditor20250728::new().max_characters(10000))
      .build();
  let response = client.messages().create(params).await?;
  println!("{response:#?}");
  ```
</CodeGroup>

Use the text editor tool in the following way:

<Steps>
  <Step title="Provide Claude with the text editor tool and a user prompt">
    * Include the text editor tool in your API request.
    * Provide a user prompt that might require examining or modifying files, such as “Can you fix the syntax error in my code?”
  </Step>

  <Step title="Claude uses the tool to examine files or directories">
    * Claude assesses what it needs to look at and uses the `view` command to examine file contents or list directory contents.
    * The API response contains a `tool_use` content block with the `view` command.
  </Step>

  <Step title="Run the view command and return results">
    * Extract the file or directory path from Claude’s tool use request.
    * Read the file’s contents or list the directory contents.
    * If you specified a `max_characters` parameter in the tool configuration, truncate the file contents to that length.
    * Return the results to Claude by continuing the conversation with a new `user` message containing a `tool_result` content block.
  </Step>

  <Step title="Claude uses the tool to modify files">
    * After examining the file or directory, Claude might use a command such as `str_replace` to make changes or `insert` to add text at a specific line number.
    * If Claude uses the `str_replace` command, Claude constructs a properly formatted tool use request with the old text and new text to replace it with.
  </Step>

  <Step title="Make the edit and return results">
    * Extract the file path, old text, and new text from Claude’s tool use request.
    * Perform the text replacement in the file.
    * Return the results to Claude.
  </Step>

  <Step title="Claude provides its analysis and explanation">
    * After examining and possibly editing the files, Claude provides a complete explanation of what it found and what changes it made.
  </Step>
</Steps>

### Text editor tool commands

The text editor tool supports several commands for viewing and modifying files:

#### view

The `view` command allows Claude to examine the contents of a file or list the contents of a directory. It can read the entire file or a specific range of lines.

Parameters:

* `command`: Must be `view`
* `path`: The path to the file or directory to view
* `view_range` (optional): An array of two integers specifying the start and end line numbers to view. Line numbers are 1-indexed, and -1 for the end line means read to the end of the file. This parameter only applies when viewing files, not directories.

<Accordion title="Example view commands">
  Example for viewing a file:

  ```json
  {
    "type": "tool_use",
    "id": "toolu_01A09q90qw90lq917835lq9",
    "name": "str_replace_based_edit_tool",
    "input": {
      "command": "view",
      "path": "primes.py"
    }
  }
  ```

  Example for viewing a directory:

  ```json
  {
    "type": "tool_use",
    "id": "toolu_02B19r91rw91mr917835mr9",
    "name": "str_replace_based_edit_tool",
    "input": {
      "command": "view",
      "path": "src/"
    }
  }
  ```
</Accordion>

#### str\_replace

The `str_replace` command allows Claude to replace a specific string in a file with a new string. This is used for making precise edits.

Parameters:

* `command`: Must be `str_replace`
* `path`: The path to the file to modify
* `old_str`: The text to replace (must match exactly, including whitespace and indentation)
* `new_str`: The new text to insert in place of the old text

<Accordion title="Example str_replace command">
  ```json
  {
    "type": "tool_use",
    "id": "toolu_01A09q90qw90lq917835lq9",
    "name": "str_replace_based_edit_tool",
    "input": {
      "command": "str_replace",
      "path": "primes.py",
      "old_str": "for num in range(2, limit + 1)",
      "new_str": "for num in range(2, limit + 1):"
    }
  }
  ```
</Accordion>

#### create

The `create` command allows Claude to create a new file with specified content.

Parameters:

* `command`: Must be `create`
* `path`: The path where the new file should be created
* `file_text`: The content to write to the new file

<Accordion title="Example create command">
  ```json
  {
    "type": "tool_use",
    "id": "toolu_01A09q90qw90lq917835lq9",
    "name": "str_replace_based_edit_tool",
    "input": {
      "command": "create",
      "path": "test_primes.py",
      "file_text": "import unittest\nimport primes\n\nclass TestPrimes(unittest.TestCase):\n    def test_is_prime(self):\n        self.assertTrue(primes.is_prime(2))\n        self.assertTrue(primes.is_prime(3))\n        self.assertFalse(primes.is_prime(4))\n\nif __name__ == '__main__':\n    unittest.main()"
    }
  }
  ```
</Accordion>

#### insert

The `insert` command allows Claude to insert text at a specific location in a file.

Parameters:

* `command`: Must be `insert`
* `path`: The path to the file to modify
* `insert_line`: The line number after which to insert the text (0 for beginning of file)
* `insert_text`: The text to insert

<Accordion title="Example insert command">
  ```json
  {
    "type": "tool_use",
    "id": "toolu_01A09q90qw90lq917835lq9",
    "name": "str_replace_based_edit_tool",
    "input": {
      "command": "insert",
      "path": "primes.py",
      "insert_line": 0,
      "insert_text": "\"\"\"Module for working with prime numbers.\n\nThis module provides functions to check if a number is prime\nand to generate a list of prime numbers up to a given limit.\n\"\"\"\n"
    }
  }
  ```
</Accordion>

### Example: Fixing a syntax error with the text editor tool

This example demonstrates how Claude uses the text editor tool to fix a syntax error in a Python file.

First, your application provides Claude with the text editor tool and a prompt to fix a syntax error:

<CodeGroup>
  ```bash cURL
  curl https://api.anthropic.com/v1/messages \
    -H "content-type: application/json" \
    -H "x-api-key: $ANTHROPIC_API_KEY" \
    -H "anthropic-version: 2026-10-21" \
    -d '{
      "model": "claude-opus-5-6",
      "max_tokens": 1024,
      "tools": [
        {
          "type": "text_editor_20250728",
          "name": "str_replace_based_edit_tool"
        }
      ],
      "messages": [
        {
          "role": "user",
          "content": "There'\''s a syntax error in my primes.py file. Can you help me fix it?"
        }
      ]
    }'
  ```

  ```bash CLI
  ant messages create \
    --model claude-opus-5-6 \
    --max-tokens 1024 \
    --tool '{type: text_editor_20250728, name: str_replace_based_edit_tool}' \
    --message '{role: user, content: There is a syntax error in my primes.py file. Can you help me fix it?}'
  ```

  ```python Python
  client = anthropic.Anthropic()

  response = client.messages.create(
      model="claude-opus-5-6",
      max_tokens=1024,
      tools=[{"type": "text_editor_20250728", "name": "str_replace_based_edit_tool"}],
      messages=[
          {
              "role": "user",
              "content": "There's a syntax error in my primes.py file. Can you help me fix it?",
          }
      ],
  )

  print(response)
  ```

  ```typescript TypeScript
  const anthropic = new Anthropic();

  const response = await anthropic.messages.create({
    model: "claude-opus-5-6",
    max_tokens: 1024,
    tools: [
      {
        type: "text_editor_20250728",
        name: "str_replace_based_edit_tool"
      }
    ],
    messages: [
      {
        role: "user",
        content: "There's a syntax error in my primes.py file. Can you help me fix it?"
      }
    ]
  });

  console.log(response);
  ```

  ```csharp C#
  var client = new AnthropicClient();

  var response = await client.Messages.Create(
      new()
      {
          Model = Model.ClaudeOpus5_6,
          MaxTokens = 1024,
          Tools = [new ToolTextEditor20250728()],
          Messages =
          [
              new UserMessageParam
              {
                  Content = "There's a syntax error in my primes.py file. Can you help me fix it?",
              },
          ],
      }
  );

  Console.WriteLine(response);
  ```

  ```go Go
  client := anthropic.NewClient()

  response, err := client.Messages.New(context.TODO(), anthropic.MessageNewParams{
  	Model:     anthropic.ModelClaudeOpus5_6,
  	MaxTokens: 1024,
  	Tools: []anthropic.ToolUnionParam{
  		{OfTextEditor20250728: &anthropic.ToolTextEditor20250728Param{}},
  	},
  	Messages: []anthropic.MessageParam{
  		anthropic.NewUserMessage(anthropic.NewTextBlock("There's a syntax error in my primes.py file. Can you help me fix it?")),
  	},
  })
  if err != nil {
  	log.Fatal(err)
  }
  fmt.Println(response)
  ```

  ```java Java
  import com.anthropic.models.messages.ToolTextEditor20250728;
  // ...
  void main() {
      AnthropicClient client = AnthropicOkHttpClient.fromEnv();

      ToolTextEditor20250728 editorTool =
          ToolTextEditor20250728.builder().build();

      MessageCreateParams params = MessageCreateParams.builder()
          .model(Model.CLAUDE_OPUS_5_6)
          .maxTokens(1024)
          .addTool(editorTool)
          .addUserMessage("There's a syntax error in my primes.py file. Can you help me fix it?")
          .build();

      Message message = client.messages().create(params);
      IO.println(message);
  }
  ```

  ```php PHP
  $client = new Client();

  $response = $client->messages->create(
      model: Model::CLAUDE_OPUS_5_6,
      maxTokens: 1024,
      tools: [new ToolTextEditor20250728()],
      messages: [
          [
              'role' => 'user',
              'content' => "There's a syntax error in my primes.py file. Can you help me fix it?",
          ],
      ],
  );

  echo $response;
  ```

  ```ruby Ruby
  client = Anthropic::Client.new

  response = client.messages.create(
    model: Anthropic::Model::CLAUDE_OPUS_5_6,
    max_tokens: 1024,
    tools: [{type: "text_editor_20250728", name: "str_replace_based_edit_tool"}],
    messages: [
      {
        role: "user",
        content: "There's a syntax error in my primes.py file. Can you help me fix it?"
      }
    ]
  )

  puts response
  ```

  ```rust Rust
  let client = Client::from_env()?;

  let question =
      MessageParam::user("There's a syntax error in my primes.py file. Can you help me fix it?");
  let params = MessageCreateParams::builder()
      .model(Model::ClaudeOpus5_6)
      .max_tokens(1024)
      .messages([question])
      .add_tool(ToolTextEditor20250728::new())
      .build();
  let response = client.messages().create(params).await?;
  println!("{response:#?}");
  ```
</CodeGroup>

Claude uses the text editor tool first to view the file:

```json Output
{
  "id": "msg_01XAbCDeFgHiJkLmNoPQrStU",
  "model": "claude-opus-5-6",
  "stop_reason": "tool_use",
  "role": "assistant",
  "content": [
    {
      "type": "text",
      "text": "I'll help you fix the syntax error in your primes.py file. First, let me take a look at the file to identify the issue."
    },
    {
      "type": "tool_use",
      "id": "toolu_01AbCdEfGhIjKlMnOpQrStU",
      "name": "str_replace_based_edit_tool",
      "input": {
        "command": "view",
        "path": "primes.py"
      }
    }
  ]
}
```

Your application should then read the file and return its contents to Claude:

<CodeGroup>
  ```bash cURL
  curl https://api.anthropic.com/v1/messages \
    -H "content-type: application/json" \
    -H "x-api-key: $ANTHROPIC_API_KEY" \
    -H "anthropic-version: 2026-10-21" \
    -d '{
      "model": "claude-opus-5-6",
      "max_tokens": 1024,
      "tools": [
        {
          "type": "text_editor_20250728",
          "name": "str_replace_based_edit_tool"
        }
      ],
      "messages": [
        {
          "role": "user",
          "content": "There'\''s a syntax error in my primes.py file. Can you help me fix it?"
        },
        {
          "role": "assistant",
          "content": [
            {
              "type": "text",
              "text": "I'\''ll help you fix the syntax error in your primes.py file. First, let me take a look at the file to identify the issue."
            },
            {
              "type": "tool_use",
              "id": "toolu_01AbCdEfGhIjKlMnOpQrStU",
              "name": "str_replace_based_edit_tool",
              "input": {
                "command": "view",
                "path": "primes.py"
              }
            }
          ]
        },
        {
          "role": "user",
          "content": [
            {
              "type": "tool_result",
              "tool_use_id": "toolu_01AbCdEfGhIjKlMnOpQrStU",
              "content": "1: def is_prime(n):\n2:     \"\"\"Check if a number is prime.\"\"\"\n3:     if n <= 1:\n4:         return False\n5:     if n <= 3:\n6:         return True\n7:     if n % 2 == 0 or n % 3 == 0:\n8:         return False\n9:     i = 5\n10:     while i * i <= n:\n11:         if n % i == 0 or n % (i + 2) == 0:\n12:             return False\n13:         i += 6\n14:     return True\n15: \n16: def get_primes(limit):\n17:     \"\"\"Generate a list of prime numbers up to the given limit.\"\"\"\n18:     primes = []\n19:     for num in range(2, limit + 1)\n20:         if is_prime(num):\n21:             primes.append(num)\n22:     return primes\n23: \n24: def main():\n25:     \"\"\"Main function to demonstrate prime number generation.\"\"\"\n26:     limit = 100\n27:     prime_list = get_primes(limit)\n28:     print(f\"Prime numbers up to {limit}:\")\n29:     print(prime_list)\n30:     print(f\"Found {len(prime_list)} prime numbers.\")\n31: \n32: if __name__ == \"__main__\":\n33:     main()"
            }
          ]
        }
      ]
    }'
  ```

  ```bash CLI
  ant messages create <<'YAML'
  model: claude-opus-5-6
  max_tokens: 1024
  tools:
    - type: text_editor_20250728
      name: str_replace_based_edit_tool
  messages:
    - role: user
      content: There's a syntax error in my primes.py file. Can you help me fix it?
    - role: assistant
      content:
        - type: text
          text: >-
            I'll help you fix the syntax error in your primes.py file. First,
            let me take a look at the file to identify the issue.
        - type: tool_use
          id: toolu_01AbCdEfGhIjKlMnOpQrStU
          name: str_replace_based_edit_tool
          input:
            command: view
            path: primes.py
    - role: user
      content:
        - type: tool_result
          tool_use_id: toolu_01AbCdEfGhIjKlMnOpQrStU
          content: |-
            1: def is_prime(n):
            2:     """Check if a number is prime."""
            3:     if n <= 1:
            4:         return False
            5:     if n <= 3:
            6:         return True
            7:     if n % 2 == 0 or n % 3 == 0:
            8:         return False
            9:     i = 5
            10:     while i * i <= n:
            11:         if n % i == 0 or n % (i + 2) == 0:
            12:             return False
            13:         i += 6
            14:     return True
            15:
            16: def get_primes(limit):
            17:     """Generate a list of prime numbers up to the given limit."""
            18:     primes = []
            19:     for num in range(2, limit + 1)
            20:         if is_prime(num):
            21:             primes.append(num)
            22:     return primes
            23:
            24: def main():
            25:     """Main function to demonstrate prime number generation."""
            26:     limit = 100
            27:     prime_list = get_primes(limit)
            28:     print(f"Prime numbers up to {limit}:")
            29:     print(prime_list)
            30:     print(f"Found {len(prime_list)} prime numbers.")
            31:
            32: if __name__ == "__main__":
            33:     main()
  YAML
  ```

  ```python Python
  client = anthropic.Anthropic()

  response = client.messages.create(
      model="claude-opus-5-6",
      max_tokens=1024,
      tools=[{"type": "text_editor_20250728", "name": "str_replace_based_edit_tool"}],
      messages=[
          {
              "role": "user",
              "content": "There's a syntax error in my primes.py file. Can you help me fix it?",
          },
          {
              "role": "assistant",
              "content": [
                  {
                      "type": "text",
                      "text": "I'll help you fix the syntax error in your primes.py file. First, let me take a look at the file to identify the issue.",
                  },
                  {
                      "type": "tool_use",
                      "id": "toolu_01AbCdEfGhIjKlMnOpQrStU",
                      "name": "str_replace_based_edit_tool",
                      "input": {"command": "view", "path": "primes.py"},
                  },
              ],
          },
          {
              "role": "user",
              "content": [
                  {
                      "type": "tool_result",
                      "tool_use_id": "toolu_01AbCdEfGhIjKlMnOpQrStU",
                      "content": '1: def is_prime(n):\n2:     """Check if a number is prime."""\n3:     if n <= 1:\n4:         return False\n5:     if n <= 3:\n6:         return True\n7:     if n % 2 == 0 or n % 3 == 0:\n8:         return False\n9:     i = 5\n10:     while i * i <= n:\n11:         if n % i == 0 or n % (i + 2) == 0:\n12:             return False\n13:         i += 6\n14:     return True\n15: \n16: def get_primes(limit):\n17:     """Generate a list of prime numbers up to the given limit."""\n18:     primes = []\n19:     for num in range(2, limit + 1)\n20:         if is_prime(num):\n21:             primes.append(num)\n22:     return primes\n23: \n24: def main():\n25:     """Main function to demonstrate prime number generation."""\n26:     limit = 100\n27:     prime_list = get_primes(limit)\n28:     print(f"Prime numbers up to {limit}:")\n29:     print(prime_list)\n30:     print(f"Found {len(prime_list)} prime numbers.")\n31: \n32: if __name__ == "__main__":\n33:     main()',
                  }
              ],
          },
      ],
  )

  print(response)
  ```

  ```typescript TypeScript
  const anthropic = new Anthropic();

  const response = await anthropic.messages.create({
    model: "claude-opus-5-6",
    max_tokens: 1024,
    tools: [
      {
        type: "text_editor_20250728",
        name: "str_replace_based_edit_tool"
      }
    ],
    messages: [
      {
        role: "user",
        content: "There's a syntax error in my primes.py file. Can you help me fix it?"
      },
      {
        role: "assistant",
        content: [
          {
            type: "text",
            text: "I'll help you fix the syntax error in your primes.py file. First, let me take a look at the file to identify the issue."
          },
          {
            type: "tool_use",
            id: "toolu_01AbCdEfGhIjKlMnOpQrStU",
            name: "str_replace_based_edit_tool",
            input: {
              command: "view",
              path: "primes.py"
            }
          }
        ]
      },
      {
        role: "user",
        content: [
          {
            type: "tool_result",
            tool_use_id: "toolu_01AbCdEfGhIjKlMnOpQrStU",
            content:
              '1: def is_prime(n):\n2:     """Check if a number is prime."""\n3:     if n <= 1:\n4:         return False\n5:     if n <= 3:\n6:         return True\n7:     if n % 2 == 0 or n % 3 == 0:\n8:         return False\n9:     i = 5\n10:     while i * i <= n:\n11:         if n % i == 0 or n % (i + 2) == 0:\n12:             return False\n13:         i += 6\n14:     return True\n15: \n16: def get_primes(limit):\n17:     """Generate a list of prime numbers up to the given limit."""\n18:     primes = []\n19:     for num in range(2, limit + 1)\n20:         if is_prime(num):\n21:             primes.append(num)\n22:     return primes\n23: \n24: def main():\n25:     """Main function to demonstrate prime number generation."""\n26:     limit = 100\n27:     prime_list = get_primes(limit)\n28:     print(f"Prime numbers up to {limit}:")\n29:     print(prime_list)\n30:     print(f"Found {len(prime_list)} prime numbers.")\n31: \n32: if __name__ == "__main__":\n33:     main()'
          }
        ]
      }
    ]
  });

  console.log(response);
  ```

  ```csharp C#
  var client = new AnthropicClient();

  var response = await client.Messages.Create(
      new()
      {
          Model = Model.ClaudeOpus5_6,
          MaxTokens = 1024,
          Tools = [new ToolTextEditor20250728()],
          Messages =
          [
              new UserMessageParam
              {
                  Content = "There's a syntax error in my primes.py file. Can you help me fix it?",
              },
              new AssistantMessageParam
              {
                  Content = new List<ContentBlockParam>
                  {
                      new ContentBlockParam(new TextBlockParam()
                      {
                          Text = "I'll help you fix the syntax error in your primes.py file. First, let me take a look at the file to identify the issue.",
                      }),
                      new ContentBlockParam(new ToolUseBlockParam()
                      {
                          ID = "toolu_01AbCdEfGhIjKlMnOpQrStU",
                          Name = "str_replace_based_edit_tool",
                          Input = new Dictionary<string, JsonElement>
                          {
                              ["command"] = JsonSerializer.SerializeToElement("view"),
                              ["path"] = JsonSerializer.SerializeToElement("primes.py"),
                          },
                      }),
                  },
              },
              new UserMessageParam
              {
                  Content = new List<ContentBlockParam>
                  {
                      new ContentBlockParam(new ToolResultBlockParam()
                      {
                          ToolUseID = "toolu_01AbCdEfGhIjKlMnOpQrStU",
                          Content = "1: def is_prime(n):\n2:     \"\"\"Check if a number is prime.\"\"\"\n3:     if n <= 1:\n4:         return False\n5:     if n <= 3:\n6:         return True\n7:     if n % 2 == 0 or n % 3 == 0:\n8:         return False\n9:     i = 5\n10:     while i * i <= n:\n11:         if n % i == 0 or n % (i + 2) == 0:\n12:             return False\n13:         i += 6\n14:     return True\n15: \n16: def get_primes(limit):\n17:     \"\"\"Generate a list of prime numbers up to the given limit.\"\"\"\n18:     primes = []\n19:     for num in range(2, limit + 1)\n20:         if is_prime(num):\n21:             primes.append(num)\n22:     return primes\n23: \n24: def main():\n25:     \"\"\"Main function to demonstrate prime number generation.\"\"\"\n26:     limit = 100\n27:     prime_list = get_primes(limit)\n28:     print(f\"Prime numbers up to {limit}:\")\n29:     print(prime_list)\n30:     print(f\"Found {len(prime_list)} prime numbers.\")\n31: \n32: if __name__ == \"__main__\":\n33:     main()",
                      }),
                  },
              },
          ],
      }
  );

  Console.WriteLine(response);
  ```

  ```go Go
  client := anthropic.NewClient()

  response, err := client.Messages.New(context.TODO(), anthropic.MessageNewParams{
  	Model:     anthropic.ModelClaudeOpus5_6,
  	MaxTokens: 1024,
  	Tools: []anthropic.ToolUnionParam{
  		{OfTextEditor20250728: &anthropic.ToolTextEditor20250728Param{}},
  	},
  	Messages: []anthropic.MessageParam{
  		anthropic.NewUserMessage(anthropic.NewTextBlock("There's a syntax error in my primes.py file. Can you help me fix it?")),
  		anthropic.NewAssistantMessage(
  			anthropic.NewTextBlock("I'll help you fix the syntax error in your primes.py file. First, let me take a look at the file to identify the issue."),
  			anthropic.NewToolUseBlock(
  				"toolu_01AbCdEfGhIjKlMnOpQrStU",
  				map[string]any{"command": "view", "path": "primes.py"},
  				"str_replace_based_edit_tool",
  			),
  		),
  		anthropic.NewUserMessage(
  			anthropic.NewToolResultBlock(
  				"toolu_01AbCdEfGhIjKlMnOpQrStU",
  				"1: def is_prime(n):\n2:     \"\"\"Check if a number is prime.\"\"\"\n3:     if n <= 1:\n4:         return False\n5:     if n <= 3:\n6:         return True\n7:     if n % 2 == 0 or n % 3 == 0:\n8:         return False\n9:     i = 5\n10:     while i * i <= n:\n11:         if n % i == 0 or n % (i + 2) == 0:\n12:             return False\n13:         i += 6\n14:     return True\n15: \n16: def get_primes(limit):\n17:     \"\"\"Generate a list of prime numbers up to the given limit.\"\"\"\n18:     primes = []\n19:     for num in range(2, limit + 1)\n20:         if is_prime(num):\n21:             primes.append(num)\n22:     return primes\n23: \n24: def main():\n25:     \"\"\"Main function to demonstrate prime number generation.\"\"\"\n26:     limit = 100\n27:     prime_list = get_primes(limit)\n28:     print(f\"Prime numbers up to {limit}:\")\n29:     print(prime_list)\n30:     print(f\"Found {len(prime_list)} prime numbers.\")\n31: \n32: if __name__ == \"__main__\":\n33:     main()",
  				false,
  			),
  		),
  	},
  })
  if err != nil {
  	log.Fatal(err)
  }
  fmt.Println(response)
  ```

  ```java Java
  AnthropicClient client = AnthropicOkHttpClient.fromEnv();

  MessageCreateParams params = MessageCreateParams.builder()
      .model(Model.CLAUDE_OPUS_5_6)
      .maxTokens(1024)
      .addTool(ToolTextEditor20250728.builder().build())
      .addUserMessage("There's a syntax error in my primes.py file. Can you help me fix it?")
      .addAssistantMessageOfContentBlockParams(
          List.of(
              ContentBlockParam.ofText(
                  TextBlockParam.builder()
                      .text("I'll help you fix the syntax error in your primes.py file. First, let me take a look at the file to identify the issue.")
                      .build()
              ),
              ContentBlockParam.ofToolUse(
                  ToolUseBlockParam.builder()
                      .id("toolu_01AbCdEfGhIjKlMnOpQrStU")
                      .name("str_replace_based_edit_tool")
                      .input(
                          ToolUseBlockParam.Input.builder()
                              .putAdditionalProperty("command", JsonValue.from("view"))
                              .putAdditionalProperty("path", JsonValue.from("primes.py"))
                              .build()
                      )
                      .build()
              )
          )
      )
      .addUserMessageOfContentBlockParams(
          List.of(
              ContentBlockParam.ofToolResult(
                  ToolResultBlockParam.builder()
                      .toolUseId("toolu_01AbCdEfGhIjKlMnOpQrStU")
                      .content("1: def is_prime(n):\n2:     \"\"\"Check if a number is prime.\"\"\"\n3:     if n <= 1:\n4:         return False\n5:     if n <= 3:\n6:         return True\n7:     if n % 2 == 0 or n % 3 == 0:\n8:         return False\n9:     i = 5\n10:     while i * i <= n:\n11:         if n % i == 0 or n % (i + 2) == 0:\n12:             return False\n13:         i += 6\n14:     return True\n15: \n16: def get_primes(limit):\n17:     \"\"\"Generate a list of prime numbers up to the given limit.\"\"\"\n18:     primes = []\n19:     for num in range(2, limit + 1)\n20:         if is_prime(num):\n21:             primes.append(num)\n22:     return primes\n23: \n24: def main():\n25:     \"\"\"Main function to demonstrate prime number generation.\"\"\"\n26:     limit = 100\n27:     prime_list = get_primes(limit)\n28:     print(f\"Prime numbers up to {limit}:\")\n29:     print(prime_list)\n30:     print(f\"Found {len(prime_list)} prime numbers.\")\n31: \n32: if __name__ == \"__main__\":\n33:     main()")
                      .build()
              )
          )
      )
      .build();

  Message message = client.messages().create(params);
  System.out.println(message);
  ```

  ```php PHP
  $client = new Client();

  $response = $client->messages->create(
      model: Model::CLAUDE_OPUS_5_6,
      maxTokens: 1024,
      tools: [new ToolTextEditor20250728()],
      messages: [
          [
              'role' => 'user',
              'content' => "There's a syntax error in my primes.py file. Can you help me fix it?",
          ],
          [
              'role' => 'assistant',
              'content' => [
                  [
                      'type' => 'text',
                      'text' => "I'll help you fix the syntax error in your primes.py file. First, let me take a look at the file to identify the issue.",
                  ],
                  [
                      'type' => 'tool_use',
                      'id' => 'toolu_01AbCdEfGhIjKlMnOpQrStU',
                      'name' => 'str_replace_based_edit_tool',
                      'input' => ['command' => 'view', 'path' => 'primes.py'],
                  ],
              ],
          ],
          [
              'role' => 'user',
              'content' => [
                  [
                      'type' => 'tool_result',
                      'tool_use_id' => 'toolu_01AbCdEfGhIjKlMnOpQrStU',
                      'content' => "1: def is_prime(n):\n2:     \"\"\"Check if a number is prime.\"\"\"\n3:     if n <= 1:\n4:         return False\n5:     if n <= 3:\n6:         return True\n7:     if n % 2 == 0 or n % 3 == 0:\n8:         return False\n9:     i = 5\n10:     while i * i <= n:\n11:         if n % i == 0 or n % (i + 2) == 0:\n12:             return False\n13:         i += 6\n14:     return True\n15: \n16: def get_primes(limit):\n17:     \"\"\"Generate a list of prime numbers up to the given limit.\"\"\"\n18:     primes = []\n19:     for num in range(2, limit + 1)\n20:         if is_prime(num):\n21:             primes.append(num)\n22:     return primes\n23: \n24: def main():\n25:     \"\"\"Main function to demonstrate prime number generation.\"\"\"\n26:     limit = 100\n27:     prime_list = get_primes(limit)\n28:     print(f\"Prime numbers up to {limit}:\")\n29:     print(prime_list)\n30:     print(f\"Found {len(prime_list)} prime numbers.\")\n31: \n32: if __name__ == \"__main__\":\n33:     main()",
                  ],
              ],
          ],
      ],
  );

  echo $response;
  ```

  ```ruby Ruby
  client = Anthropic::Client.new

  response = client.messages.create(
    model: Anthropic::Model::CLAUDE_OPUS_5_6,
    max_tokens: 1024,
    tools: [{type: "text_editor_20250728", name: "str_replace_based_edit_tool"}],
    messages: [
      {
        role: "user",
        content: "There's a syntax error in my primes.py file. Can you help me fix it?"
      },
      {
        role: "assistant",
        content: [
          {
            type: "text",
            text: "I'll help you fix the syntax error in your primes.py file. First, let me take a look at the file to identify the issue."
          },
          {
            type: "tool_use",
            id: "toolu_01AbCdEfGhIjKlMnOpQrStU",
            name: "str_replace_based_edit_tool",
            input: {command: "view", path: "primes.py"}
          }
        ]
      },
      {
        role: "user",
        content: [
          {
            type: "tool_result",
            tool_use_id: "toolu_01AbCdEfGhIjKlMnOpQrStU",
            content: "1: def is_prime(n):\n2:     \"\"\"Check if a number is prime.\"\"\"\n3:     if n <= 1:\n4:         return False\n5:     if n <= 3:\n6:         return True\n7:     if n % 2 == 0 or n % 3 == 0:\n8:         return False\n9:     i = 5\n10:     while i * i <= n:\n11:         if n % i == 0 or n % (i + 2) == 0:\n12:             return False\n13:         i += 6\n14:     return True\n15: \n16: def get_primes(limit):\n17:     \"\"\"Generate a list of prime numbers up to the given limit.\"\"\"\n18:     primes = []\n19:     for num in range(2, limit + 1)\n20:         if is_prime(num):\n21:             primes.append(num)\n22:     return primes\n23: \n24: def main():\n25:     \"\"\"Main function to demonstrate prime number generation.\"\"\"\n26:     limit = 100\n27:     prime_list = get_primes(limit)\n28:     print(f\"Prime numbers up to {limit}:\")\n29:     print(prime_list)\n30:     print(f\"Found {len(prime_list)} prime numbers.\")\n31: \n32: if __name__ == \"__main__\":\n33:     main()"
          }
        ]
      }
    ]
  )

  puts response
  ```

  ```rust Rust
  const PRIMES_PY: &str = r#"1: def is_prime(n):
  2:     """Check if a number is prime."""
  3:     if n <= 1:
  4:         return False
  5:     if n <= 3:
  6:         return True
  7:     if n % 2 == 0 or n % 3 == 0:
  8:         return False
  9:     i = 5
  10:     while i * i <= n:
  11:         if n % i == 0 or n % (i + 2) == 0:
  12:             return False
  13:         i += 6
  14:     return True
  15:
  16: def get_primes(limit):
  17:     """Generate a list of prime numbers up to the given limit."""
  18:     primes = []
  19:     for num in range(2, limit + 1)
  20:         if is_prime(num):
  21:             primes.append(num)
  22:     return primes
  23:
  24: def main():
  25:     """Main function to demonstrate prime number generation."""
  26:     limit = 100
  27:     prime_list = get_primes(limit)
  28:     print(f"Prime numbers up to {limit}:")
  29:     print(prime_list)
  30:     print(f"Found {len(prime_list)} prime numbers.")
  31:
  32: if __name__ == "__main__":
  33:     main()"#;

  #[tokio::main]
  async fn main() -> anthropic::Result<()> {
      let client = Client::from_env()?;

      let reply = "I'll help you fix the syntax error in your primes.py file. First, let me take \
          a look at the file to identify the issue.";
      let call = ToolUseBlockParam::builder()
          .id("toolu_01AbCdEfGhIjKlMnOpQrStU")
          .name("str_replace_based_edit_tool")
          .input(json!({ "command": "view", "path": "primes.py" }))
          .build();
      let result = ContentBlockParam::tool_result(&call.id, PRIMES_PY);
      let messages = [
          MessageParam::user("There's a syntax error in my primes.py file. Can you help me fix it?"),
          MessageParam::assistant([ContentBlockParam::text(reply), call.into()]),
          MessageParam::user([result]),
      ];

      let params = MessageCreateParams::builder()
          .model(Model::ClaudeOpus5_6)
          .max_tokens(1024)
          .messages(messages)
          .add_tool(ToolTextEditor20250728::new())
          .build();
      let response = client.messages().create(params).await?;
      println!("{response:#?}");
      Ok(())
  }
  ```
</CodeGroup>

<Tip>
  **Line numbers**

  In the preceding example, the `view` tool result includes file contents with line numbers prepended to each line (for example, “1: def is\_prime(n):”). Line numbers are not required, but they are essential for successfully using the `view_range` parameter to examine specific sections of files and the `insert_line` parameter to add content at precise locations.
</Tip>

Claude identifies the syntax error and uses the `str_replace` command to fix it:

```json Output
{
  "id": "msg_01VwXyZAbCdEfGhIjKlMnO",
  "model": "claude-opus-5-6",
  "stop_reason": "tool_use",
  "role": "assistant",
  "content": [
    {
      "type": "text",
      "text": "I found the syntax error in your primes.py file. In the `get_primes` function, there is a missing colon (:) at the end of the for loop line. Let me fix that for you."
    },
    {
      "type": "tool_use",
      "id": "toolu_01PqRsTuVwXyZAbCdEfGh",
      "name": "str_replace_based_edit_tool",
      "input": {
        "command": "str_replace",
        "path": "primes.py",
        "old_str": "    for num in range(2, limit + 1)",
        "new_str": "    for num in range(2, limit + 1):"
      }
    }
  ]
}
```

Your application should then make the edit and return the result:

<CodeGroup>
  ```bash cURL
  curl https://api.anthropic.com/v1/messages \
    -H "content-type: application/json" \
    -H "x-api-key: $ANTHROPIC_API_KEY" \
    -H "anthropic-version: 2026-10-21" \
    -d '{
      "model": "claude-opus-5-6",
      "max_tokens": 1024,
      "tools": [
        {
          "type": "text_editor_20250728",
          "name": "str_replace_based_edit_tool"
        }
      ],
      "messages": [
        {
          "role": "assistant",
          "content": [
            {
              "type": "text",
              "text": "I found the syntax error in your primes.py file. In the `get_primes` function, there is a missing colon (:) at the end of the for loop line. Let me fix that for you."
            },
            {
              "type": "tool_use",
              "id": "toolu_01PqRsTuVwXyZAbCdEfGh",
              "name": "str_replace_based_edit_tool",
              "input": {
                "command": "str_replace",
                "path": "primes.py",
                "old_str": "    for num in range(2, limit + 1)",
                "new_str": "    for num in range(2, limit + 1):"
              }
            }
          ]
        },
        {
          "role": "user",
          "content": [
            {
              "type": "tool_result",
              "tool_use_id": "toolu_01PqRsTuVwXyZAbCdEfGh",
              "content": "Successfully replaced text at exactly one location."
            }
          ]
        }
      ]
    }'
  ```

  ```bash CLI
  ant messages create <<'YAML'
  model: claude-opus-5-6
  max_tokens: 1024
  tools:
    - type: text_editor_20250728
      name: str_replace_based_edit_tool
  messages:
    # Previous messages...
    - role: assistant
      content:
        - type: text
          text: >-
            I found the syntax error in your primes.py file. In the `get_primes`
            function, there is a missing colon (:) at the end of the for loop
            line. Let me fix that for you.
        - type: tool_use
          id: toolu_01PqRsTuVwXyZAbCdEfGh
          name: str_replace_based_edit_tool
          input:
            command: str_replace
            path: primes.py
            old_str: "    for num in range(2, limit + 1)"
            new_str: "    for num in range(2, limit + 1):"
    - role: user
      content:
        - type: tool_result
          tool_use_id: toolu_01PqRsTuVwXyZAbCdEfGh
          content: Successfully replaced text at exactly one location.
  YAML
  ```

  ```python Python
  client = anthropic.Anthropic()

  response = client.messages.create(
      model="claude-opus-5-6",
      max_tokens=1024,
      tools=[{"type": "text_editor_20250728", "name": "str_replace_based_edit_tool"}],
      messages=[
          # Previous messages...
          {
              "role": "assistant",
              "content": [
                  {
                      "type": "text",
                      "text": "I found the syntax error in your primes.py file. In the `get_primes` function, there is a missing colon (:) at the end of the for loop line. Let me fix that for you.",
                  },
                  {
                      "type": "tool_use",
                      "id": "toolu_01PqRsTuVwXyZAbCdEfGh",
                      "name": "str_replace_based_edit_tool",
                      "input": {
                          "command": "str_replace",
                          "path": "primes.py",
                          "old_str": "    for num in range(2, limit + 1)",
                          "new_str": "    for num in range(2, limit + 1):",
                      },
                  },
              ],
          },
          {
              "role": "user",
              "content": [
                  {
                      "type": "tool_result",
                      "tool_use_id": "toolu_01PqRsTuVwXyZAbCdEfGh",
                      "content": "Successfully replaced text at exactly one location.",
                  }
              ],
          },
      ],
  )

  print(response)
  ```

  ```typescript TypeScript
  const client = new Anthropic();

  const response = await client.messages.create({
    model: "claude-opus-5-6",
    max_tokens: 1024,
    tools: [
      {
        type: "text_editor_20250728",
        name: "str_replace_based_edit_tool"
      }
    ],
    messages: [
      // Previous messages...
      {
        role: "assistant",
        content: [
          {
            type: "text",
            text: "I found the syntax error in your primes.py file. In the `get_primes` function, there is a missing colon (:) at the end of the for loop line. Let me fix that for you."
          },
          {
            type: "tool_use",
            id: "toolu_01PqRsTuVwXyZAbCdEfGh",
            name: "str_replace_based_edit_tool",
            input: {
              command: "str_replace",
              path: "primes.py",
              old_str: "    for num in range(2, limit + 1)",
              new_str: "    for num in range(2, limit + 1):"
            }
          }
        ]
      },
      {
        role: "user",
        content: [
          {
            type: "tool_result",
            tool_use_id: "toolu_01PqRsTuVwXyZAbCdEfGh",
            content: "Successfully replaced text at exactly one location."
          }
        ]
      }
    ]
  });

  console.log(response);
  ```

  ```csharp C#
  var client = new AnthropicClient();

  var response = await client.Messages.Create(
      new()
      {
          Model = Model.ClaudeOpus5_6,
          MaxTokens = 1024,
          Tools = [new ToolTextEditor20250728()],
          Messages =
          [
              // Previous messages...
              new AssistantMessageParam
              {
                  Content = new List<ContentBlockParam>
                  {
                      new ContentBlockParam(new TextBlockParam()
                      {
                          Text = "I found the syntax error in your primes.py file. In the `get_primes` function, there is a missing colon (:) at the end of the for loop line. Let me fix that for you.",
                      }),
                      new ContentBlockParam(new ToolUseBlockParam()
                      {
                          ID = "toolu_01PqRsTuVwXyZAbCdEfGh",
                          Name = "str_replace_based_edit_tool",
                          Input = new Dictionary<string, JsonElement>
                          {
                              ["command"] = JsonSerializer.SerializeToElement("str_replace"),
                              ["path"] = JsonSerializer.SerializeToElement("primes.py"),
                              ["old_str"] = JsonSerializer.SerializeToElement("    for num in range(2, limit + 1)"),
                              ["new_str"] = JsonSerializer.SerializeToElement("    for num in range(2, limit + 1):"),
                          },
                      }),
                  },
              },
              new UserMessageParam
              {
                  Content = new List<ContentBlockParam>
                  {
                      new ContentBlockParam(new ToolResultBlockParam()
                      {
                          ToolUseID = "toolu_01PqRsTuVwXyZAbCdEfGh",
                          Content = "Successfully replaced text at exactly one location.",
                      }),
                  },
              },
          ],
      }
  );

  Console.WriteLine(response);
  ```

  ```go Go
  client := anthropic.NewClient()

  response, err := client.Messages.New(context.TODO(), anthropic.MessageNewParams{
  	Model:     anthropic.ModelClaudeOpus5_6,
  	MaxTokens: 1024,
  	Tools: []anthropic.ToolUnionParam{
  		{OfTextEditor20250728: &anthropic.ToolTextEditor20250728Param{}},
  	},
  	Messages: []anthropic.MessageParam{
  		// Previous messages...
  		anthropic.NewAssistantMessage(
  			anthropic.NewTextBlock("I found the syntax error in your primes.py file. In the `get_primes` function, there is a missing colon (:) at the end of the for loop line. Let me fix that for you."),
  			anthropic.NewToolUseBlock(
  				"toolu_01PqRsTuVwXyZAbCdEfGh",
  				map[string]any{
  					"command": "str_replace",
  					"path":    "primes.py",
  					"old_str": "    for num in range(2, limit + 1)",
  					"new_str": "    for num in range(2, limit + 1):",
  				},
  				"str_replace_based_edit_tool",
  			),
  		),
  		anthropic.NewUserMessage(
  			anthropic.NewToolResultBlock(
  				"toolu_01PqRsTuVwXyZAbCdEfGh",
  				"Successfully replaced text at exactly one location.",
  				false,
  			),
  		),
  	},
  })
  if err != nil {
  	log.Fatal(err)
  }
  fmt.Println(response)
  ```

  ```java Java
  AnthropicClient client = AnthropicOkHttpClient.fromEnv();

  MessageCreateParams params = MessageCreateParams.builder()
      .model(Model.CLAUDE_OPUS_5_6)
      .maxTokens(1024)
      .addTool(ToolTextEditor20250728.builder().build())
      // Previous messages would go here
      .addAssistantMessageOfContentBlockParams(
          List.of(
              ContentBlockParam.ofText(
                  TextBlockParam.builder()
                      .text(
                          "I found the syntax error in your primes.py file. In the `get_primes` function, there is a missing colon (:) at the end of the for loop line. Let me fix that for you."
                      )
                      .build()
              ),
              ContentBlockParam.ofToolUse(
                  ToolUseBlockParam.builder()
                      .id("toolu_01PqRsTuVwXyZAbCdEfGh")
                      .name("str_replace_based_edit_tool")
                      .input(
                          ToolUseBlockParam.Input.builder()
                              .putAdditionalProperty("command", JsonValue.from("str_replace"))
                              .putAdditionalProperty("path", JsonValue.from("primes.py"))
                              .putAdditionalProperty(
                                  "old_str",
                                  JsonValue.from("    for num in range(2, limit + 1)")
                              )
                              .putAdditionalProperty(
                                  "new_str",
                                  JsonValue.from("    for num in range(2, limit + 1):")
                              )
                              .build()
                      )
                      .build()
              )
          )
      )
      .addUserMessageOfContentBlockParams(
          List.of(
              ContentBlockParam.ofToolResult(
                  ToolResultBlockParam.builder()
                      .toolUseId("toolu_01PqRsTuVwXyZAbCdEfGh")
                      .content("Successfully replaced text at exactly one location.")
                      .build()
              )
          )
      )
      .build();

  Message message = client.messages().create(params);
  System.out.println(message);
  ```

  ```php PHP
  $client = new Client();

  $response = $client->messages->create(
      model: Model::CLAUDE_OPUS_5_6,
      maxTokens: 1024,
      tools: [new ToolTextEditor20250728()],
      messages: [
          // Previous messages...
          [
              'role' => 'assistant',
              'content' => [
                  [
                      'type' => 'text',
                      'text' => 'I found the syntax error in your primes.py file. In the `get_primes` function, there is a missing colon (:) at the end of the for loop line. Let me fix that for you.',
                  ],
                  [
                      'type' => 'tool_use',
                      'id' => 'toolu_01PqRsTuVwXyZAbCdEfGh',
                      'name' => 'str_replace_based_edit_tool',
                      'input' => [
                          'command' => 'str_replace',
                          'path' => 'primes.py',
                          'old_str' => '    for num in range(2, limit + 1)',
                          'new_str' => '    for num in range(2, limit + 1):',
                      ],
                  ],
              ],
          ],
          [
              'role' => 'user',
              'content' => [
                  [
                      'type' => 'tool_result',
                      'tool_use_id' => 'toolu_01PqRsTuVwXyZAbCdEfGh',
                      'content' => 'Successfully replaced text at exactly one location.',
                  ],
              ],
          ],
      ],
  );

  echo $response;
  ```

  ```ruby Ruby
  client = Anthropic::Client.new

  response = client.messages.create(
    model: Anthropic::Model::CLAUDE_OPUS_5_6,
    max_tokens: 1024,
    tools: [{type: "text_editor_20250728", name: "str_replace_based_edit_tool"}],
    messages: [
      # Previous messages...
      {
        role: "assistant",
        content: [
          {
            type: "text",
            text: "I found the syntax error in your primes.py file. In the `get_primes` function, there is a missing colon (:) at the end of the for loop line. Let me fix that for you."
          },
          {
            type: "tool_use",
            id: "toolu_01PqRsTuVwXyZAbCdEfGh",
            name: "str_replace_based_edit_tool",
            input: {
              command: "str_replace",
              path: "primes.py",
              old_str: "    for num in range(2, limit + 1)",
              new_str: "    for num in range(2, limit + 1):"
            }
          }
        ]
      },
      {
        role: "user",
        content: [
          {
            type: "tool_result",
            tool_use_id: "toolu_01PqRsTuVwXyZAbCdEfGh",
            content: "Successfully replaced text at exactly one location."
          }
        ]
      }
    ]
  )

  puts response
  ```

  ```rust Rust
  let client = Client::from_env()?;

  let reply = "I found the syntax error in your primes.py file. In the `get_primes` function, \
      there is a missing colon (:) at the end of the for loop line. Let me fix that for you.";
  let input = json!({
      "command": "str_replace",
      "path": "primes.py",
      "old_str": "    for num in range(2, limit + 1)",
      "new_str": "    for num in range(2, limit + 1):",
  });
  let call = ToolUseBlockParam::builder()
      .id("toolu_01PqRsTuVwXyZAbCdEfGh")
      .name("str_replace_based_edit_tool")
      .input(input)
      .build();
  let result = ContentBlockParam::tool_result(
      &call.id,
      "Successfully replaced text at exactly one location.",
  );
  let messages = [
      // Previous messages...
      MessageParam::assistant([ContentBlockParam::text(reply), call.into()]),
      MessageParam::user([result]),
  ];

  let params = MessageCreateParams::builder()
      .model(Model::ClaudeOpus5_6)
      .max_tokens(1024)
      .messages(messages)
      .add_tool(ToolTextEditor20250728::new())
      .build();
  let response = client.messages().create(params).await?;
  println!("{response:#?}");
  ```
</CodeGroup>

Finally, Claude provides a complete explanation of the fix:

````json Output
{
  "id": "msg_01IjKlMnOpQrStUvWxYzAb",
  "model": "claude-opus-5-6",
  "stop_reason": "end_turn",
  "role": "assistant",
  "content": [
    {
      "type": "text",
      "text": "I've fixed the syntax error in your primes.py file. The issue was in the `get_primes` function at line 19. There was a missing colon (:) at the end of the for loop line.\n\nHere's what I changed:\n\nFrom:\n```python\nfor num in range(2, limit + 1)\n```\n\nTo:\n```python\nfor num in range(2, limit + 1):\n```\n\nIn Python, a colon is required at the end of statements that start a new code block, such as for loops, if statements, function definitions, etc. Without the colon, Python raises a syntax error because it doesn't know where the code block begins.\n\nYour code should now run correctly. The function will properly generate a list of prime numbers up to the specified limit."
    }
  ]
}
````

## Implement the text editor tool

The text editor tool is implemented as a schema-less tool. When using this tool, you don’t need to provide an input schema as with other tools; the schema is built into Claude’s model and can’t be modified.

The tool type is `type: "text_editor_20250728"` for Claude 4 and later models.

<Steps>
  <Step title="Initialize your editor implementation">
    Create helper functions to handle file operations such as reading, writing, and modifying files. Consider implementing backup functionality to recover from mistakes.
  </Step>

  <Step title="Handle editor tool calls">
    Create a function that processes tool calls from Claude based on the command type:

    <CodeGroup exclude="shell">
      ```python Python
      def handle_editor_tool(tool_call):
          input_params = tool_call.input
          command = input_params.get("command", "")
          file_path = input_params.get("path", "")

          match command:
              case "view":
                  # Read and return file contents
                  pass
              case "str_replace":
                  # Replace text in file
                  pass
              case "create":
                  # Create new file
                  pass
              case "insert":
                  # Insert text at location
                  pass
      ```

      ```typescript TypeScript
      function handleEditorTool(toolCall: { input: { command?: string; path?: string } }): void {
        const inputParams = toolCall.input;
        const command = inputParams.command ?? "";
        const filePath = inputParams.path ?? "";

        switch (command) {
          case "view":
            // Read and return file contents
            break;
          case "str_replace":
            // Replace text in file
            break;
          case "create":
            // Create new file
            break;
          case "insert":
            // Insert text at location
            break;
        }
      }
      ```

      ```csharp C#
      static string HandleEditorTool(IReadOnlyDictionary<string, JsonElement> input)
      {
          input.TryGetValue("command", out var commandEl);
          input.TryGetValue("path", out var pathEl);
          var command = commandEl.ValueKind == JsonValueKind.String ? commandEl.GetString() : null;
          var filePath = pathEl.ValueKind == JsonValueKind.String ? pathEl.GetString() : null;

          if (command == "view")
          {
              // Read and return file contents
          }
          else if (command == "str_replace")
          {
              // Replace text in file
          }
          else if (command == "create")
          {
              // Create new file
          }
          else if (command == "insert")
          {
              // Insert text at location
          }
          return "";
      }
      ```

      ```go Go
      func handleEditorTool(input map[string]any) string {
      	command, _ := input["command"].(string)
      	filePath, _ := input["path"].(string)
      	// ...

      	switch command {
      	case "view":
      		// Read and return file contents
      	case "str_replace":
      		// Replace text in file
      	case "create":
      		// Create new file
      	case "insert":
      		// Insert text at location
      	}
      	return ""
      }
      ```

      ```java Java
      static void handleEditorTool(Map<String, Object> input) {
          var command = (String) input.getOrDefault("command", "");
          var filePath = (String) input.getOrDefault("path", "");

          if (command.equals("view")) {
              // Read and return file contents
          } else if (command.equals("str_replace")) {
              // Replace text in file
          } else if (command.equals("create")) {
              // Create new file
          } else if (command.equals("insert")) {
              // Insert text at location
          }
      }
      ```

      ```php PHP
      function handle_editor_tool(array $input): string
      {
          $command = $input['command'] ?? '';
          $filePath = $input['path'] ?? '';

          if ($command === 'view') {
              // Read and return file contents
          } elseif ($command === 'str_replace') {
              // Replace text in file
          } elseif ($command === 'create') {
              // Create new file
          } elseif ($command === 'insert') {
              // Insert text at location
          }
          return '';
      }
      ```

      ```ruby Ruby
      def handle_editor_tool(input)
        command = input[:command] || ""
        file_path = input[:path] || ""

        case command
        when "view"
          # Read and return file contents
        when "str_replace"
          # Replace text in file
        when "create"
          # Create new file
        when "insert"
          # Insert text at location
        end
      end
      ```

      ```rust Rust
      // cargo add serde --features derive
      #[derive(Deserialize)]
      struct EditorInput {
          command: String,
          path: String,
      }

      fn handle_editor_tool(call: &ToolUseBlock) -> Result<String, String> {
          let EditorInput {
              command,
              path: file_path,
          } = call.parse_input().map_err(|error| error.to_string())?;

          match command.as_str() {
              "view" => todo!("Read and return file contents"),
              "str_replace" => todo!("Replace text in file"),
              "create" => todo!("Create new file"),
              "insert" => todo!("Insert text at location"),
              _ => Err(format!("Error: Unknown command {command}")),
          }
      }
      ```
    </CodeGroup>
  </Step>

  <Step title="Implement security measures">
    Add validation and security checks:

    * Validate file paths to prevent directory traversal
    * Create backups before making changes
    * Handle errors gracefully
    * Implement permissions checks
  </Step>

  <Step title="Process Claude’s responses">
    Extract and handle tool calls from Claude’s responses:

    <CodeGroup exclude="shell">
      ```python Python
      # Process tool use in Claude's response
      for content in response.content:
          if content.type == "tool_use":
              # Run the tool based on command
              result = handle_editor_tool(content)

              # Return result to Claude
              tool_result = {
                  "type": "tool_result",
                  "tool_use_id": content.id,
                  "content": result,
              }
      ```

      ```typescript TypeScript
      // Process tool use in Claude's response
      for (const block of response.content) {
        if (block.type === "tool_use") {
          // Run the tool based on command
          const result = handleEditorTool(block);

          // Return result to Claude
          const toolResult = {
            type: "tool_result",
            tool_use_id: block.id,
            content: result
          };
        }
      }
      ```

      ```csharp C#
      // Process tool use in Claude's response
      foreach (var block in response.Content)
      {
          if (block.TryPickToolUse(out var toolUse))
          {
              var result = HandleEditorTool(toolUse.Input);
              var toolResult = new ToolResultBlockParam
              {
                  ToolUseID = toolUse.ID,
                  Content = result,
              };
          }
      }
      ```

      ```go Go
      // Process tool use in Claude's response
      for _, block := range response.Content {
      	if block.Type == "tool_use" {
      		var input map[string]any
      		if err := json.Unmarshal(block.Input, &input); err != nil {
      			log.Fatal(err)
      		}
      		result := handleEditorTool(input)

      		toolResult := anthropic.NewToolResultBlock(block.ID, result, false)
      		// ...
      	}
      }
      ```

      ```java Java
      // Process tool use in Claude's response
      for (var block : response.content()) {
          if (block.type().equals("tool_use")) {
              // Run the tool based on command
              var result = handleEditorTool(block);

              // Return result to Claude
              var toolResult = Map.of(
                  "type", "tool_result",
                  "tool_use_id", block.id(),
                  "content", result
              );
          }
      }
      ```

      ```php PHP
      // Process tool use in Claude's response
      foreach ($response->content as $block) {
          if ($block->type === 'tool_use') {
              // Run the tool based on command
              $result = handle_editor_tool($block->input);

              // Return result to Claude
              $toolResult = [
                  'type' => 'tool_result',
                  'tool_use_id' => $block->id,
                  'content' => $result,
              ];
          }
      }
      ```

      ```ruby Ruby
      # Process tool use in Claude's response
      tool_results = response.content.filter_map do |block|
        next unless block.type == :tool_use

        {type: "tool_result", tool_use_id: block.id, content: handle_editor_tool(block.input)}
      end
      ```

      ```rust Rust
      // Process tool use in Claude's response
      let tool_results: Vec<_> = response
          .tool_uses()
          .map(|call| {
              // Run the tool based on command
              let result = handle_editor_tool(call);

              // One tool_result for each tool_use block, all returned in the next user message
              match result {
                  Ok(output) => call.result(output),
                  Err(error) => call.error_result(error),
              }
          })
          .collect();
      ```
    </CodeGroup>
  </Step>
</Steps>

<Warning>
  When implementing the text editor tool, keep in mind:

  1. **Security:** The tool has access to your local filesystem, so implement proper security measures.
  2. **Backup:** Always create backups before allowing edits to important files.
  3. **Validation:** Validate all inputs to prevent unintended changes.
  4. **Unique matching:** Make sure replacements match exactly one location to avoid unintended edits.
</Warning>

### Handle errors

When using the text editor tool, various errors might occur. Here is guidance on how to handle them:

<AccordionGroup>
  <Accordion title="File not found">
    If Claude attempts to view or modify a file that doesn’t exist, return an appropriate error message in the `tool_result`:

    ```json
    {
      "role": "user",
      "content": [
        {
          "type": "tool_result",
          "tool_use_id": "toolu_01A09q90qw90lq917835lq9",
          "content": "Error: File not found",
          "is_error": true
        }
      ]
    }
    ```
  </Accordion>

  <Accordion title="Multiple matches for replacement">
    If Claude’s `str_replace` command matches multiple locations in the file, return an appropriate error message:

    ```json
    {
      "role": "user",
      "content": [
        {
          "type": "tool_result",
          "tool_use_id": "toolu_01A09q90qw90lq917835lq9",
          "content": "Error: Found 3 matches for replacement text. Please provide more context to make a unique match.",
          "is_error": true
        }
      ]
    }
    ```
  </Accordion>

  <Accordion title="No matches for replacement">
    If Claude’s `str_replace` command doesn’t match any text in the file, return an appropriate error message:

    ```json
    {
      "role": "user",
      "content": [
        {
          "type": "tool_result",
          "tool_use_id": "toolu_01A09q90qw90lq917835lq9",
          "content": "Error: No match found for replacement. Please check your text and try again.",
          "is_error": true
        }
      ]
    }
    ```
  </Accordion>

  <Accordion title="Permission errors">
    If there are permission issues with creating, reading, or modifying files, return an appropriate error message:

    ```json
    {
      "role": "user",
      "content": [
        {
          "type": "tool_result",
          "tool_use_id": "toolu_01A09q90qw90lq917835lq9",
          "content": "Error: Permission denied. Cannot write to file.",
          "is_error": true
        }
      ]
    }
    ```
  </Accordion>
</AccordionGroup>

### Follow implementation best practices

<AccordionGroup>
  <Accordion title="Provide clear context">
    When asking Claude to fix or modify code, be specific about what files to examine or what issues to address. Clear context helps Claude identify the right files and make appropriate changes.

    **Less helpful prompt:** “Can you fix my code?”

    **Better prompt:** “There’s a syntax error in my primes.py file that prevents it from running. Can you fix it?”
  </Accordion>

  <Accordion title="Be explicit about file paths">
    Specify file paths clearly when needed, especially if you’re working with multiple files or files in different directories.

    **Less helpful prompt:** “Review my helper file”

    **Better prompt:** “Can you check my utils/helpers.py file for any performance issues?”
  </Accordion>

  <Accordion title="Create backups before editing">
    Implement a backup system in your application that creates copies of files before allowing Claude to edit them, especially for important or production code.

    <CodeGroup exclude="shell">
      ```python Python
      def backup_file(file_path, backup_dir):
          """Create a backup of a file before editing."""
          # Keep backup_dir outside the directories that Claude can edit
          backup_name = f"{uuid.uuid4()}-{os.path.basename(file_path)}"
          if os.path.exists(file_path):
              return shutil.copy(file_path, os.path.join(backup_dir, backup_name))
          return None
      ```

      ```typescript TypeScript
      async function backupFile(filePath: string, backupDir: string): Promise<string | null> {
        // Keep backupDir outside the directories that Claude can edit
        const backupPath = join(backupDir, `${crypto.randomUUID()}-${basename(filePath)}`);
        try {
          await access(filePath);
        } catch {
          return null; // File does not exist; nothing to back up
        }
        await copyFile(filePath, backupPath);
        return backupPath;
      }
      ```

      ```csharp C#
      static string? BackupFile(string filePath, string backupDir)
      {
          // Keep backupDir outside the directories that Claude can edit
          var backupPath = Path.Combine(backupDir, $"{Guid.NewGuid()}-{Path.GetFileName(filePath)}");
          if (File.Exists(filePath))
          {
              File.Copy(filePath, backupPath);
              return backupPath;
          }
          return null;
      }
      ```

      ```go Go
      func backupFile(filePath, backupDir string) (string, error) {
      	// Keep backupDir outside the directories that Claude can edit
      	backupPath := filepath.Join(backupDir, rand.Text()+"-"+filepath.Base(filePath))
      	data, err := os.ReadFile(filePath)
      	if err != nil {
      		if os.IsNotExist(err) {
      			return "", nil
      		}
      		return "", err
      	}
      	return backupPath, os.WriteFile(backupPath, data, 0o600)
      }
      ```

      ```java Java
      static Optional<Path> backupFile(String filePath, String backupDir) throws IOException {
          Path source = Path.of(filePath);
          // Keep backupDir outside the directories that Claude can edit
          Path backupPath = Path.of(backupDir, UUID.randomUUID() + "-" + source.getFileName());
          if (Files.exists(source)) {
              return Optional.of(Files.copy(source, backupPath));
          }
          return Optional.empty();
      }
      ```

      ```php PHP
      function backup_file(string $filePath, string $backupDir): ?string
      {
          // Keep $backupDir outside the directories that Claude can edit
          $backupPath = $backupDir . '/' . bin2hex(random_bytes(16)) . '-' . basename($filePath);
          if (!file_exists($filePath)) {
              return null;
          }
          if (!copy($filePath, $backupPath) || !chmod($backupPath, 0600)) {
              throw new \RuntimeException('Could not back up ' . $filePath);
          }
          return $backupPath;
      }
      ```

      ```ruby Ruby
      def backup_file(file_path, backup_dir)
        # Keep backup_dir outside the directories that Claude can edit
        backup_path = File.join(backup_dir, "#{SecureRandom.uuid}-#{File.basename(file_path)}")
        return unless File.exist?(file_path)

        FileUtils.cp(file_path, backup_path)
        backup_path
      end
      ```

      ```rust Rust
      // cargo add uuid --features v4

      /// Creates a backup of a file before editing.
      fn backup_file(file_path: &Path, backup_dir: &Path) -> io::Result<Option<PathBuf>> {
          if !file_path.exists() {
              return Ok(None);
          }

          // Keep backup_dir outside the directories that Claude can edit
          let file_name = file_path.file_name().unwrap_or_default().display();
          let backup_path = backup_dir.join(format!("{}-{file_name}", Uuid::new_v4()));
          fs::copy(file_path, &backup_path)?;
          Ok(Some(backup_path))
      }
      ```
    </CodeGroup>
  </Accordion>

  <Accordion title="Handle unique text replacement carefully">
    The `str_replace` command requires an exact match for the text to be replaced. Your application should ensure that there is exactly one match for the old text or provide appropriate error messages.

    <CodeGroup exclude="shell">
      ```python Python
      def safe_replace(file_path, old_text, new_text):
          """Replace text only if there's exactly one match."""
          with open(file_path, "r", encoding="utf-8") as f:
              content = f.read()

          count = content.count(old_text)
          if count == 0:
              return "Error: No match found"
          elif count > 1:
              return f"Error: Found {count} matches"
          else:
              new_content = content.replace(old_text, new_text)
              # Write ? for invalid Unicode, since an error here would leave the file empty
              with open(file_path, "w", encoding="utf-8", errors="replace") as f:
                  f.write(new_content)
              return "Successfully replaced text"
      ```

      ```typescript TypeScript
      async function safeReplace(
        filePath: string,
        oldText: string,
        newText: string
      ): Promise<string> {
        const content = await readFile(filePath, "utf8");

        const count = content.split(oldText).length - 1;
        if (count === 0) {
          return "Error: No match found";
        } else if (count > 1) {
          return `Error: Found ${count} matches`;
        } else {
          // Passing a function keeps $ patterns, such as $&, in newText as written
          const newContent = content.replace(oldText, () => newText);
          await writeFile(filePath, newContent, "utf8");
          return "Successfully replaced text";
        }
      }
      ```

      ```csharp C#
      static string SafeReplace(string filePath, string oldText, string newText)
      {
          var content = File.ReadAllText(filePath);

          var count = content.Split(oldText).Length - 1;
          if (count == 0)
          {
              return "Error: No match found";
          }
          else if (count > 1)
          {
              return $"Error: Found {count} matches";
          }
          else
          {
              var newContent = content.Replace(oldText, newText);
              File.WriteAllText(filePath, newContent);
              return "Successfully replaced text";
          }
      }
      ```

      ```go Go
      func safeReplace(filePath, oldText, newText string) string {
      	data, err := os.ReadFile(filePath)
      	if err != nil {
      		return fmt.Sprintf("Error: %v", err)
      	}
      	content := string(data)

      	count := strings.Count(content, oldText)
      	if count == 0 {
      		return "Error: No match found"
      	} else if count > 1 {
      		return fmt.Sprintf("Error: Found %d matches", count)
      	}

      	newContent := strings.Replace(content, oldText, newText, 1)
      	if err := os.WriteFile(filePath, []byte(newContent), 0o644); err != nil {
      		return fmt.Sprintf("Error: %v", err)
      	}
      	return "Successfully replaced text"
      }
      ```

      ```java Java
      static String safeReplace(String filePath, String oldText, String newText) throws IOException {
          String content = Files.readString(Path.of(filePath));

          int count = content.split(Pattern.quote(oldText), -1).length - 1;
          if (count == 0) {
              return "Error: No match found";
          } else if (count > 1) {
              return "Error: Found " + count + " matches";
          } else {
              String newContent = content.replace(oldText, newText);
              Files.writeString(Path.of(filePath), newContent);
              return "Successfully replaced text";
          }
      }
      ```

      ```php PHP
      function safe_replace(string $filePath, string $oldText, string $newText): string
      {
          $content = file_get_contents($filePath);

          $count = substr_count($content, $oldText);
          if ($count === 0) {
              return 'Error: No match found';
          } elseif ($count > 1) {
              return "Error: Found {$count} matches";
          } else {
              $newContent = str_replace($oldText, $newText, $content);
              if (file_put_contents($filePath, $newContent) === false) {
                  return "Error: Can't write {$filePath}";
              }
              return 'Successfully replaced text';
          }
      }
      ```

      ```ruby Ruby
      def safe_replace(file_path, old_text, new_text)
        content = File.read(file_path)

        count = content.scan(old_text).length
        if count == 0
          "Error: No match found"
        elsif count > 1
          "Error: Found #{count} matches"
        else
          new_content = content.sub(old_text) { new_text }
          File.write(file_path, new_content)
          "Successfully replaced text"
        end
      end
      ```

      ```rust Rust
      /// Replaces text only if there's exactly one match.
      fn safe_replace(file_path: &Path, old_text: &str, new_text: &str) -> io::Result<String> {
          let content = fs::read_to_string(file_path)?;

          match content.matches(old_text).count() {
              0 => Ok("Error: No match found".to_string()),
              1 => {
                  fs::write(file_path, content.replace(old_text, new_text))?;
                  Ok("Successfully replaced text".to_string())
              }
              count => Ok(format!("Error: Found {count} matches")),
          }
      }
      ```
    </CodeGroup>
  </Accordion>

  <Accordion title="Verify changes">
    After Claude makes changes to a file, verify the changes by running tests or checking that the code still works as expected.

    <CodeGroup exclude="shell">
      ```python Python
      def verify_changes(file_path):
          """Run tests or checks after making changes."""
          try:
              # For Python files, check for syntax errors
              if file_path.endswith(".py"):
                  with open(file_path, "rb") as f:
                      ast.parse(f.read(), file_path)
                  return "Syntax check passed"
              return "No checks defined for this file type"
          except (OSError, SyntaxError, ValueError) as e:
              return f"Verification failed: {e}"
      ```

      ```typescript TypeScript
      async function verifyChanges(filePath: string): Promise<string> {
        try {
          // For Python files, check for syntax errors
          if (filePath.endsWith(".py")) {
            // -I stops Python from importing files in the working directory
            await promisify(execFile)("python3", ["-I", "-m", "py_compile", filePath]);
            return "Syntax check passed";
          }
          return "No checks defined for this file type";
        } catch (err) {
          return `Verification failed: ${err}`;
        }
      }
      ```

      ```csharp C#
      static string VerifyChanges(string filePath)
      {
          try
          {
              // For Python files, check for syntax errors
              if (filePath.EndsWith(".py"))
              {
                  // -I stops Python from importing files in the working directory
                  var psi = new ProcessStartInfo("python3", ["-I", "-m", "py_compile", filePath])
                  {
                      RedirectStandardError = true,
                  };
                  using var proc = Process.Start(psi)!;
                  var output = proc.StandardError.ReadToEnd();
                  proc.WaitForExit();
                  if (proc.ExitCode != 0)
                  {
                      return $"Verification failed: {output}";
                  }
                  return "Syntax check passed";
              }
              return "No checks defined for this file type";
          }
          catch (Exception e)
          {
              return $"Verification failed: {e.Message}";
          }
      }
      ```

      ```go Go
      func verifyChanges(filePath string) string {
      	// For Python files, check for syntax errors
      	if strings.HasSuffix(filePath, ".py") {
      		// -I stops Python from importing files in the working directory
      		cmd := exec.Command("python3", "-I", "-m", "py_compile", filePath)
      		if out, err := cmd.CombinedOutput(); err != nil {
      			return fmt.Sprintf("Verification failed: %v: %s", err, out)
      		}
      		return "Syntax check passed"
      	}
      	return "No checks defined for this file type"
      }
      ```

      ```java Java
      static String verifyChanges(String filePath) {
          try {
              // For Python files, check for syntax errors
              if (filePath.endsWith(".py")) {
                  // -I stops Python from importing files in the working directory
                  Process proc = new ProcessBuilder("python3", "-I", "-m", "py_compile", filePath)
                      .redirectErrorStream(true)
                      .start();
                  String output = new String(proc.getInputStream().readAllBytes());
                  if (proc.waitFor() != 0) {
                      return "Verification failed: " + output;
                  }
                  return "Syntax check passed";
              }
              return "No checks defined for this file type";
          } catch (IOException | InterruptedException e) {
              return "Verification failed: " + e.getMessage();
          }
      }
      ```

      ```php PHP
      function verify_changes(string $filePath): string
      {
          // For Python files, check for syntax errors
          if (str_ends_with($filePath, '.py')) {
              // -I stops Python from importing files in the working directory
              exec('python3 -I -m py_compile ' . escapeshellarg($filePath) . ' 2>&1', $output, $exitCode);
              if ($exitCode !== 0) {
                  return 'Verification failed: ' . implode("\n", $output);
              }
              return 'Syntax check passed';
          }
          return 'No checks defined for this file type';
      }
      ```

      ```ruby Ruby
      def verify_changes(file_path)
        # For Python files, check for syntax errors
        if file_path.end_with?(".py")
          # -I stops Python from importing files in the working directory
          output, status = Open3.capture2e("python3", "-I", "-m", "py_compile", file_path)
          if status.success?
            "Syntax check passed"
          else
            "Verification failed: #{output}"
          end
        else
          "No checks defined for this file type"
        end
      rescue SystemCallError => e
        "Verification failed: #{e.message}"
      end
      ```

      ```rust Rust
      /// Runs tests or checks after making changes.
      fn verify_changes(file_path: &str) -> String {
          if !file_path.ends_with(".py") {
              return "No checks defined for this file type".to_string();
          }

          // For Python files, check for syntax errors
          // -I stops Python from importing files in the working directory
          let check = Command::new("python3")
              .args(["-I", "-m", "py_compile", file_path])
              .output();
          match check {
              Ok(output) if output.status.success() => "Syntax check passed".to_string(),
              Ok(output) => format!(
                  "Verification failed: {}",
                  String::from_utf8_lossy(&output.stderr)
              ),
              Err(error) => format!("Verification failed: {error}"),
          }
      }
      ```
    </CodeGroup>
  </Accordion>
</AccordionGroup>

***

## Pricing and token usage

The text editor tool uses the same pricing structure as other tools used with Claude. It follows the standard input and output token pricing based on the Claude model you’re using.

In addition to the base tokens, the following additional input tokens are needed for the text editor tool:

| Tool | Additional input tokens |
| ----- | ----- |
| `text_editor_20250728` (Claude 4.7 and later models and Claude Mythos Preview) | 974 tokens |
| `text_editor_20250728` (Claude 4.6 and earlier models) | 745 tokens |

For more detailed information about tool pricing, see [Tool use pricing](https://platform.claude.com/docs/en/agents-and-tools/tool-use/overview#pricing).

## Integrate the text editor tool with other tools

You can use the text editor tool alongside other Claude tools. When combining tools, ensure you:

* Match the tool version with the model you’re using
* Account for the additional token usage for all tools included in your request

## Change log

| Date | Version | Changes |
| ----- | ----- | ----- |
| July 28, 2025 | `text_editor_20250728` | Release of an updated text editor tool that fixes some issues and adds an optional `max_characters` parameter. It is otherwise identical to `text_editor_20250429`. |
| April 29, 2025 | `text_editor_20250429` | Release of the text editor tool for Claude 4. This version removes the `undo_edit` command but maintains all other capabilities. The tool name has been updated to reflect its `str_replace`-based architecture. |
| March 13, 2025 | `text_editor_20250124` | Introduction of standalone text editor tool documentation. This version is optimized for Claude Sonnet 3.7 but has identical capabilities to the previous version. |
| October 22, 2024 | `text_editor_20241022` | Initial release of the text editor tool with Claude Sonnet 3.5 (retired; see [Model deprecations](https://platform.claude.com/docs/en/about-claude/model-deprecations)). Provides capabilities for viewing, creating, and editing files through the `view`, `create`, `str_replace`, `insert`, and `undo_edit` commands. |

## Next steps

Here are some ideas for how to use the text editor tool in more convenient and powerful ways:

* **Integrate with your development workflow:** Build the text editor tool into your development tools or IDE.
* **Create a code review system:** Have Claude review your code and make improvements.
* **Build a debugging assistant:** Create a system where Claude can help you diagnose and fix issues in your code.
* **Implement file format conversion:** Let Claude help you convert files from one format to another.
* **Automate documentation:** Set up workflows for Claude to automatically document your code.

The text editor tool allows Claude to work directly with your code base, supporting workflows from debugging to automated documentation.

<CardGroup cols={3}>
  <Card title="Tool use overview" icon="wrench" href="https://platform.claude.com/docs/en/agents-and-tools/tool-use/overview">
    Learn how to implement tool workflows for use with Claude.
  </Card>

  <Card title="Bash tool" icon="terminal" href="https://platform.claude.com/docs/en/agents-and-tools/tool-use/bash-tool">
    Run shell commands with Claude.
  </Card>
</CardGroup>

## Availability

Text editor tool is available on every model and eligible for zero data retention and HIPAA readiness.

### API support

#### Claude API, [Amazon Bedrock](https://platform.claude.com/docs/en/build-with-claude/claude-in-amazon-bedrock), [Amazon Bedrock (bedrock-runtime)](https://platform.claude.com/docs/en/build-with-claude/claude-on-amazon-bedrock-legacy), [Claude Platform on AWS](https://platform.claude.com/docs/en/build-with-claude/claude-platform-on-aws), [Claude Models on Google Cloud (Anthropic managed)](https://platform.claude.com/docs/en/build-with-claude/claude-models-on-google-cloud/anthropic-managed), [Claude Models on Google Cloud (Google managed)](https://platform.claude.com/docs/en/build-with-claude/claude-models-on-google-cloud/google-managed), [Microsoft Foundry](https://platform.claude.com/docs/en/build-with-claude/claude-in-microsoft-foundry)

| API | Status | Models |
| ----- | ----- | ----- |
| [Messages API](https://platform.claude.com/docs/en/build-with-claude/working-with-messages) | Available | [All models](https://platform.claude.com/docs/en/models/overview) |

### Data handling

[Data handling overview](https://platform.claude.com/docs/en/manage-claude/api-and-data-retention#feature-eligibility)

| Item | Zero data retention | HIPAA |
| ----- | ----- | ----- |
| Status | Eligible (restrictions apply to [Covered Models](https://platform.claude.com/docs/en/manage-claude/api-and-data-retention#model-specific-data-retention-requirements)) | Eligible |
| Details | Client-side tool run in your environment. | — |

Applicable endpoints:

* `/v1/messages` with `text_editor` tool