---
title: Tool runner (SDK)
url: https://platform.claude.com/docs/en/agents-and-tools/tool-use/tool-runner
description: Use the SDK's tool runner to handle the agentic loop, error wrapping, and type safety automatically.
featureMetadata:
  status: beta
  supportedModels:
    - claude-fable-5-2
    - claude-mythos-5-2
    - claude-fable-5-1
    - claude-mythos-5-1
    - claude-fable-5
    - claude-mythos-5
    - claude-mythos-preview
    - claude-opus-5-6
    - claude-opus-5-5
    - claude-opus-5
    - claude-sonnet-5-6
    - claude-sonnet-5-5
    - claude-sonnet-5
    - claude-haiku-5-5
    - claude-haiku-4-5-20251001
    - claude-opus-4-8
    - claude-opus-4-7
    - claude-opus-4-6
    - claude-sonnet-4-6
    - claude-opus-4-5-20251101
  supportedPlatforms:
    Claude API: beta
    Amazon Bedrock: beta
    Amazon Bedrock (bedrock-runtime): beta
    Claude Platform on AWS: beta
    Claude Models on Google Cloud (Anthropic managed): beta
    Claude Models on Google Cloud (Google managed): beta
    Microsoft Foundry: beta
---

The tool runner handles the agentic loop, error wrapping, and type safety so you don’t have to. When you need human-in-the-loop approval, custom logging, or conditional execution, use the [manual loop](https://platform.claude.com/docs/en/agents-and-tools/tool-use/handle-tool-calls) instead.

Instead of manually handling tool calls, tool results, and conversation management, the tool runner automatically:

* Runs tools when Claude calls them
* Handles the request/response cycle
* Manages conversation state
* Provides type safety and validation

The tool runner is available in the [Python SDK](https://github.com/anthropics/anthropic-sdk-python/blob/main/tools.md), [TypeScript SDK](https://github.com/anthropics/anthropic-sdk-typescript/blob/main/helpers.md#tool-helpers), [C# SDK](https://github.com/anthropics/anthropic-sdk-csharp/blob/main/examples/ToolRunnerExample/Program.cs), [Go SDK](https://github.com/anthropics/anthropic-sdk-go/blob/main/tools.md), [Java SDK](https://github.com/anthropics/anthropic-sdk-java/blob/main/anthropic-java-example/src/main/java/com/anthropic/example/BetaToolRunnerRunnableToolExample.java), [PHP SDK](https://github.com/anthropics/anthropic-sdk-php/blob/main/examples/beta/beta_tool_runner.php), and [Ruby SDK](https://github.com/anthropics/anthropic-sdk-ruby/blob/main/helpers.md#3-auto-looping-tool-runner-beta).

## Basic usage

Define tools using the SDK helpers, then use the tool runner to run them.

Depending on the SDK’s tool signature, a tool returns its result as a string or as content blocks (text, image, or document blocks), so a tool can return multimodal results. A returned string becomes a single text content block. To return structured data, such as a JSON object or a number, encode it as a string first.

<Tabs exclude="shell">
  <Tab title="Python">
    Use the `@beta_tool` decorator to define tools with type hints and docstrings.

    <Note>
      If you’re using the async client, replace `@beta_tool` with `@beta_async_tool` and define the function with `async def`.
    </Note>

    ```python
    import json
    from anthropic import Anthropic, beta_tool

    client = Anthropic()


    @beta_tool
    def get_weather(location: str, unit: str = "fahrenheit") -> str:
        """Get the current weather in a given location.

        Args:
            location: The city and state, e.g. San Francisco, CA
            unit: Temperature unit, either 'celsius' or 'fahrenheit'
        """
        return json.dumps({"temperature": "20°C", "condition": "Sunny"})


    @beta_tool
    def calculate_sum(a: int, b: int) -> str:
        """Add two numbers together.

        Args:
            a: First number
            b: Second number
        """
        return str(a + b)


    runner = client.beta.messages.tool_runner(
        model="claude-opus-5-6",
        max_tokens=1024,
        tools=[get_weather, calculate_sum],
        messages=[
            {
                "role": "user",
                "content": "What's the weather like in Paris? Also, what's 15 + 27?",
            }
        ],
    )
    for message in runner:
        print(message)
    ```

    The `@beta_tool` decorator inspects the function arguments and docstring to derive the JSON schema for you.
  </Tab>

  <Tab title="TypeScript">
    Use `betaZodTool()` for type-safe tool definitions with Zod validation, or `betaTool()` for JSON Schema-based definitions.

    TypeScript offers two approaches for defining tools:

    **Using Zod (recommended):** Use `betaZodTool()` for type-safe tool definitions with Zod validation (requires Zod 3.25.0 or higher):

    ```typescript
    import Anthropic from "@anthropic-ai/sdk";
    import { betaZodTool } from "@anthropic-ai/sdk/helpers/beta/zod";
    import { z } from "zod";

    const client = new Anthropic();

    const getWeatherTool = betaZodTool({
      name: "get_weather",
      description: "Get the current weather in a given location",
      inputSchema: z.object({
        location: z.string().describe("The city and state, e.g. San Francisco, CA"),
        unit: z.enum(["celsius", "fahrenheit"]).default("fahrenheit").describe("Temperature unit")
      }),
      run: async (input) => {
        return JSON.stringify({ temperature: "20°C", condition: "Sunny" });
      }
    });

    const finalMessage = await client.beta.messages.toolRunner({
      model: "claude-opus-5-6",
      max_tokens: 1024,
      tools: [getWeatherTool],
      messages: [{ role: "user", content: "What's the weather like in Paris?" }]
    });

    for (const block of finalMessage.content) {
      if (block.type === "text") {
        console.log(block.text);
      }
    }
    ```

    **Using JSON Schema:** Use `betaTool()` for type-safe tool definitions without Zod:

    <Note>
      The input generated by Claude is not validated at runtime. Perform validation inside the `run` function if needed.
    </Note>

    ```typescript
    import Anthropic from "@anthropic-ai/sdk";
    import { betaTool } from "@anthropic-ai/sdk/helpers/beta/json-schema";

    const client = new Anthropic();

    const calculateSumTool = betaTool({
      name: "calculate_sum",
      description: "Add two numbers together",
      inputSchema: {
        type: "object",
        properties: {
          a: { type: "number", description: "First number" },
          b: { type: "number", description: "Second number" }
        },
        required: ["a", "b"]
      },
      run: async (input) => {
        return String(input.a + input.b);
      }
    });

    const finalMessage = await client.beta.messages.toolRunner({
      model: "claude-opus-5-6",
      max_tokens: 1024,
      tools: [calculateSumTool],
      messages: [{ role: "user", content: "What's 15 + 27?" }]
    });

    for (const block of finalMessage.content) {
      if (block.type === "text") {
        console.log(block.text);
      }
    }
    ```
  </Tab>

  <Tab title="C#">
    Define each tool as a `BetaRunnableTool`, providing a `Definition` with a JSON schema and a `Run` delegate that runs when Claude calls the tool.

    ```csharp
    using System.Text.Json;
    using Anthropic;
    using Anthropic.Helpers.Beta;
    using Anthropic.Models.Beta.Messages;
    using MessageCreateParams = Anthropic.Models.Beta.Messages.MessageCreateParams;
    using InputSchema = Anthropic.Models.Beta.Messages.InputSchema;
    using Model = Anthropic.Models.Messages.Model;

    var client = new AnthropicClient();

    var getWeatherTool = new BetaRunnableTool
    {
        Name = "get_weather",
        Definition = new BetaTool
        {
            Name = "get_weather",
            Description = "Get the current weather in a given location.",
            InputSchema = new InputSchema
            {
                Properties = new Dictionary<string, JsonElement>
                {
                    ["location"] = JsonSerializer.SerializeToElement(
                        new { type = "string", description = "The city and state, e.g. San Francisco, CA" }
                    ),
                },
                Required = ["location"],
            },
        },
        Run = (toolUse, _) =>
        {
            var location = toolUse.Input["location"].GetString();
            return Task.FromResult<BetaToolResultBlockParamContent>(
                $"Weather in {location}: 20°C, sunny"
            );
        },
    };

    var calculateSumTool = new BetaRunnableTool
    {
        Name = "calculate_sum",
        Definition = new BetaTool
        {
            Name = "calculate_sum",
            Description = "Add two numbers together.",
            InputSchema = new InputSchema
            {
                Properties = new Dictionary<string, JsonElement>
                {
                    ["a"] = JsonSerializer.SerializeToElement(new { type = "number" }),
                    ["b"] = JsonSerializer.SerializeToElement(new { type = "number" }),
                },
                Required = ["a", "b"],
            },
        },
        Run = (toolUse, _) =>
        {
            var a = toolUse.Input["a"].GetDouble();
            var b = toolUse.Input["b"].GetDouble();
            return Task.FromResult<BetaToolResultBlockParamContent>($"{a + b}");
        },
    };

    var runner = client.Beta.Messages.ToolRunner(
        new MessageCreateParams
        {
            Model = Model.ClaudeOpus5_6,
            MaxTokens = 1024,
            Messages =
            [
                new BetaUserMessageParam
                {
                    Content = "What's the weather like in Paris? Also, what's 15 + 27?",
                },
            ],
        },
        [getWeatherTool, calculateSumTool]
    );

    await foreach (var message in runner)
    {
        Console.WriteLine(message);
    }
    ```
  </Tab>

  <Tab title="Go">
    Define a tool with `toolrunner.NewBetaToolFromJSONSchema`. The handler’s input type is a struct with `jsonschema:` tags. The SDK reflects on it to generate the JSON schema.

    ```go
    package main

    import (
    	"context"
    	"fmt"
    	"log"

    	"github.com/anthropics/anthropic-sdk-go/v2"
    	"github.com/anthropics/anthropic-sdk-go/v2/toolrunner"
    )

    type GetWeatherInput struct {
    	Location string `json:"location" jsonschema:"required" jsonschema_description:"The city and state, for example, San Francisco, CA"`
    	Unit     string `json:"unit,omitempty" jsonschema:"enum=celsius,enum=fahrenheit,description=Temperature unit"`
    }

    type CalculateSumInput struct {
    	A int `json:"a" jsonschema:"required,description=First number"`
    	B int `json:"b" jsonschema:"required,description=Second number"`
    }

    func main() {
    	client := anthropic.NewClient()
    	ctx := context.Background()

    	getWeather, err := toolrunner.NewBetaToolFromJSONSchema(
    		"get_weather",
    		"Get the current weather in a given location.",
    		func(ctx context.Context, input GetWeatherInput) (anthropic.BetaToolResultBlockParamContentUnion, error) {
    			return anthropic.BetaToolResultBlockParamContentUnion{
    				OfText: &anthropic.BetaTextBlockParam{Text: "20°C, Sunny"},
    			}, nil
    		},
    	)
    	if err != nil {
    		log.Fatal(err)
    	}

    	calculateSum, err := toolrunner.NewBetaToolFromJSONSchema(
    		"calculate_sum",
    		"Add two numbers together.",
    		func(ctx context.Context, input CalculateSumInput) (anthropic.BetaToolResultBlockParamContentUnion, error) {
    			return anthropic.BetaToolResultBlockParamContentUnion{
    				OfText: &anthropic.BetaTextBlockParam{Text: fmt.Sprintf("%d", input.A+input.B)},
    			}, nil
    		},
    	)
    	if err != nil {
    		log.Fatal(err)
    	}

    	runner := client.Beta.Messages.NewToolRunner(
    		[]anthropic.BetaTool{getWeather, calculateSum},
    		anthropic.BetaToolRunnerParams{
    			BetaMessageNewParams: anthropic.BetaMessageNewParams{
    				Model:     anthropic.ModelClaudeOpus5_6,
    				MaxTokens: 1024,
    				Messages: []anthropic.BetaMessageParam{
    					anthropic.NewBetaUserMessage(anthropic.NewBetaTextBlock(
    						"What's the weather like in Paris? Also, what's 15 + 27?",
    					)),
    				},
    			},
    		},
    	)

    	for message, err := range runner.All(ctx) {
    		if err != nil {
    			log.Fatal(err)
    		}
    		fmt.Println(message)
    	}
    }
    ```

    The `jsonschema:` struct tags generate the input schema. For example, `CalculateSumInput` becomes:

    ```json
    {
      "name": "calculate_sum",
      "description": "Add two numbers together.",
      "input_schema": {
        "type": "object",
        "properties": {
          "a": { "type": "integer", "description": "First number" },
          "b": { "type": "integer", "description": "Second number" }
        },
        "required": ["a", "b"]
      }
    }
    ```
  </Tab>

  <Tab title="Java">
    Define each tool as a `BetaRunnableTool` that pairs an input class with a function that runs when Claude calls the tool. Annotate the input class with `@JsonClassDescription` for the tool description, and each public field with `@JsonPropertyDescription` for parameter descriptions. The SDK derives the JSON schema, tool name (snake-cased class name), and input parsing from the class, and marks the tool with `strict: true` ([strict tool use](https://platform.claude.com/docs/en/agents-and-tools/tool-use/strict-tool-use)).

    The function receives the parsed input as an instance of that class and returns a `BetaToolResultBlockParam.Content`. To return text, wrap it with `BetaToolResultBlockParam.Content.ofString()`. Because the function is a lambda, it can use objects from your application, such as the `WeatherService` in the following example.

    ```java
    import com.anthropic.client.AnthropicClient;
    import com.anthropic.client.okhttp.AnthropicOkHttpClient;
    import com.anthropic.helpers.BetaRunnableTool;
    import com.anthropic.helpers.BetaToolRunner;
    import com.anthropic.models.beta.messages.BetaMessage;
    import com.anthropic.models.beta.messages.BetaToolResultBlockParam;
    import com.anthropic.models.beta.messages.MessageCreateParams;
    import com.anthropic.models.messages.Model;
    import com.fasterxml.jackson.annotation.JsonClassDescription;
    import com.fasterxml.jackson.annotation.JsonPropertyDescription;

    @JsonClassDescription("Get the current weather in a given location")
    static class GetWeather {
        @JsonPropertyDescription("The city and state, e.g. San Francisco, CA")
        public String location;

        @JsonPropertyDescription("Temperature unit, either 'celsius' or 'fahrenheit'")
        public String unit;
    }

    @JsonClassDescription("Add two numbers together")
    static class CalculateSum {
        @JsonPropertyDescription("First number")
        public double a;

        @JsonPropertyDescription("Second number")
        public double b;
    }

    // Stands in for a class your application already has,
    // such as a database client or an API wrapper.
    static class WeatherService {
        String currentWeather(String location, String unit) {
            return "{\"temperature\": \"20°C\", \"condition\": \"Sunny\"}";
        }
    }

    void main() {
        AnthropicClient client = AnthropicOkHttpClient.fromEnv();
        WeatherService weatherService = new WeatherService();

        // The lambda can use weatherService.
        BetaRunnableTool getWeather = BetaRunnableTool.of(
            GetWeather.class,
            input -> BetaToolResultBlockParam.Content.ofString(
                weatherService.currentWeather(input.location, input.unit)));

        BetaRunnableTool calculateSum = BetaRunnableTool.of(
            CalculateSum.class,
            input -> BetaToolResultBlockParam.Content.ofString(
                String.valueOf(input.a + input.b)));

        BetaToolRunner runner = client.beta()
            .messages()
            .toolRunner(MessageCreateParams.builder()
                .model(Model.CLAUDE_OPUS_5_6)
                .maxTokens(1024)
                .addUserMessage("What's the weather like in Paris? Also, what's 15 + 27?")
                .addTool(getWeather)
                .addTool(calculateSum)
                .build());

        for (BetaMessage message : runner) {
            IO.println(message);
        }
    }
    ```

    The class name `CalculateSum` becomes the tool name `calculate_sum`, and the SDK generates a JSON schema from the annotated fields:

    ```json
    {
      "name": "calculate_sum",
      "description": "Add two numbers together",
      "input_schema": {
        "type": "object",
        "properties": {
          "a": { "description": "First number", "type": "number" },
          "b": { "description": "Second number", "type": "number" }
        },
        "required": ["a", "b"],
        "additionalProperties": false
      },
      "strict": true
    }
    ```
  </Tab>

  <Tab title="PHP">
    Define each tool as a `BetaRunnableTool` that pairs the tool’s JSON schema definition with a closure that runs it.

    ```php
    <?php

    use Anthropic\Client;
    use Anthropic\Beta\Messages\BetaTextBlock;
    use Anthropic\Beta\Messages\BetaToolUseBlock;
    use Anthropic\Lib\Tools\BetaRunnableTool;
    use Anthropic\Messages\Model;

    $client = new Client();

    $getWeather = new BetaRunnableTool(
        definition: [
            'name' => 'get_weather',
            'description' => 'Get the current weather in a given location.',
            'input_schema' => [
                'type' => 'object',
                'properties' => [
                    'location' => [
                        'type' => 'string',
                        'description' => 'The city and state, e.g. San Francisco, CA',
                    ],
                    'unit' => [
                        'type' => 'string',
                        'enum' => ['celsius', 'fahrenheit'],
                    ],
                ],
                'required' => ['location'],
            ],
        ],
        run: fn (array $input): string => json_encode([
            'temperature' => '20°C',
            'condition' => 'Sunny',
        ]),
    );

    $calculateSum = new BetaRunnableTool(
        definition: [
            'name' => 'calculate_sum',
            'description' => 'Add two numbers together.',
            'input_schema' => [
                'type' => 'object',
                'properties' => [
                    'a' => ['type' => 'number', 'description' => 'First number'],
                    'b' => ['type' => 'number', 'description' => 'Second number'],
                ],
                'required' => ['a', 'b'],
            ],
        ],
        run: fn (array $input): string => (string) ($input['a'] + $input['b']),
    );

    $runner = $client->beta->messages->toolRunner(
        maxTokens: 1024,
        messages: [
            ['role' => 'user', 'content' => "What's the weather like in Paris? Also, what's 15 + 27?"],
        ],
        model: Model::CLAUDE_OPUS_5_6,
        tools: [$getWeather, $calculateSum],
    );

    foreach ($runner as $message) {
        foreach ($message->content as $block) {
            switch (true) {
                case $block instanceof BetaTextBlock:
                    echo $block->text, "\n";
                    break;
                case $block instanceof BetaToolUseBlock:
                    echo "[Tool call: {$block->name}]\n";
                    break;
            }
        }
    }
    ```
  </Tab>

  <Tab title="Ruby">
    Use the `Anthropic::BaseTool` class to define tools with typed input schemas.

    ```ruby
    require "anthropic"

    # Initialize client
    client = Anthropic::Client.new

    # Define input schema
    class GetWeatherInput < Anthropic::BaseModel
      required :location, String, doc: "The city and state, e.g. San Francisco, CA"
      optional :unit, Anthropic::InputSchema::EnumOf["celsius", "fahrenheit"],
               doc: "Temperature unit"
    end

    # Define tool
    class GetWeather < Anthropic::BaseTool
      doc "Get the current weather in a given location"
      input_schema GetWeatherInput

      def call(input)
        # In a full implementation, you'd call a weather API here
        JSON.generate({temperature: "20°C", condition: "Sunny"})
      end
    end

    class CalculateSumInput < Anthropic::BaseModel
      required :a, Integer, doc: "First number"
      required :b, Integer, doc: "Second number"
    end

    class CalculateSum < Anthropic::BaseTool
      doc "Add two numbers together"
      input_schema CalculateSumInput

      def call(input)
        (input.a + input.b).to_s
      end
    end

    # Use the tool runner
    runner = client.beta.messages.tool_runner(
      model: Anthropic::Model::CLAUDE_OPUS_5_6,
      max_tokens: 1024,
      tools: [GetWeather.new, CalculateSum.new],
      messages: [
        {role: "user", content: "What's the weather like in Paris? Also, what's 15 + 27?"}
      ]
    )

    runner.each_message do |message|
      message.content.each do |block|
        puts block.text if block.is_a?(Anthropic::Beta::BetaTextBlock)
      end
    end
    ```

    The `Anthropic::BaseTool` class uses the `doc` method for the tool description and `input_schema` to define the expected parameters. The SDK automatically converts this to the appropriate JSON schema format.
  </Tab>

  <Tab title="Rust">
    The Rust SDK doesn’t have a tool runner. Use the [manual loop](https://platform.claude.com/docs/en/agents-and-tools/tool-use/handle-tool-calls) instead.
  </Tab>
</Tabs>

The tool runner doesn’t support [async tools](https://platform.claude.com/docs/en/agents-and-tools/tool-use/async-tools), a Messages API feature that lets Claude keep working while a slow tool runs. The feature is unrelated to async functions in your code, such as a tool function that you define as async. With the tool runner, Claude waits for each tool’s result. The runner answers a call to the feature’s [wait tool](https://platform.claude.com/docs/en/agents-and-tools/tool-use/make-tool-calls-async#declare-the-wait-tool) with its error for an unknown tool, such as `Error: Tool 'wait' not found`. A tool function also can’t return a result that says that the tool is still running. To use async tools, write the loop yourself as in [Build an async tool loop](https://platform.claude.com/docs/en/agents-and-tools/tool-use/async-tool-loop).

## Iterating over the tool runner

The tool runner is an iterable that yields messages from Claude. On each iteration, the runner checks whether Claude requested a tool use. If so, it runs the tool and sends the result back to Claude automatically, then yields the next message from Claude to continue your loop.

You can end the loop at any iteration with a `break` statement. The runner loops until Claude returns a message without a tool use, or until it reaches `max_iterations` (csharp, php: `maxIterations`; java: `.maxIterations()`; go: `MaxIterations`) if you set it.

If you don’t need intermediate messages, you can get the final message directly:

<Tabs exclude="shell">
  <Tab title="Python">
    Use `runner.until_done()` to get the final message.

    ```python
    client = anthropic.Anthropic()
    # ...
    runner = client.beta.messages.tool_runner(
        model="claude-opus-5-6",
        max_tokens=1024,
        tools=[get_weather, calculate_sum],
        messages=[
            {
                "role": "user",
                "content": "What's the weather like in Paris? Also, what's 15 + 27?",
            }
        ],
    )
    final_message = runner.until_done()
    for block in final_message.content:
        if block.type == "text":
            print(block.text)
    ```
  </Tab>

  <Tab title="TypeScript">
    `await` the runner to get the final message.

    ```typescript
    const client = new Anthropic();
    // ...
    const runner = client.beta.messages.toolRunner({
      model: "claude-opus-5-6",
      max_tokens: 1024,
      tools: [getWeatherTool, calculateSumTool],
      messages: [
        { role: "user", content: "What's the weather like in Paris? Also, what's 15 + 27?" }
      ]
    });

    const finalMessage = await runner;
    for (const block of finalMessage.content) {
      if (block.type === "text") {
        console.log(block.text);
      }
    }
    ```
  </Tab>

  <Tab title="C#">
    Use `runner.RunUntilDoneAsync()` to get the final message.

    ```csharp
    var client = new AnthropicClient();
    // ...
    var runner = client.Beta.Messages.ToolRunner(
        new MessageCreateParams
        {
            Model = Model.ClaudeOpus5_6,
            MaxTokens = 1024,
            Messages =
            [
                new BetaUserMessageParam
                {
                    Content = "What's the weather like in Paris? Also, what's 15 + 27?",
                },
            ],
        },
        [getWeatherTool, calculateSumTool]
    );

    var finalMessage = await runner.RunUntilDoneAsync();
    foreach (var block in finalMessage.Content)
    {
        if (block.TryPickText(out var textBlock))
        {
            Console.WriteLine(textBlock.Text);
        }
    }
    ```
  </Tab>

  <Tab title="Go">
    Use `runner.RunToCompletion(ctx)` to get the final message.

    ```go
    client := anthropic.NewClient()
    ctx := context.Background()
    // ...
    runner := client.Beta.Messages.NewToolRunner(
    	[]anthropic.BetaTool{getWeather, calculateSum},
    	anthropic.BetaToolRunnerParams{
    		BetaMessageNewParams: anthropic.BetaMessageNewParams{
    			Model:     anthropic.ModelClaudeOpus5_6,
    			MaxTokens: 1024,
    			Messages: []anthropic.BetaMessageParam{
    				anthropic.NewBetaUserMessage(anthropic.NewBetaTextBlock(
    					"What's the weather like in Paris? Also, what's 15 + 27?",
    				)),
    			},
    		},
    	},
    )

    finalMessage, err := runner.RunToCompletion(ctx)
    if err != nil {
    	log.Fatal(err)
    }
    for _, block := range finalMessage.Content {
    	if textBlock, ok := block.AsAny().(anthropic.BetaTextBlock); ok {
    		fmt.Println(textBlock.Text)
    	}
    }
    ```
  </Tab>

  <Tab title="Java">
    The Java SDK has no `until_done()` shortcut. Iterate to exhaustion and keep the last message.

    ```java
    AnthropicClient client = AnthropicOkHttpClient.fromEnv();

    BetaToolRunner runner = client.beta()
        .messages()
        .toolRunner(MessageCreateParams.builder()
            .model(Model.CLAUDE_OPUS_5_6)
            .maxTokens(1024)
            .addUserMessage("What's the weather like in Paris? Also, what's 15 + 27?")
            .addTool(getWeather)
            .addTool(calculateSum)
            .build());

    BetaMessage finalMessage = null;
    for (BetaMessage message : runner) {
        finalMessage = message;
    }
    for (BetaContentBlock block : finalMessage.content()) {
        block.text().ifPresent(textBlock -> IO.println(textBlock.text()));
    }
    ```
  </Tab>

  <Tab title="PHP">
    Use `runUntilDone()` to get the final message.

    ```php
    $client = new Client();
    // ...
    $runner = $client->beta->messages->toolRunner(
        maxTokens: 1024,
        messages: [
            ['role' => 'user', 'content' => "What's the weather like in Paris? Also, what's 15 + 27?"],
        ],
        model: Model::CLAUDE_OPUS_5_6,
        tools: [$getWeather, $calculateSum],
    );

    $finalMessage = $runner->runUntilDone();
    foreach ($finalMessage->content as $block) {
        if ($block->type === 'text') {
            echo $block->text, "\n";
        }
    }
    ```
  </Tab>

  <Tab title="Ruby">
    Use `runner.run_until_finished` to get all messages.

    ```ruby
    client = Anthropic::Client.new
    # ...
    runner = client.beta.messages.tool_runner(
      model: Anthropic::Model::CLAUDE_OPUS_5_6,
      max_tokens: 1024,
      tools: [GetWeather.new, CalculateSum.new],
      messages: [
        {role: "user", content: "What's the weather like in Paris? Also, what's 15 + 27?"}
      ]
    )

    all_messages = runner.run_until_finished
    all_messages.each { |msg| puts msg.content }
    ```
  </Tab>

  <Tab title="Rust">
    The Rust SDK doesn’t have a tool runner. Use the [manual loop](https://platform.claude.com/docs/en/agents-and-tools/tool-use/handle-tool-calls) instead.
  </Tab>
</Tabs>

## Advanced usage

Within the loop, you can read each response message and modify the runner’s state before the next API call. Each iteration follows this lifecycle:

1. The runner sends a request to the Messages API with its current state.

2. The runner yields the response message to your loop body.

3. Your loop body runs. You can read the message and optionally modify the runner’s state.

4. When your loop body returns, the runner checks whether you modified its message history.

   * **If you did not modify message history:** If the message contains tool calls, the runner appends the assistant message and the tool results, then continues. If there are no tool calls, the loop exits.
   * **If you modified message history:** The runner skips its automatic append and uses your state unchanged. See [Taking over message history](https://platform.claude.com/docs/en/agents-and-tools/tool-use/tool-runner#taking-over-message-history).

```mermaid
sequenceDiagram
  accTitle: The tool runner loop
  accDescr: In each iteration, the tool runner sends a request with the current state to the Messages API. It receives the response message and yields it to your code. Your loop body runs, then the tool runner resumes. If the message history is unchanged and there are tool calls, it appends the assistant message and the tool results and continues. If there are none, it exits the loop. If the message history changed, it uses your state unchanged.
  participant U as Your code
  participant TR as ToolRunner
  participant API as Messages API

  loop For each iteration
    TR->>API: Send request with current state
    API-->>TR: Response message
    TR-->>U: Yield message
    note over U: Your loop body runs
    U->>TR: Resume
    alt Message history unchanged
      TR->>TR: If tool calls, append assistant<br/>message + tool results and continue.<br/>If none, exit the loop
    else Message history changed
      TR->>TR: Use your state unchanged
    end
  end
```

### When output doesn’t match its schema

In rare cases, a response might not match your schema. On models later than Claude 5.5, a stop reason can tell you when. At that stop reason, the runner exits the loop, unless your code changes the messages in that turn. With a JSON output format, it can raise a parse error instead. Check the final message for the stop reason `schema_enforcement_failed`. To retry, start a new runner without that turn. To learn more, see [Troubleshooting structured outputs](https://platform.claude.com/docs/en/build-with-claude/structured-outputs/troubleshooting#schema-enforcement-failed).

The runner doesn’t run the tool calls of the failed turn, except in these cases:

* SDK versions released before August 26, 2026, can run them, even an unfinished call. Use the [latest version of your SDK](https://platform.claude.com/docs/en/cli-sdks-libraries/overview#latest-versions).
* In Python and TypeScript, `generate_tool_call_response()` (typescript: `generateToolResponse()`) runs them. Call it only when the stop reason is `tool_use`.
* In TypeScript and PHP, the runner runs them if you add the turn as the last message with `pushMessages()` or `setMessagesParams()`. Leave that turn out.
* In Python and TypeScript, a complete call can run before the turn stops if you turn on `run_tools_eagerly` (typescript: `runToolsEagerly`). Leave it off for tools with side effects.

If you run a call in your own code, first check that the stop reason is `tool_use`.

Where [message threads](https://platform.claude.com/docs/en/build-with-claude/message-threads) are available, the runner uses one by default. In this rare case, some streams there end with an API error. See [After output that doesn’t match](https://platform.claude.com/docs/en/build-with-claude/message-threads#after-output-that-does-not-match) in Message threads. To run without a thread, see [Other helper methods](https://platform.claude.com/docs/en/build-with-claude/message-threads#sdk-helper-more) on the same page.

### Taking over message history

By default, the runner manages conversation state for you: after each tool-call turn, it appends the assistant message and any tool results to its own message history. You take over message history when you want to retry a turn (discard the response and resend), inject a follow-up message, or build the tool result yourself.

You take over by modifying the runner’s messages from inside the loop body. The exact method depends on the SDK. See the per-language tabs that follow.

When you take over for an iteration, the runner does not append the assistant message or tool results from that turn. You become responsible for keeping the conversation valid. Append the assistant message and a tool result yourself if you want the turn to count. Modify state only conditionally, so that the loop can still exit when there are no tool calls. To bound the loop, pass `max_iterations` (csharp, php: `maxIterations`; java: `.maxIterations()`; go: `MaxIterations`).

<Tabs exclude="shell">
  <Tab title="Python">
    Use `generate_tool_call_response()` to inspect or compute the tool result. Calling `append_messages()` inside the loop tells the runner you’re managing history yourself, so include the assistant message and tool result in what you append.

    ```python
    runner = client.beta.messages.tool_runner(
        model="claude-opus-5-6",
        max_tokens=1024,
        max_iterations=10,
        tools=[get_weather],
        messages=[{"role": "user", "content": "What's the weather in San Francisco?"}],
    )

    for message in runner:
        if message.stop_reason != "tool_use":
            continue

        tool_response = runner.generate_tool_call_response()
        if tool_response is not None:
            # append_messages() flags state as modified, so the runner skips its
            # automatic append for this iteration. Append the assistant message and
            # tool result yourself, plus any follow-up.
            runner.append_messages(
                message,
                tool_response,
                {"role": "user", "content": "Please be concise."},
            )
        # When there's no tool call, leave state untouched so the loop exits.
    ```

    To change request parameters such as `max_tokens` without taking over message history, use `set_messages_params()`. The runner still appends the assistant message and tool result automatically.

    ```python
    for message in runner:
        runner.set_messages_params(lambda params: {**params, "max_tokens": 2048})
    ```
  </Tab>

  <Tab title="TypeScript">
    Use `runner.params` to read the current request parameters and `setMessagesParams()` to replace them. Calling `setMessagesParams()` or `pushMessages()` inside the loop tells the runner you’re managing state yourself: the assistant message and tool result from this iteration are dropped, and the next request goes out with your state.

    The following example retries a truncated response with a larger `max_tokens` budget.

    ```typescript
    const runner = client.beta.messages.toolRunner({
      model: "claude-opus-5-6",
      max_tokens: 1024,
      max_iterations: 10,
      tools: [getWeatherTool],
      messages: [
        {
          role: "user",
          content: "Give me a detailed weather report for every major US city."
        }
      ]
    });

    const MAX_TOKEN_CEILING = 8192;

    for await (const message of runner) {
      if (message.stop_reason === "max_tokens") {
        const current = runner.params.max_tokens;
        if (current >= MAX_TOKEN_CEILING) {
          console.warn(`Hit ceiling (${MAX_TOKEN_CEILING}); stopping.`);
          break;
        }
        const doubled = Math.min(current * 2, MAX_TOKEN_CEILING);
        console.log(`Response truncated at ${current} tokens; retrying with ${doubled}.`);
        // Bump the budget. setMessagesParams() flags state as modified, so the
        // runner does NOT append the truncated message. The next iteration retries
        // the same turn with the larger budget.
        runner.setMessagesParams((params) => ({ ...params, max_tokens: doubled }));
      }
      // Otherwise leave state untouched so the runner auto-appends and continues.
    }
    ```
  </Tab>

  <Tab title="C#">
    Calling `SetParams()` or `PushMessages()` flags state as modified, which causes the runner to skip its auto-append for that turn. The runner doesn’t run that turn’s tool calls. When you take over, push the assistant message and a tool result yourself. Otherwise, the conversation won’t make forward progress. The C# runner exits after any stop reason other than `tool_use`, `pause_turn`, or `compaction`, even if you changed its state. Change state only when the stop reason is `tool_use`.

    ```csharp
    var runner = client.Beta.Messages.ToolRunner(
        new MessageCreateParams
        {
            Model = Model.ClaudeOpus5_6,
            MaxTokens = 1024,
            Messages = [new BetaUserMessageParam { Content = "What's the weather in San Francisco?" }],
        },
        [getWeatherTool],
        maxIterations: 10
    );

    await foreach (var message in runner)
    {
        var toolUseBlock = message
            .Content.Select(block => block.TryPickToolUse(out var toolUse) ? toolUse : null)
            .FirstOrDefault(toolUse => toolUse is not null);

        if (message.StopReason != "tool_use" || toolUseBlock is null)
        {
            // No tool call to run: leave state untouched so the loop exits normally.
            continue;
        }

        // Run the tool yourself and build the result block.
        var toolResult = new BetaToolResultBlockParam(toolUseBlock.ID)
        {
            Content = await getWeatherTool.ExecuteAsync(toolUseBlock, default),
        };

        // PushMessages() flags state as modified; the runner skips its auto-append.
        // Supply the assistant turn and the tool result yourself, then add a follow-up.
        runner.PushMessages(
            new BetaAssistantMessageParam
            {
                Content = new BetaMessageContentParam(
                    JsonSerializer.SerializeToElement(
                        message.Content.Select(block => block.Json).ToArray()
                    )
                ),
            },
            new BetaUserMessageParam { Content = new List<BetaContentBlockParam> { toolResult } },
            new BetaUserMessageParam { Content = "Please be concise in your response." }
        );
    }
    ```
  </Tab>

  <Tab title="Go">
    The Go runner exposes parameters as a public `Params` field. Modifying `runner.Params` between calls to `NextMessage(ctx)` applies to the next API request. Unlike other SDKs, the Go runner always appends the assistant message and tool results unconditionally. Modifying `Params` does not suppress that step.

    ```go
    runner := client.Beta.Messages.NewToolRunner(
    	[]anthropic.BetaTool{getWeather},
    	anthropic.BetaToolRunnerParams{
    		BetaMessageNewParams: anthropic.BetaMessageNewParams{
    			Model:     anthropic.ModelClaudeOpus5_6,
    			MaxTokens: 1024,
    			Messages: []anthropic.BetaMessageParam{
    				anthropic.NewBetaUserMessage(anthropic.NewBetaTextBlock(
    					"What's the weather in San Francisco?",
    				)),
    			},
    		},
    		MaxIterations: 10,
    	},
    )

    for {
    	message, err := runner.NextMessage(ctx)
    	if err != nil {
    		log.Fatal(err)
    	}
    	if message == nil {
    		break // conversation complete
    	}

    	// The Go runner always appends the assistant message and tool results.
    	// Param changes here apply to the next iteration.
    	runner.Params.MaxTokens = 2048
    }
    ```
  </Tab>

  <Tab title="Java">
    Use `runner.params()` to read the current parameters and `runner.setNextParams()` to replace them for the next iteration. When you call `setNextParams()` inside the loop, the runner skips its automatic append. The just-yielded message is discarded, and the next iteration sends your new parameters unchanged.

    The following example retries a turn that hit the token limit by doubling `max_tokens`. Mutating only on the `max_tokens` branch keeps the loop converging: turns that complete normally fall through, and the runner auto-appends and exits when there are no more tool calls.

    ```java
    BetaToolRunner runner = client.beta()
        .messages()
        .toolRunner(ToolRunnerCreateParams.builder()
            .initialMessageParams(MessageCreateParams.builder()
                .model(Model.CLAUDE_OPUS_5_6)
                .maxTokens(1024)
                .addUserMessage("Give me a detailed weather report for every major US city.")
                .addTool(getWeather)
                .build())
            .maxIterations(10L)
            .build());

    long ceiling = 8192;

    for (BetaMessage message : runner) {
        if (BetaStopReason.MAX_TOKENS.equals(message.stopReason().orElse(null))) {
            long current = runner.params().maxTokens();
            if (current >= ceiling) {
                IO.println("Hit ceiling (" + ceiling + "), accepting truncated response.");
                break;
            }
            long doubled = Math.min(current * 2, ceiling);
            IO.println("Response truncated at " + current + " tokens, retrying with " + doubled + ".");

            // Calling setNextParams() flags this turn as user-managed: the runner
            // does NOT auto-append the truncated message, so the next iteration
            // re-sends the same conversation prefix with the larger budget.
            runner.setNextParams(runner.params().toBuilder()
                .maxTokens(doubled)
                .build());
        }
        // No mutation on a normal turn: the runner auto-appends and continues.
    }
    ```
  </Tab>

  <Tab title="PHP">
    Use `setMessagesParams()` and `pushMessages()` to modify the runner’s state, and `getParams()` to read it. Calling either setter inside the loop tells the runner to skip its automatic append, so the conversation continues from your modified state instead.

    The following example doubles `max_tokens` and retries when a response is cut off.

    ```php
    use Anthropic\Beta\Messages\BetaStopReason;

    $runner = $client->beta->messages->toolRunner(
        maxTokens: 1024,
        messages: [
            ['role' => 'user', 'content' => 'Give a detailed weather report for every major US city.'],
        ],
        model: Model::CLAUDE_OPUS_5_6,
        tools: [$getWeather],
        maxIterations: 10,
    );

    $maxTokenCeiling = 8192;

    foreach ($runner as $message) {
        if ($message->stopReason === BetaStopReason::MAX_TOKENS->value) {
            $current = $runner->getParams()['maxTokens'];

            if ($current >= $maxTokenCeiling) {
                echo "Hit ceiling ({$maxTokenCeiling}), accepting truncated response.\n";
                break;
            }

            $doubled = min($current * 2, $maxTokenCeiling);
            echo "Response truncated at {$current} tokens, retrying with {$doubled}.\n";

            // Calling setMessagesParams() inside the loop tells the runner to skip
            // its automatic append. The truncated message is discarded; the next
            // iteration retries with the larger budget.
            // Keys are camelCase, matching the toolRunner() named parameters.
            $runner->setMessagesParams(['maxTokens' => $doubled]);
        }
    }
    ```
  </Tab>

  <Tab title="Ruby">
    Use `next_message` for step-by-step control. By the time `next_message` returns, the assistant message and tool result for that turn are already appended. Use `feed_messages` to inject follow-up messages between turns, and `runner.params.update(...)` to change request parameters in place.

    You take over message history when, from inside an `each_message` or `each_streaming` block, you reassign `runner.params[:messages]` or call `feed_messages`. The following pattern calls `feed_messages` between `next_message` calls, which does not take over.

    ```ruby
    runner = client.beta.messages.tool_runner(
      model: Anthropic::Model::CLAUDE_OPUS_5_6,
      max_tokens: 1024,
      max_iterations: 10,
      tools: [GetWeather.new],
      messages: [{role: "user", content: "What's the weather in San Francisco?"}]
    )

    # Step the runner once. The assistant message and tool result are appended
    # to runner.params[:messages] before next_message returns.
    message = runner.next_message
    puts message.content

    # Inject a follow-up before continuing. feed_messages takes a splat, not an array.
    runner.feed_messages({role: "user", content: "Also check Boston."})

    # Change parameters in place. Reassigning runner.params[:messages] takes over
    # message history only when it happens inside an each_message or each_streaming block.
    runner.params.update(max_tokens: 2048)

    runner.run_until_finished
    ```
  </Tab>

  <Tab title="Rust">
    The Rust SDK doesn’t have a tool runner. Use the [manual loop](https://platform.claude.com/docs/en/agents-and-tools/tool-use/handle-tool-calls) instead.
  </Tab>
</Tabs>

### Changing the request mid-loop

During the loop, you can change the output token limit. Depending on your SDK, you can also [append messages or retry a turn](https://platform.claude.com/docs/en/agents-and-tools/tool-use/tool-runner#taking-over-message-history) and [edit a tool result](https://platform.claude.com/docs/en/agents-and-tools/tool-use/tool-runner#modifying-tool-results) before it’s first sent. To shorten the history, [compact the conversation](https://platform.claude.com/docs/en/agents-and-tools/tool-use/tool-runner#automatic-context-management).

On models that support [mid-conversation system messages and tool changes](https://platform.claude.com/docs/en/build-with-claude/mid-conversation-system-messages), you can also do the following:

* **Change instructions:** [Take over the message history](https://platform.claude.com/docs/en/agents-and-tools/tool-use/tool-runner#taking-over-message-history) and [append a system message](https://platform.claude.com/docs/en/build-with-claude/preserved-thinking/change-tools-or-instructions#new-instructions) after the turn’s tool results.
* **Add or remove tools:** Call the runner’s `add_tools()` (typescript, php: `addTools()`; java: `addTool()`; csharp, go: `AddTools()`) or `remove_tools()` (typescript, php: `removeTools()`; java: `removeTool()`; csharp, go: `RemoveTools()`) helper. Both need a runner created with the `inline-tools-2026-09-15` beta, on a [platform that accepts it](https://platform.claude.com/docs/en/build-with-claude/mid-conversation-system-messages#mid-conversation-tool-changes).

Avoid editing what the runner already sent. An edit can fail for two reasons:

* **Message threads:** The runner uses a [message thread](https://platform.claude.com/docs/en/build-with-claude/message-threads) by default where threads are available. On a thread, you can’t edit the system prompt, the tools, or the [fixed parameters](https://platform.claude.com/docs/en/build-with-claude/message-threads#what-to-send). To lift this limit, [create the runner without a thread](https://platform.claude.com/docs/en/build-with-claude/message-threads#sdk-helper-more).
* **Preserved thinking:** On [models with preserved thinking](https://platform.claude.com/docs/en/build-with-claude/preserved-thinking/prefix-checks#outcomes), editing the system prompt, the tools, or an earlier message invalidates the thinking blocks after it. The next request can get a 400 error, even if you didn’t ask for thinking.

### Compacting long conversations

The tool runner supports two kinds of compaction. [Choose how to compact](https://platform.claude.com/docs/en/build-with-claude/compaction#choose-how-to-compact) compares them.

* [Compaction at a token threshold](https://platform.claude.com/docs/en/build-with-claude/compaction-threshold): when the conversation reaches a token threshold that you can set, the API summarizes it. The runner automatically sends the summary back on its later requests, so the task can continue beyond the context window. Add an entry of type [`compact_20260112`](https://platform.claude.com/docs/en/api/beta/messages#beta_compact_20260112_edit) to the `edits` array of the runner’s [`context_management`](https://platform.claude.com/docs/en/api/beta/messages/create#create.context_management) request parameter. Create the runner with the `compact-2026-01-12` beta, because the runner doesn’t add it.
* [Compaction on demand](https://platform.claude.com/docs/en/build-with-claude/compaction-on-demand): you choose when to compact. Call the runner’s `compact_before_next_turn()` (ruby: `compact_before_next_turn`; typescript, java, php: `compactBeforeNextTurn()`; csharp, go: `CompactBeforeNextTurn()`) helper, and the runner compacts before its next turn. [Compact in a loop](https://platform.claude.com/docs/en/build-with-claude/compaction-on-demand#compact-in-a-loop) shows the call and names the beta header that it needs.

A runner can’t compact on demand while its `context_management` holds a `compact_20260112` entry, so use one kind on a runner.

### Debugging tool execution

When a tool throws an exception, the tool runner catches it and returns the error to Claude as a tool result with `is_error: true`. The tool result carries the exception’s message (in Python, its type and message), not the full stack trace.

What the SDK logs is language-specific. The Python SDK logs the full exception, including its stack trace, through the standard `logging` module whenever a tool raises an unhandled exception. The Python, TypeScript, and Java SDKs read the `ANTHROPIC_LOG` environment variable to turn on the SDK’s logging, which includes request and response detail:

```bash
# Log at info level
export ANTHROPIC_LOG=info

# Log at debug level for more verbose output
export ANTHROPIC_LOG=debug
```

The Go, Ruby, C#, and PHP SDKs don’t read `ANTHROPIC_LOG`. Outside Python, no SDK logs a failed tool: to see why a tool failed, catch and log the exception inside the tool function before returning or rethrowing it.

### Intercepting tool errors

By default, the tool runner passes tool errors back to Claude, which can then respond appropriately. However, you might want to detect errors and handle them differently, for example, to stop execution early or implement custom error handling.

<Tabs exclude="shell">
  <Tab title="Python">
    ```python
    client = anthropic.Anthropic()
    # ...
    runner = client.beta.messages.tool_runner(
        model="claude-opus-5-6",
        max_tokens=1024,
        tools=[my_tool],
        messages=[{"role": "user", "content": "Run my_tool with the query 'hello'."}],
    )

    for message in runner:
        tool_response = None
        if message.stop_reason == "tool_use":
            tool_response = runner.generate_tool_call_response()

        if tool_response is not None:
            # tool_response is a dict: {"role": "user", "content": [...]}
            # Check if any tool result has an error
            for block in tool_response["content"]:
                if block.get("is_error"):
                    # Option 1: Raise an exception to stop the loop
                    raise RuntimeError(f"Tool failed: {json.dumps(block['content'])}")

                    # Option 2: Log and continue (let Claude handle it)
                    # logger.error(f"Tool error: {json.dumps(block['content'])}")

        # Process the message normally
        print(message.content)
    ```

    <Note>
      Call `runner.generate_tool_call_response()` in the loop to get the tool results and check them for errors before the runner sends them to Claude.
    </Note>
  </Tab>

  <Tab title="TypeScript">
    ```typescript
    const client = new Anthropic();
    // ...
    const runner = client.beta.messages.toolRunner({
      model: "claude-opus-5-6",
      max_tokens: 1024,
      tools: [myTool],
      messages: [{ role: "user", content: "Run my_tool with the query 'hello'." }]
    });

    for await (const message of runner) {
      const toolResultMessage =
        message.stop_reason === "tool_use" ? await runner.generateToolResponse() : null;

      if (toolResultMessage && typeof toolResultMessage.content !== "string") {
        // Check if any tool result has an error
        for (const block of toolResultMessage.content) {
          if (block.type === "tool_result" && block.is_error) {
            // Option 1: Throw to stop the loop
            throw new Error(`Tool failed: ${JSON.stringify(block.content)}`);

            // Option 2: Log and continue (let Claude handle it)
            // console.error(`Tool error: ${JSON.stringify(block.content)}`);
          }
        }
      }

      // Process the message normally
      console.log(message.content);
    }
    ```

    <Note>
      Call `runner.generateToolResponse()` in the loop to get the tool results and check them for errors before the runner sends them to Claude.
    </Note>
  </Tab>

  <Tab title="C#">
    The C# tool runner doesn’t expose a hook for inspecting the tool result before it’s sent to Claude. To control error content, throw `BetaToolError` from inside the tool body. The runner converts it to a `tool_result` with `is_error: true` and the content you supply.

    ```csharp
    var client = new AnthropicClient();

    var getWeatherTool = new BetaRunnableTool
    {
        Name = "get_weather",
        Definition = new BetaTool
        {
            Name = "get_weather",
            Description = "Get the current weather in a given location.",
            InputSchema = new InputSchema
            {
                Properties = new Dictionary<string, JsonElement>
                {
                    ["location"] = JsonSerializer.SerializeToElement(new { type = "string" }),
                },
                Required = ["location"],
            },
        },
        Run = async (toolUse, cancellationToken) =>
        {
            try
            {
                return await CallExternalWeatherService(
                    toolUse.Input["location"].GetString()!,
                    cancellationToken
                );
            }
            catch (HttpRequestException ex)
            {
                // Log here if you need to inspect the failure before Claude sees it.
                throw new BetaToolError($"Weather service unavailable: {ex.Message}");
            }
        },
    };

    var runner = client.Beta.Messages.ToolRunner(
        new MessageCreateParams
        {
            Model = Model.ClaudeOpus5_6,
            MaxTokens = 1024,
            Messages = [new BetaUserMessageParam { Content = "What's the weather in San Francisco?" }],
        },
        [getWeatherTool]
    );

    Console.WriteLine(await runner.RunUntilDoneAsync());
    ```
  </Tab>

  <Tab title="Go">
    Intercepting tool errors before they’re sent to Claude is not currently supported in the Go SDK. The runner converts an error returned from your handler into a tool result with `is_error: true` internally. To customize the error content, catch the error inside your handler and return a result instead of returning the error.
  </Tab>

  <Tab title="Java">
    Intercepting tool errors before they’re sent to Claude is not currently supported in the Java SDK. The runner catches any exception thrown from a tool’s function and converts it into a tool result with `is_error: true` automatically. To control the error content, catch the exception inside the function and return your own content.
  </Tab>

  <Tab title="PHP">
    The PHP tool runner does not currently expose tool results before they are appended. Exceptions thrown from a tool’s `run` closure are caught and sent to Claude as tool results with `is_error: true` automatically. To inspect or replace error content, use the manual `pushMessages()` pattern shown in [Modifying tool results](https://platform.claude.com/docs/en/agents-and-tools/tool-use/tool-runner#modifying-tool-results).
  </Tab>

  <Tab title="Ruby">
    ```ruby
    client = Anthropic::Client.new
    # ...
    runner = client.beta.messages.tool_runner(
      model: Anthropic::Model::CLAUDE_OPUS_5_6,
      max_tokens: 1024,
      tools: [MyTool.new],
      messages: [{role: "user", content: "Run my_tool with the query 'hello'."}]
    )

    loop do
      message = runner.next_message
      break unless message

      # By the time next_message returns, the runner has run this turn's tools and
      # appended their results as the last (user-role) message. Inspect them here,
      # before the next request sends them to Claude.
      tool_results = runner.params[:messages].last

      if tool_results && tool_results[:role] == :user && tool_results[:content].is_a?(Array)
        tool_results[:content].each do |block|
          if block[:type] == :tool_result && block[:is_error]
            # Option 1: Raise an exception to stop the loop
            raise "Tool failed: #{block[:content]}"

            # Option 2: Log and continue (let Claude handle it)
            # logger.error("Tool error: #{block[:content]}")
          end
        end
      end

      puts message.content
      break if message.stop_reason != :tool_use
    end
    ```

    <Note>
      The Ruby tool runner has no hook that returns the tool results. Once `runner.next_message` returns, they are the last entry in `runner.params[:messages]`, so check them there before the next request sends them to Claude.
    </Note>
  </Tab>

  <Tab title="Rust">
    The Rust SDK doesn’t have a tool runner. Use the [manual loop](https://platform.claude.com/docs/en/agents-and-tools/tool-use/handle-tool-calls) instead.
  </Tab>
</Tabs>

### Modifying tool results

You can modify tool results before they’re sent back to Claude. This is useful for adding metadata such as `cache_control` to enable [prompt caching](https://platform.claude.com/docs/en/build-with-claude/prompt-caching) on tool results, or for transforming the tool output.

<Tabs exclude="shell">
  <Tab title="Python">
    ```python
    client = anthropic.Anthropic()
    # ...
    runner = client.beta.messages.tool_runner(
        model="claude-opus-5-6",
        max_tokens=1024,
        tools=[search_documents],
        messages=[
            {
                "role": "user",
                "content": "Search for information about the climate of San Francisco",
            }
        ],
    )

    for message in runner:
        tool_response = None
        if message.stop_reason == "tool_use":
            tool_response = runner.generate_tool_call_response()

        if tool_response is not None:
            # tool_response is a dict: {"role": "user", "content": [...]}
            # Modify the tool result to add cache control
            for block in tool_response["content"]:
                if block["type"] == "tool_result":
                    # Add cache_control to cache this tool result
                    block["cache_control"] = {"type": "ephemeral"}

            # Append the modified response (this prevents auto-append of the original)
            runner.append_messages(message, tool_response)

        print(message.content)
    ```

    <Note>
      Call `runner.generate_tool_call_response()` to get the tool result, modify it, and pass it to `runner.append_messages()` so the runner does not append the original.
    </Note>
  </Tab>

  <Tab title="TypeScript">
    ```typescript
    const client = new Anthropic();
    // ...
    const runner = client.beta.messages.toolRunner({
      model: "claude-opus-5-6",
      max_tokens: 1024,
      tools: [searchDocuments],
      messages: [
        { role: "user", content: "Search for information about the climate of San Francisco" }
      ]
    });

    for await (const message of runner) {
      const toolResultMessage =
        message.stop_reason === "tool_use" ? await runner.generateToolResponse() : null;

      if (toolResultMessage && typeof toolResultMessage.content !== "string") {
        // Modify the tool result to add cache control
        for (const block of toolResultMessage.content) {
          if (block.type === "tool_result") {
            // Add cache_control to cache this tool result
            block.cache_control = { type: "ephemeral" };
          }
        }
        // No pushMessages call needed: the runner auto-appends both the assistant
        // message and the (now-mutated) cached tool response.
      }

      console.log(message.content);
    }
    ```

    <Note>
      Call `runner.generateToolResponse()` to get the tool result, then modify it in place. The runner appends the modified result for you.
    </Note>
  </Tab>

  <Tab title="C#">
    Modifying tool results before they’re appended (for example, to add `cache_control`) is not currently supported in the C# SDK. The runner constructs the `tool_result` block internally and provides no hook to alter it.
  </Tab>

  <Tab title="Go">
    The Go runner does not expose a hook to modify the outer `tool_result` block. You can, however, set `cache_control` on the inner content blocks your handler returns.

    ```go
    client := anthropic.NewClient()
    ctx := context.Background()

    searchDocuments, err := toolrunner.NewBetaToolFromJSONSchema(
    	"search_documents",
    	"Search documents for relevant information.",
    	func(ctx context.Context, input SearchDocumentsInput) (anthropic.BetaToolResultBlockParamContentUnion, error) {
    		return anthropic.BetaToolResultBlockParamContentUnion{
    			OfText: &anthropic.BetaTextBlockParam{
    				Text: fmt.Sprintf("Found 3 documents matching: %s", input.Query),
    				// Set cache_control on the inner content block. The outer
    				// tool_result block's cache_control is not currently
    				// settable through the Go runner.
    				CacheControl: anthropic.NewBetaCacheControlEphemeralParam(),
    			},
    		}, nil
    	},
    )
    if err != nil {
    	log.Fatal(err)
    }

    runner := client.Beta.Messages.NewToolRunner(
    	[]anthropic.BetaTool{searchDocuments},
    	anthropic.BetaToolRunnerParams{
    		BetaMessageNewParams: anthropic.BetaMessageNewParams{
    			Model:     anthropic.ModelClaudeOpus5_6,
    			MaxTokens: 1024,
    			Messages: []anthropic.BetaMessageParam{
    				anthropic.NewBetaUserMessage(anthropic.NewBetaTextBlock(
    					"Search for information about the climate of San Francisco",
    				)),
    			},
    		},
    	},
    )

    finalMessage, err := runner.RunToCompletion(ctx)
    if err != nil {
    	log.Fatal(err)
    }
    fmt.Println(finalMessage)
    ```
  </Tab>

  <Tab title="Java">
    To set `cache_control` on a tool result, build the returned `BetaToolResultBlockParam.Content` with `ofBlocks()` instead of `ofString()` and set `cacheControl` on the inner text block. The runner does not currently support setting `cache_control` on the outer `tool_result` block.

    ```java
    @JsonClassDescription("Search documents for relevant information")
    static class SearchDocuments {
        @JsonPropertyDescription("Search query")
        public String query;
    }

    BetaRunnableTool searchDocuments = BetaRunnableTool.of(SearchDocuments.class, input -> {
        String largeResult = "..."; // a long document worth caching
        return BetaToolResultBlockParam.Content.ofBlocks(List.of(
            BetaToolResultBlockParam.Content.Block.ofText(
                BetaTextBlockParam.builder()
                    .text(largeResult)
                    .cacheControl(BetaCacheControlEphemeral.builder().build())
                    .build())));
    });

    void main() {
        AnthropicClient client = AnthropicOkHttpClient.fromEnv();

        BetaToolRunner runner = client.beta()
            .messages()
            .toolRunner(MessageCreateParams.builder()
                .model(Model.CLAUDE_OPUS_5_6)
                .maxTokens(1024)
                .addUserMessage("Search for information about the climate of San Francisco")
                .addTool(searchDocuments)
                .build());

        for (BetaMessage message : runner) {
            IO.println(message);
        }
    }
    ```
  </Tab>

  <Tab title="PHP">
    The PHP tool runner has no callback to mutate the auto-generated `tool_result` block. To add fields such as `cache_control`, build the tool result yourself and push it. Calling `pushMessages()` skips the runner’s auto-append for that turn.

    ```php
    $client = new Client();
    // ...
    $runner = $client->beta->messages->toolRunner(
        maxTokens: 1024,
        messages: [
            ['role' => 'user', 'content' => 'Search for information about the climate of San Francisco.'],
        ],
        model: Model::CLAUDE_OPUS_5_6,
        tools: [$searchDocuments],
    );

    foreach ($runner as $message) {
        $toolResults = [];
        foreach ($message->content as $block) {
            if ($block instanceof \Anthropic\Beta\Messages\BetaToolUseBlock) {
                $toolResults[] = [
                    'type' => 'tool_result',
                    'tool_use_id' => $block->id,
                    'content' => $searchDocuments->run($block->input),
                    // Add cache_control to cache this tool result
                    'cache_control' => ['type' => 'ephemeral'],
                ];
            }
        }

        if ($toolResults !== []) {
            // pushMessages() flags state as mutated, so the runner skips its
            // automatic append. Push the assistant message and tool results.
            $runner->pushMessages(
                ['role' => 'assistant', 'content' => $message->content],
                ['role' => 'user', 'content' => $toolResults],
            );
        }
        // No tool call: leave state untouched so the loop exits.
    }
    ```
  </Tab>

  <Tab title="Ruby">
    ```ruby
    client = Anthropic::Client.new
    # ...
    runner = client.beta.messages.tool_runner(
      model: Anthropic::Model::CLAUDE_OPUS_5_6,
      max_tokens: 1024,
      tools: [SearchDocuments.new],
      messages: [{role: "user", content: "Search for information about the climate of San Francisco"}]
    )

    loop do
      message = runner.next_message
      break unless message

      # Access the most recent tool results from the messages array
      # The runner automatically adds tool results, but you can modify them
      tool_results_message = runner.params[:messages].last

      if tool_results_message && tool_results_message[:role] == :user && tool_results_message[:content].is_a?(Array)
        tool_results_message[:content].each do |block|
          if block[:type] == :tool_result
            # Modify the tool result to add cache control
            block[:cache_control] = {type: "ephemeral"}
          end
        end
      end

      puts message.content
      break if message.stop_reason != :tool_use
    end
    ```

    <Note>
      The Ruby tool runner has no hook that returns the tool results. Once `runner.next_message` returns, they are the last entry in `runner.params[:messages]`, so modify them there before the next request sends them to Claude.
    </Note>
  </Tab>

  <Tab title="Rust">
    The Rust SDK doesn’t have a tool runner. Use the [manual loop](https://platform.claude.com/docs/en/agents-and-tools/tool-use/handle-tool-calls) instead.
  </Tab>
</Tabs>

<Tip>
  Adding `cache_control` to tool results is particularly useful when tools return large amounts of data (such as document search results) that you want to cache for subsequent API calls. See [Prompt caching](https://platform.claude.com/docs/en/build-with-claude/prompt-caching) for more details on caching strategies.
</Tip>

## Streaming

Enable streaming to process each turn’s response incrementally. Each iteration yields a stream object that you can iterate for events.

<Tabs exclude="shell">
  <Tab title="Python">
    Set `stream=True` and use `get_final_message()` to get the accumulated message.

    ```python
    client = anthropic.Anthropic()
    # ...
    runner = client.beta.messages.tool_runner(
        model="claude-opus-5-6",
        max_tokens=1024,
        tools=[calculate_sum],
        messages=[{"role": "user", "content": "What is 15 + 27?"}],
        stream=True,
    )

    # When streaming, the runner returns BetaMessageStream
    for message_stream in runner:
        for event in message_stream:
            print("event:", event)
        print("message:", message_stream.get_final_message())

    print(runner.until_done())
    ```
  </Tab>

  <Tab title="TypeScript">
    Set `stream: true` and use `finalMessage()` to get the accumulated message.

    ```typescript
    const client = new Anthropic();
    // ...
    const runner = client.beta.messages.toolRunner({
      model: "claude-opus-5-6",
      max_tokens: 1024,
      messages: [{ role: "user", content: "What is 15 + 27?" }],
      tools: [calculateSumTool],
      stream: true
    });

    // When streaming, the runner returns BetaMessageStream
    for await (const messageStream of runner) {
      for await (const event of messageStream) {
        console.log("event:", event);
      }
      console.log("message:", await messageStream.finalMessage());
    }

    console.log(await runner);
    ```
  </Tab>

  <Tab title="C#">
    Call `runner.Streaming()` to get a nested async sequence: one inner stream for each API call.

    ```csharp
    var client = new AnthropicClient();
    // ...
    var runner = client.Beta.Messages.ToolRunner(
        new MessageCreateParams
        {
            Model = Model.ClaudeOpus5_6,
            MaxTokens = 1024,
            Messages = [new BetaUserMessageParam { Content = "What is 15 + 27?" }],
        },
        [calculateSumTool]
    );

    await foreach (var stream in runner.Streaming())
    {
        await foreach (var streamEvent in stream)
        {
            if (
                streamEvent.TryPickContentBlockDelta(out var deltaEvent)
                && deltaEvent.Delta.TryPickText(out var textDelta)
            )
            {
                Console.Write(textDelta.Text);
            }
        }
        Console.WriteLine();
    }
    ```
  </Tab>

  <Tab title="Go">
    Use `NewToolRunnerStreaming` and iterate `runner.AllStreaming(ctx)`. Each outer iteration yields a stream of events for one API call.

    ```go
    client := anthropic.NewClient()
    ctx := context.Background()
    // ...
    runner := client.Beta.Messages.NewToolRunnerStreaming(
    	[]anthropic.BetaTool{calculateSum},
    	anthropic.BetaToolRunnerParams{
    		BetaMessageNewParams: anthropic.BetaMessageNewParams{
    			Model:     anthropic.ModelClaudeOpus5_6,
    			MaxTokens: 1024,
    			Messages: []anthropic.BetaMessageParam{
    				anthropic.NewBetaUserMessage(anthropic.NewBetaTextBlock("What is 15 + 27?")),
    			},
    		},
    	},
    )

    for events, err := range runner.AllStreaming(ctx) {
    	if err != nil {
    		log.Fatal(err)
    	}
    	for event, err := range events {
    		if err != nil {
    			log.Fatal(err)
    		}
    		switch eventVariant := event.AsAny().(type) {
    		case anthropic.BetaRawContentBlockDeltaEvent:
    			switch deltaVariant := eventVariant.Delta.AsAny().(type) {
    			case anthropic.BetaTextDelta:
    				fmt.Print(deltaVariant.Text)
    			case anthropic.BetaInputJSONDelta:
    				fmt.Print(deltaVariant.PartialJSON)
    			}
    		case anthropic.BetaRawMessageStopEvent:
    			fmt.Println()
    		}
    	}
    }
    ```
  </Tab>

  <Tab title="Java">
    Call `runner.streaming()` to get a stream for each turn. Close each `StreamResponse` after use.

    ```java
    void main() {
        AnthropicClient client = AnthropicOkHttpClient.fromEnv();

        BetaToolRunner runner = client.beta()
            .messages()
            .toolRunner(MessageCreateParams.builder()
                .model(Model.CLAUDE_OPUS_5_6)
                .maxTokens(1024)
                .addUserMessage("What is 15 + 27?")
                .addTool(calculateSum)
                .build());

        for (StreamResponse<BetaRawMessageStreamEvent> stream : runner.streaming()) {
            try (stream) {
                stream.stream().forEach(event -> IO.println("event: " + event));
            }
        }
    }
    ```
  </Tab>

  <Tab title="PHP">
    Streaming is not currently available with the PHP tool runner.
  </Tab>

  <Tab title="Ruby">
    Use `each_streaming` to iterate over streaming events.

    ```ruby
    client = Anthropic::Client.new
    # ...
    runner = client.beta.messages.tool_runner(
      model: Anthropic::Model::CLAUDE_OPUS_5_6,
      max_tokens: 1024,
      tools: [CalculateSum.new],
      messages: [{role: "user", content: "What is 15 + 27?"}]
    )

    runner.each_streaming do |stream|
      stream.each do |event|
        case event
        when Anthropic::Streaming::TextEvent
          print event.text
        when Anthropic::Streaming::InputJsonEvent
          print event.partial_json
        end
      end
      puts
    end
    ```
  </Tab>

  <Tab title="Rust">
    The Rust SDK doesn’t have a tool runner. Use the [manual loop](https://platform.claude.com/docs/en/agents-and-tools/tool-use/handle-tool-calls) instead.
  </Tab>
</Tabs>

## Next steps

<CardGroup cols={2}>
  <Card title="Strict tool use" icon="check" href="https://platform.claude.com/docs/en/agents-and-tools/tool-use/strict-tool-use">
    Enforce JSON Schema compliance on Claude’s tool inputs.
  </Card>

  <Card title="Handle tool calls" icon="arrows-left-right" href="https://platform.claude.com/docs/en/agents-and-tools/tool-use/handle-tool-calls">
    Parse `tool_use` blocks, format `tool_result` responses, and handle errors with `is_error`.
  </Card>

  <Card title="Parallel tool use" icon="grid" href="https://platform.claude.com/docs/en/agents-and-tools/tool-use/parallel-tool-use">
    Enable, format, and disable parallel tool calls, with message-history guidance and troubleshooting.
  </Card>

  <Card title="Define tools" icon="hammer" href="https://platform.claude.com/docs/en/agents-and-tools/tool-use/define-tools">
    Specify tool schemas, write effective descriptions, and control when Claude calls your tools.
  </Card>
</CardGroup>

## Availability

Tool runner is in beta on every model.

### API support

* **[Managed Agents](https://platform.claude.com/docs/en/managed-agents/overview)**: The Python, TypeScript and Go SDKs have a session tool runner that runs your tools for a session’s custom tool calls. The session itself runs the agent loop.

#### Claude API, [Claude Platform on AWS](https://platform.claude.com/docs/en/build-with-claude/claude-platform-on-aws)

| API | Status | Models |
| ----- | ----- | ----- |
| [Messages API](https://platform.claude.com/docs/en/build-with-claude/working-with-messages) | Beta | [All models](https://platform.claude.com/docs/en/models/overview) |
| [Managed Agents](https://platform.claude.com/docs/en/managed-agents/overview) | Beta | All models |

#### [Amazon Bedrock](https://platform.claude.com/docs/en/build-with-claude/claude-in-amazon-bedrock), [Amazon Bedrock (bedrock-runtime)](https://platform.claude.com/docs/en/build-with-claude/claude-on-amazon-bedrock-legacy), [Claude Models on Google Cloud (Anthropic managed)](https://platform.claude.com/docs/en/build-with-claude/claude-models-on-google-cloud/anthropic-managed), [Claude Models on Google Cloud (Google managed)](https://platform.claude.com/docs/en/build-with-claude/claude-models-on-google-cloud/google-managed), [Microsoft Foundry](https://platform.claude.com/docs/en/build-with-claude/claude-in-microsoft-foundry)

| API | Status | Models |
| ----- | ----- | ----- |
| [Messages API](https://platform.claude.com/docs/en/build-with-claude/working-with-messages) | Beta | All models |