---
title: Tool search tool
url: https://platform.claude.com/docs/en/agents-and-tools/tool-use/tool-search-tool
description: Scale to hundreds or thousands of tools by letting Claude search your tool catalog and load only the tools it needs.
featureMetadata:
  status: stable
  zdr:
    eligibility: eligible
    note: Restrictions apply to [Covered Models](https://platform.claude.com/docs/en/manage-claude/api-and-data-retention#model-specific-data-retention-requirements). Server-side tool run by Anthropic; the tool definitions in the request are searched in memory per call and nothing is stored after the response.
  supportedModels:
    - claude-fable-5-2
    - claude-mythos-5-2
    - claude-fable-5-1
    - claude-mythos-5-1
    - claude-fable-5
    - claude-mythos-5
    - claude-mythos-preview
    - claude-opus-5-6
    - claude-opus-5-5
    - claude-opus-5
    - claude-sonnet-5-6
    - claude-sonnet-5-5
    - claude-sonnet-5
    - claude-haiku-5-5
    - claude-haiku-4-5-20251001
    - claude-opus-4-8
    - claude-opus-4-7
    - claude-opus-4-6
    - claude-sonnet-4-6
    - claude-opus-4-5-20251101
  supportedPlatforms:
    Claude API: stable
    Amazon Bedrock: stable
    Amazon Bedrock (bedrock-runtime):
      availability: stable
      note: Available through the InvokeModel API, not the Converse API.
    Claude Platform on AWS: stable
    Claude Models on Google Cloud (Anthropic managed): stable
    Claude Models on Google Cloud (Google managed): stable
    Microsoft Foundry: stable
---

The tool search tool lets Claude work with hundreds or thousands of tools by discovering and loading them on demand. Instead of loading all tool definitions into the context window up front, Claude searches your tool catalog (including tool names, descriptions, argument names, and argument descriptions) and loads only the tools it needs.

Loading every tool definition up front causes two problems as a tool library grows:

* **Context bloat:** A typical multiserver setup (GitHub, Slack, Sentry, Grafana, and Splunk) can consume \~55k tokens in definitions before Claude does any work. Tool search typically reduces this by over 85 percent, loading only the 3–5 tools Claude needs for a given request.
* **Tool selection accuracy:** Claude’s ability to pick the right tool degrades once you exceed 30–50 available tools. Because tool search loads only a focused set of relevant tools on demand, selection accuracy stays high even across thousands of tools.

For the models that support tool search, see [Model compatibility](https://platform.claude.com/docs/en/agents-and-tools/tool-use/tool-search-tool#model-compatibility). For the platforms that support it, see [Availability](https://platform.claude.com/docs/en/agents-and-tools/tool-use/tool-search-tool#feature-availability).

<Tip>
  For background on the scaling challenges that tool search solves, see [Advanced tool use](https://www.anthropic.com/engineering/advanced-tool-use). Tool search’s on-demand loading is also an instance of the broader just-in-time retrieval principle described in [Effective context engineering](https://www.anthropic.com/engineering/effective-context-engineering-for-ai-agents).
</Tip>

Tool search runs as a server-side tool, but you can also implement your own client-side tool search. See [Custom tool search implementation](https://platform.claude.com/docs/en/agents-and-tools/tool-use/tool-search-tool#custom-tool-search-implementation) for details.

<Note>
  Share feedback on this feature through the [feedback form](https://forms.gle/MhcGFFwLxuwnWTkYA).
</Note>

## Model compatibility

Both tool search variants are available on Claude 4.5 and later models.

## How tool search works

There are two tool search variants:

* **Regex** (`tool_search_tool_regex_20251119`): Claude constructs regex patterns to search for tools.
* **BM25** (`tool_search_tool_bm25_20251119`): Claude uses natural language queries to search for tools.

When you enable the tool search tool:

1. You include a tool search tool (for example, `tool_search_tool_regex_20251119` or `tool_search_tool_bm25_20251119`) in your `tools` list.
2. You provide every tool definition in the `tools` array and set `defer_loading: true` on the tools that shouldn’t load up front. At least one tool, normally the tool search tool itself, must stay non-deferred.
3. Initially, Claude’s context contains only the tool search tool and any non-deferred tools.
4. When Claude needs additional tools, it searches using a tool search tool.
5. The API runs the search and returns the matching tools as `tool_reference` blocks (up to 5 by default, although Claude can set a `limit` in its search input).
6. The API automatically expands these references into full tool definitions.
7. Claude selects from the discovered tools and calls them.

## Quick start

The following example includes the tool search tool and two deferred tools:

<CodeGroup>
  ```bash cURL
  curl https://api.anthropic.com/v1/messages \
    -H "x-api-key: $ANTHROPIC_API_KEY" \
    -H "anthropic-version: 2026-10-21" \
    -H "content-type: application/json" \
    -d '{
      "model": "claude-opus-5-6",
      "max_tokens": 2048,
      "messages": [
        {
          "role": "user",
          "content": "What is the weather in San Francisco?"
        }
      ],
      "tools": [
        {
          "type": "tool_search_tool_regex_20251119",
          "name": "tool_search_tool_regex"
        },
        {
          "name": "get_weather",
          "description": "Get the weather at a specific location",
          "input_schema": {
            "type": "object",
            "properties": {
              "location": {"type": "string"},
              "unit": {
                "type": "string",
                "enum": ["celsius", "fahrenheit"]
              }
            },
            "required": ["location"]
          },
          "defer_loading": true
        },
        {
          "name": "search_files",
          "description": "Search through files in the workspace",
          "input_schema": {
            "type": "object",
            "properties": {
              "query": {"type": "string"},
              "file_types": {
                "type": "array",
                "items": {"type": "string"}
              }
            },
            "required": ["query"]
          },
          "defer_loading": true
        }
      ]
    }'
  ```

  ```bash CLI
  ant messages create <<'YAML'
  model: claude-opus-5-6
  max_tokens: 2048
  messages:
    - role: user
      content: What is the weather in San Francisco?
  tools:
    - type: tool_search_tool_regex_20251119
      name: tool_search_tool_regex
    - name: get_weather
      description: Get the weather at a specific location
      input_schema:
        type: object
        properties:
          location:
            type: string
          unit:
            type: string
            enum: [celsius, fahrenheit]
        required: [location]
      defer_loading: true
    - name: search_files
      description: Search through files in the workspace
      input_schema:
        type: object
        properties:
          query:
            type: string
          file_types:
            type: array
            items:
              type: string
        required: [query]
      defer_loading: true
  YAML
  ```

  ```python Python
  client = anthropic.Anthropic()

  response = client.messages.create(
      model="claude-opus-5-6",
      max_tokens=2048,
      messages=[{"role": "user", "content": "What is the weather in San Francisco?"}],
      tools=[
          {"type": "tool_search_tool_regex_20251119", "name": "tool_search_tool_regex"},
          {
              "name": "get_weather",
              "description": "Get the weather at a specific location",
              "input_schema": {
                  "type": "object",
                  "properties": {
                      "location": {"type": "string"},
                      "unit": {"type": "string", "enum": ["celsius", "fahrenheit"]},
                  },
                  "required": ["location"],
              },
              "defer_loading": True,
          },
          {
              "name": "search_files",
              "description": "Search through files in the workspace",
              "input_schema": {
                  "type": "object",
                  "properties": {
                      "query": {"type": "string"},
                      "file_types": {"type": "array", "items": {"type": "string"}},
                  },
                  "required": ["query"],
              },
              "defer_loading": True,
          },
      ],
  )

  print(response)
  ```

  ```typescript TypeScript
  const client = new Anthropic();

  const response = await client.messages.create({
    model: "claude-opus-5-6",
    max_tokens: 2048,
    messages: [
      {
        role: "user",
        content: "What is the weather in San Francisco?"
      }
    ],
    tools: [
      {
        type: "tool_search_tool_regex_20251119",
        name: "tool_search_tool_regex"
      },
      {
        name: "get_weather",
        description: "Get the weather at a specific location",
        input_schema: {
          type: "object" as const,
          properties: {
            location: { type: "string" },
            unit: {
              type: "string",
              enum: ["celsius", "fahrenheit"]
            }
          },
          required: ["location"]
        },
        defer_loading: true
      },
      {
        name: "search_files",
        description: "Search through files in the workspace",
        input_schema: {
          type: "object" as const,
          properties: {
            query: { type: "string" },
            file_types: {
              type: "array",
              items: { type: "string" }
            }
          },
          required: ["query"]
        },
        defer_loading: true
      }
    ]
  });

  console.log(response);
  ```

  ```csharp C#
  AnthropicClient client = new();

  var parameters = new MessageCreateParams
  {
      Model = Model.ClaudeOpus5_6,
      MaxTokens = 2048,
      Messages = [new UserMessageParam { Content = "What is the weather in San Francisco?" }],
      Tools = [
          new ToolUnion(new ToolSearchToolRegex20251119
          {
              Type = ToolSearchToolRegex20251119Type.ToolSearchToolRegex20251119
          }),
          new ToolUnion(new Tool()
          {
              Name = "get_weather",
              Description = "Get the weather at a specific location",
              InputSchema = new InputSchema()
              {
                  Properties = new Dictionary<string, JsonElement>
                  {
                      ["location"] = JsonSerializer.SerializeToElement(new { type = "string" }),
                      ["unit"] = JsonSerializer.SerializeToElement(new { type = "string", @enum = new[] { "celsius", "fahrenheit" } }),
                  },
                  Required = ["location"],
              },
              DeferLoading = true,
          }),
          new ToolUnion(new Tool()
          {
              Name = "search_files",
              Description = "Search through files in the workspace",
              InputSchema = new InputSchema()
              {
                  Properties = new Dictionary<string, JsonElement>
                  {
                      ["query"] = JsonSerializer.SerializeToElement(new { type = "string" }),
                      ["file_types"] = JsonSerializer.SerializeToElement(new { type = "array", items = new { type = "string" } }),
                  },
                  Required = ["query"],
              },
              DeferLoading = true,
          }),
      ]
  };

  var message = await client.Messages.Create(parameters);
  Console.WriteLine(message);
  ```

  ```go Go
  client := anthropic.NewClient()

  response, err := client.Messages.New(context.TODO(), anthropic.MessageNewParams{
  	Model:     anthropic.ModelClaudeOpus5_6,
  	MaxTokens: 2048,
  	Messages: []anthropic.MessageParam{
  		anthropic.NewUserMessage(anthropic.NewTextBlock("What is the weather in San Francisco?")),
  	},
  	Tools: []anthropic.ToolUnionParam{
  		{OfToolSearchToolRegex20251119: &anthropic.ToolSearchToolRegex20251119Param{
  			Type: anthropic.ToolSearchToolRegex20251119TypeToolSearchToolRegex20251119,
  		}},
  		{OfTool: &anthropic.ToolParam{
  			Name:        "get_weather",
  			Description: anthropic.String("Get the weather at a specific location"),
  			InputSchema: anthropic.ToolInputSchemaParam{
  				Properties: map[string]any{
  					"location": map[string]any{"type": "string"},
  					"unit": map[string]any{
  						"type": "string",
  						"enum": []string{"celsius", "fahrenheit"},
  					},
  				},
  				Required: []string{"location"},
  			},
  			DeferLoading: anthropic.Bool(true),
  		}},
  		{OfTool: &anthropic.ToolParam{
  			Name:        "search_files",
  			Description: anthropic.String("Search through files in the workspace"),
  			InputSchema: anthropic.ToolInputSchemaParam{
  				Properties: map[string]any{
  					"query":      map[string]any{"type": "string"},
  					"file_types": map[string]any{"type": "array", "items": map[string]any{"type": "string"}},
  				},
  				Required: []string{"query"},
  			},
  			DeferLoading: anthropic.Bool(true),
  		}},
  	},
  })
  if err != nil {
  	log.Fatal(err)
  }
  fmt.Println(response.RawJSON())
  ```

  ```java Java
  import com.anthropic.models.messages.ToolSearchToolRegex20251119;

  void main() {
      AnthropicClient client = AnthropicOkHttpClient.fromEnv();

      InputSchema weatherSchema = InputSchema.builder()
          .properties(JsonValue.from(Map.of(
              "location", Map.of("type", "string"),
              "unit", Map.of(
                  "type", "string",
                  "enum", List.of("celsius", "fahrenheit")
              )
          )))
          .putAdditionalProperty("required", JsonValue.from(List.of("location")))
          .build();

      InputSchema searchSchema = InputSchema.builder()
          .properties(JsonValue.from(Map.of(
              "query", Map.of("type", "string"),
              "file_types", Map.of(
                  "type", "array",
                  "items", Map.of("type", "string")
              )
          )))
          .putAdditionalProperty("required", JsonValue.from(List.of("query")))
          .build();

      MessageCreateParams params = MessageCreateParams.builder()
          .model(Model.CLAUDE_OPUS_5_6)
          .maxTokens(2048L)
          .addUserMessage("What is the weather in San Francisco?")
          .addTool(ToolSearchToolRegex20251119.builder()
              .type(ToolSearchToolRegex20251119.Type.TOOL_SEARCH_TOOL_REGEX_20251119)
              .build())
          .addTool(Tool.builder()
              .name("get_weather")
              .description("Get the weather at a specific location")
              .inputSchema(weatherSchema)
              .deferLoading(true)
              .build())
          .addTool(Tool.builder()
              .name("search_files")
              .description("Search through files in the workspace")
              .inputSchema(searchSchema)
              .deferLoading(true)
              .build())
          .build();

      Message response = client.messages().create(params);
      IO.println(response);
  }
  ```

  ```php PHP
  $client = new Client();

  $message = $client->messages->create(
      maxTokens: 2048,
      messages: [
          ['role' => 'user', 'content' => 'What is the weather in San Francisco?'],
      ],
      model: Model::CLAUDE_OPUS_5_6,
      tools: [
          [
              'type' => 'tool_search_tool_regex_20251119',
              'name' => 'tool_search_tool_regex',
          ],
          [
              'name' => 'get_weather',
              'description' => 'Get the weather at a specific location',
              'input_schema' => [
                  'type' => 'object',
                  'properties' => [
                      'location' => ['type' => 'string'],
                      'unit' => [
                          'type' => 'string',
                          'enum' => ['celsius', 'fahrenheit'],
                      ],
                  ],
                  'required' => ['location'],
              ],
              'defer_loading' => true,
          ],
          [
              'name' => 'search_files',
              'description' => 'Search through files in the workspace',
              'input_schema' => [
                  'type' => 'object',
                  'properties' => [
                      'query' => ['type' => 'string'],
                      'file_types' => [
                          'type' => 'array',
                          'items' => ['type' => 'string'],
                      ],
                  ],
                  'required' => ['query'],
              ],
              'defer_loading' => true,
          ],
      ],
  );

  echo $message;
  ```

  ```ruby Ruby
  client = Anthropic::Client.new

  message = client.messages.create(
    model: Anthropic::Model::CLAUDE_OPUS_5_6,
    max_tokens: 2048,
    messages: [
      { role: "user", content: "What is the weather in San Francisco?" }
    ],
    tools: [
      {
        type: "tool_search_tool_regex_20251119",
        name: "tool_search_tool_regex"
      },
      {
        name: "get_weather",
        description: "Get the weather at a specific location",
        input_schema: {
          type: "object",
          properties: {
            location: { type: "string" },
            unit: {
              type: "string",
              enum: ["celsius", "fahrenheit"]
            }
          },
          required: ["location"]
        },
        defer_loading: true
      },
      {
        name: "search_files",
        description: "Search through files in the workspace",
        input_schema: {
          type: "object",
          properties: {
            query: { type: "string" },
            file_types: {
              type: "array",
              items: { type: "string" }
            }
          },
          required: ["query"]
        },
        defer_loading: true
      }
    ]
  )

  puts message
  ```

  ```rust Rust
  // cargo add anthropic schemars --features anthropic/schemars
  #[derive(JsonSchema)]
  struct GetWeather {
      location: String,
      unit: Option<Unit>,
  }

  #[derive(JsonSchema)]
  #[serde(rename_all = "lowercase")]
  enum Unit {
      Celsius,
      Fahrenheit,
  }

  #[derive(JsonSchema)]
  struct SearchFiles {
      query: String,
      file_types: Option<Vec<String>>,
  }

  #[tokio::main]
  async fn main() -> anthropic::Result<()> {
      let client = Client::from_env()?;

      let tool_search = ToolSearchToolRegex20251119::new(
          ToolSearchToolRegex20251119Type::ToolSearchToolRegex20251119,
      );

      let get_weather = Tool::for_type::<GetWeather>("get_weather")
          .description("Get the weather at a specific location")
          .defer_loading(true);

      let search_files = Tool::for_type::<SearchFiles>("search_files")
          .description("Search through files in the workspace")
          .defer_loading(true);

      let question = MessageParam::user("What is the weather in San Francisco?");
      let params = MessageCreateParams::builder()
          .model(Model::ClaudeOpus5_6)
          .max_tokens(2048)
          .messages([question])
          .add_tool(tool_search)
          .add_tool(get_weather)
          .add_tool(search_files)
          .build();
      let response = client.messages().create(params).await?;
      println!("{response:#?}");
      Ok(())
  }
  ```
</CodeGroup>

Claude searches the catalog, discovers `get_weather`, and calls it. The response ends with `stop_reason: "tool_use"`. Run the discovered tool and return a `tool_result` as in [Handle tool calls](https://platform.claude.com/docs/en/agents-and-tools/tool-use/handle-tool-calls). [Response format](https://platform.claude.com/docs/en/agents-and-tools/tool-use/tool-search-tool#response-format) shows the blocks you get back and what to send next.

## Tool definition

The tool search tool has two variants:

```json JSON
{
  "type": "tool_search_tool_regex_20251119",
  "name": "tool_search_tool_regex"
}
```

```json JSON
{
  "type": "tool_search_tool_bm25_20251119",
  "name": "tool_search_tool_bm25"
}
```

<Warning>
  **Regex variant query format: Python regex, not natural language**

  With `tool_search_tool_regex_20251119`, Claude writes Python `re.search()` patterns, not natural language queries. Matching is case-insensitive. Common patterns include the following:

  * `"weather"`: matches tool names and descriptions containing “weather”
  * `"get_.*_data"`: matches tools such as `get_user_data` and `get_weather_data`
  * `"database.*query|query.*database"`: matches either word order

  Maximum pattern length: 200 characters
</Warning>

<Note>
  **BM25 variant query format: natural language**

  With `tool_search_tool_bm25_20251119`, Claude searches with natural language queries. Maximum query length: 500 characters.
</Note>

### Deferred tool loading

Mark tools for on-demand loading by adding `defer_loading: true`:

```json JSON
{
  "name": "get_weather",
  "description": "Get current weather for a location",
  "input_schema": {
    "type": "object",
    "properties": {
      "location": { "type": "string" },
      "unit": { "type": "string", "enum": ["celsius", "fahrenheit"] }
    },
    "required": ["location"]
  },
  "defer_loading": true
}
```

`defer_loading` controls what enters the context window, not what you send in the request:

* You still send every tool’s full definition in the `tools` array on every request, including the deferred ones. The API needs them server-side to run the search and expand `tool_reference` blocks.
* Tools without `defer_loading` load into context immediately.
* Tools with `defer_loading: true` load only when Claude discovers them through search.
* Never set `defer_loading: true` on the tool search tool itself.
* Keep your 3–5 most frequently used tools non-deferred so Claude can call them without searching first.

The computer use and browser use toolsets (`computer_toolset_20260801` and `browser_toolset_20260801`) take `defer_loading` for each member tool inside the entry’s `configs` object, not on the entry itself; a request that sets it at the entry level is rejected. Because a toolset defers and expands as a unit, `defer_loading` must resolve to the same value on every enabled member, and when Claude discovers the toolset through search, every enabled member loads at once. See [Client toolsets](https://platform.claude.com/docs/en/agents-and-tools/tool-use/tool-reference#client-toolsets) for the `configs` format.

Both tool search variants (`regex` and `bm25`) search tool names, descriptions, argument names, and argument descriptions.

Internally, the API excludes deferred tools from the system-prompt prefix. When Claude discovers a deferred tool through tool search, the API appends a `tool_reference` block inline in the conversation, then expands it into the full tool definition before passing it to Claude.

On [Claude 5.5 and earlier models](https://platform.claude.com/docs/en/build-with-claude/structured-outputs/earlier-models#grammar-compilation-and-caching), the grammar for [strict mode](https://platform.claude.com/docs/en/agents-and-tools/tool-use/strict-tool-use) builds from the full list of tools, so using `defer_loading` with strict mode doesn’t make the API recompile the grammar.

## Response format

When Claude uses the tool search tool, the response includes the following block types:

```json JSON
{
  "role": "assistant",
  "content": [
    {
      "type": "text",
      "text": "I'll search for tools to help with the weather information."
    },
    {
      "type": "server_tool_use",
      "id": "srvtoolu_01ABC123",
      "name": "tool_search_tool_regex",
      "input": {
        "pattern": "weather",
        "limit": 10
      }
    },
    {
      "type": "tool_search_tool_result",
      "tool_use_id": "srvtoolu_01ABC123",
      "content": {
        "type": "tool_search_tool_search_result",
        "tool_references": [{ "type": "tool_reference", "tool_name": "get_weather" }]
      }
    },
    {
      "type": "text",
      "text": "I found a weather tool. Let me get the weather for San Francisco."
    },
    {
      "type": "tool_use",
      "id": "toolu_01XYZ789",
      "name": "get_weather",
      "input": { "location": "San Francisco", "unit": "fahrenheit" }
    }
  ],
  "stop_reason": "tool_use"
}
```

### Understanding the response

* **`server_tool_use`:** Claude’s call to the tool search tool. The search runs on Anthropic’s servers. Never return a `tool_result` for its `srvtoolu_...` ID. The `input` holds the search (`pattern` for the regex variant, `query` for BM25) and might include an optional `limit`, an integer from 1 to 10,000 that caps how many matching tools the search returns (default: 5).
* **`tool_search_tool_result`:** the search results, in a nested `tool_search_tool_search_result` object. Keep it in the message history as is.
* **`tool_references`:** an array of `tool_reference` objects pointing to discovered tools. The API expands these for Claude. You never expand them yourself.
* **`tool_use`:** Claude’s call to a discovered tool. Run it and return a `tool_result` exactly as in standard tool use.

The API automatically expands `tool_reference` blocks into full tool definitions before showing them to Claude. You don’t need to handle this expansion yourself, as long as you provide all matching tool definitions in the `tools` parameter.

### Continuing the conversation

On the next request, pass the assistant’s content back unchanged, including the `server_tool_use` and `tool_search_tool_result` blocks. Add your `tool_result` for the discovered tool in a user message, and send the same `tools` array: the search tool plus every deferred definition. Don’t return a `tool_result` for the `srvtoolu_...` ID: the API rejects the request. The API expands `tool_reference` blocks throughout the conversation history, so Claude can reuse discovered tools in later turns without re-searching. A search that matches nothing returns a `tool_search_tool_search_result` with an empty `tool_references` array, not an error.

## MCP integration

If your tools come from MCP servers through the [MCP connector](https://platform.claude.com/docs/en/agents-and-tools/mcp-connector), you don’t set `defer_loading` on individual tool definitions. Instead, set it once on the `mcp_toolset` entry’s `default_config` for the whole server, or per tool in its `configs`. See [MCP toolset configuration](https://platform.claude.com/docs/en/agents-and-tools/mcp-connector#mcp-toolset-configuration).

## Custom tool search implementation

You can implement your own tool search logic (for example, using embeddings or semantic search) by returning `tool_reference` blocks from a custom tool. When Claude calls your custom search tool, return a standard `tool_result` with `tool_reference` blocks in the content array:

```json JSON
{
  "type": "tool_result",
  "tool_use_id": "toolu_your_tool_id",
  "content": [{ "type": "tool_reference", "tool_name": "discovered_tool_name" }]
}
```

Every tool referenced must have a corresponding tool definition in the top-level `tools` parameter, normally with `defer_loading: true`. This lets you use search methods the built-in variants don’t provide, such as embedding-based retrieval, and the API expands the returned `tool_reference` blocks the same way.

<Note>
  The `tool_search_tool_result` format shown in the [Response format](https://platform.claude.com/docs/en/agents-and-tools/tool-use/tool-search-tool#response-format) section is the server-side format used internally by Anthropic’s built-in tool search. For custom client-side implementations, always use the standard `tool_result` format with `tool_reference` content blocks as shown in the preceding example.
</Note>

For a complete example using embeddings, see the [tool search with embeddings](https://platform.claude.com/cookbook/tool-use-tool-search-with-embeddings) recipe.

## Error handling

<Note>
  [Tool use examples](https://platform.claude.com/docs/en/agents-and-tools/tool-use/define-tools#providing-tool-use-examples) work with tool search: when Claude discovers a deferred tool, the API expands its `input_examples` along with its definition.
</Note>

### HTTP errors (400 status)

These errors prevent the API from processing the request:

**All tools deferred:**

```json
{
  "type": "error",
  "error": {
    "type": "invalid_request_error",
    "message": "At least one tool must have defer_loading=false. All tools cannot be deferred."
  }
}
```

**Missing tool definition:**

```json
{
  "type": "error",
  "error": {
    "type": "invalid_request_error",
    "message": "Tool reference 'unknown_tool' not found in available tools"
  }
}
```

### Tool result errors (200 status)

When a tool search operation fails during execution, the API returns a 200 response with the error in the body:

```json JSON
{
  "type": "tool_search_tool_result",
  "tool_use_id": "srvtoolu_01ABC123",
  "content": {
    "type": "tool_search_tool_result_error",
    "error_code": "invalid_tool_input",
    "error_message": "Invalid regular expression pattern: missing ) at position 1"
  }
}
```

The API defines these `error_code` values:

* `invalid_tool_input`: the search input was invalid, for example a malformed regex pattern or a pattern over the 200-character limit
* `unavailable`: the search couldn’t run, for example because it timed out or the service was unavailable
* `too_many_requests`: rate limit exceeded for tool search operations
* `execution_time_exceeded`: not returned by tool search, which reports a timeout as `unavailable`

### Common mistakes

<Accordion title="400 error: all tools are deferred">
  **Cause:** You set `defer_loading: true` on every tool, including the tool search tool.

  **Fix:** Remove `defer_loading` from the tool search tool:

  ```json
  {
    "type": "tool_search_tool_regex_20251119",
    "name": "tool_search_tool_regex"
  }
  ```
</Accordion>

<Accordion title="400 error: missing tool definition">
  **Cause:** A `tool_reference` points to a tool not in your `tools` array.

  **Fix:** Ensure every tool that could be discovered has a complete definition:

  ```json
  {
    "name": "my_tool",
    "description": "Full description here",
    "input_schema": {
      "type": "object"
    },
    "defer_loading": true
  }
  ```
</Accordion>

<Accordion title="Claude doesn’t find expected tools">
  **Cause:** The regex pattern doesn’t match the tool’s name, description, argument names, or argument descriptions.

  **Debugging steps:**

  1. Check tool name, description, argument names, and argument descriptions. Claude searches all of these fields.
  2. Test your pattern: `import re; re.search(r"your_pattern", "tool_name", re.IGNORECASE)`.
  3. Matching is case-insensitive, so casing differences aren’t the problem.
  4. Claude uses broad patterns such as `".*weather.*"`, not exact matches.

  **Tip:** Add common keywords to tool descriptions to improve discoverability.
</Accordion>

## Prompt caching

To learn how `defer_loading` preserves prompt caching, see [Tool use with prompt caching](https://platform.claude.com/docs/en/agents-and-tools/tool-use/tool-use-with-prompt-caching).

A tool with `defer_loading: true` can’t also carry `cache_control`: the API returns a 400. Put the cache breakpoint on a non-deferred tool.

## Streaming

With streaming enabled, you receive tool search events as part of the stream:

```sse
event: content_block_start
data: {"type": "content_block_start", "index": 1, "content_block": {"type": "server_tool_use", "id": "srvtoolu_xyz789", "name": "tool_search_tool_regex"}}

// Search pattern streamed
event: content_block_delta
data: {"type": "content_block_delta", "index": 1, "delta": {"type": "input_json_delta", "partial_json": "{\"pattern\":\"weather\"}"}}

// Pause while search runs

// Search results streamed
event: content_block_start
data: {"type": "content_block_start", "index": 2, "content_block": {"type": "tool_search_tool_result", "tool_use_id": "srvtoolu_xyz789", "content": {"type": "tool_search_tool_search_result", "tool_references": [{"type": "tool_reference", "tool_name": "get_weather"}]}}}

// Claude continues with discovered tools
```

## Batch requests

You can include the tool search tool in the [Message Batches API](https://platform.claude.com/docs/en/build-with-claude/batch-processing).

## Limits and best practices

### Limits

* **Maximum deferred tools:** 10,000 tools with `defer_loading: true` for each request
* **Search results:** each search returns up to 5 matching tools by default; Claude can set `limit` in its search input to any integer from 1 to 10,000
* **Pattern and query length:** maximum 200 characters for regex patterns and 500 characters for BM25 queries
* **Model support:** see [Model compatibility](https://platform.claude.com/docs/en/agents-and-tools/tool-use/tool-search-tool#model-compatibility)
* **Platform support:** see [Availability](https://platform.claude.com/docs/en/agents-and-tools/tool-use/tool-search-tool#feature-availability)
* **[Amazon Bedrock (`bedrock-runtime`)](https://platform.claude.com/docs/en/build-with-claude/claude-on-amazon-bedrock-legacy):** tool search works through the InvokeModel API

### When to use tool search

Use tool search when any of the following apply:

* You have 10 or more tools available.
* Your tool definitions consume more than 10k tokens.
* Tool selection accuracy drops as you add more tools.
* You aggregate multiple MCP servers (200+ tools).
* Your tool library grows over time.

Standard tool calling, without tool search, is a better fit when you have fewer than 10 tools, every tool is used in every request, or your tool definitions are small (less than 100 tokens total).

### Optimization tips

* Keep your 3–5 most frequently used tools non-deferred.
* Write clear, descriptive tool names and descriptions.
* Use consistent namespacing in tool names: prefix by service or resource (for example, `github_`, `slack_`) so one search matches the whole group.
* Use keywords in descriptions that match how users describe tasks.
* Add a system prompt section describing available tool categories: “You can search for tools to interact with Slack, GitHub, and Jira.”
* Monitor which tools Claude discovers to refine your descriptions.

## Usage

Tool search isn’t metered as a separate server tool. The response’s `usage.server_tool_use` object has no tool search field, and the tool definitions that search loads into context count as input tokens like any other tool definition.

## Next steps

<CardGroup cols={2}>
  <Card title="Memory tool" icon="brain" href="https://platform.claude.com/docs/en/agents-and-tools/tool-use/memory-tool">
    Let Claude store and retrieve information across conversations by implementing the memory tool’s file operations in your application.
  </Card>

  <Card title="Tool reference" icon="book" href="https://platform.claude.com/docs/en/agents-and-tools/tool-use/tool-reference">
    Directory of Anthropic-provided tools and reference for optional tool definition properties.
  </Card>

  <Card title="MCP connector" icon="link" href="https://platform.claude.com/docs/en/agents-and-tools/mcp-connector">
    Configure MCP toolsets with deferred loading.
  </Card>

  <Card title="Tool use with prompt caching" icon="bolt" href="https://platform.claude.com/docs/en/agents-and-tools/tool-use/tool-use-with-prompt-caching">
    Cache tool definitions across turns and understand what invalidates your cache.
  </Card>

  <Card title="Define tools" icon="hammer" href="https://platform.claude.com/docs/en/agents-and-tools/tool-use/define-tools">
    Specify tool schemas, write effective descriptions, and control when Claude calls your tools.
  </Card>
</CardGroup>

## Availability

Tool search tool is available on every model and eligible for zero data retention.

### API support

* **[Managed Agents](https://platform.claude.com/docs/en/managed-agents/overview)**: Not available.

#### Claude API, [Amazon Bedrock](https://platform.claude.com/docs/en/build-with-claude/claude-in-amazon-bedrock), [Claude Platform on AWS](https://platform.claude.com/docs/en/build-with-claude/claude-platform-on-aws), [Claude Models on Google Cloud (Anthropic managed)](https://platform.claude.com/docs/en/build-with-claude/claude-models-on-google-cloud/anthropic-managed), [Claude Models on Google Cloud (Google managed)](https://platform.claude.com/docs/en/build-with-claude/claude-models-on-google-cloud/google-managed), [Microsoft Foundry](https://platform.claude.com/docs/en/build-with-claude/claude-in-microsoft-foundry)

| API | Status | Models |
| ----- | ----- | ----- |
| [Messages API](https://platform.claude.com/docs/en/build-with-claude/working-with-messages) | Available | [All models](https://platform.claude.com/docs/en/models/overview) |

#### [Amazon Bedrock (bedrock-runtime)](https://platform.claude.com/docs/en/build-with-claude/claude-on-amazon-bedrock-legacy)

| API | Status | Models |
| ----- | ----- | ----- |
| [Messages API](https://platform.claude.com/docs/en/build-with-claude/working-with-messages) | Available<sup>1</sup> | All models |

1. Available through the InvokeModel API, not the Converse API.

### Data handling

[Data handling overview](https://platform.claude.com/docs/en/manage-claude/api-and-data-retention#feature-eligibility)

| Item | Zero data retention | HIPAA |
| ----- | ----- | ----- |
| Status | Eligible (restrictions apply to [Covered Models](https://platform.claude.com/docs/en/manage-claude/api-and-data-retention#model-specific-data-retention-requirements)) | Not eligible |
| Details | Server-side tool run by Anthropic; the tool definitions in the request are searched in memory per call and nothing is stored after the response. | — |

Applicable endpoints:

* `/v1/messages` with `tool_search` tool