---
title: Troubleshooting tool use
url: https://platform.claude.com/docs/en/agents-and-tools/tool-use/troubleshooting-tool-use
description: Fix the most common tool-use errors with symptom-to-fix diagnostic tables.
---

Find the symptom or error you see, and then apply the fix listed for it.

## Claude calls the wrong tool

| Symptom | Likely cause | Fix |
| ----- | ----- | ----- |
| Claude calls tool A when you wanted tool B | Description ambiguity | Sharpen descriptions. Differentiate tools by WHEN to use them, not only WHAT they do. See [Define tools](https://platform.claude.com/docs/en/agents-and-tools/tool-use/define-tools). |
| Claude never calls your tool | Tool name collision or overly generic schema | Check for duplicate names across your tool list. Add `input_examples` to make the intended use concrete. |
| Claude calls with wrong parameter types | Ambiguous schema | Add `strict: true` (if your schema is in the supported subset) or add `input_examples`. |

## Claude invents tool parameters

| Symptom | Likely cause | Fix |
| ----- | ----- | ----- |
| Parameter that doesn’t exist in your schema | Model over-generation without strict mode | Add `strict: true` if your schema is in the [supported subset](https://platform.claude.com/docs/en/agents-and-tools/tool-use/strict-tool-use). |
| Parameter values outside your enum | Missing strict mode or too-large enum | Shrink the enum or add `input_examples` showing valid choices. |

## Parallel tool calls don’t work

| Symptom | Likely cause | Fix |
| ----- | ----- | ----- |
| Claude calls tools sequentially when parallel would be better | Message history formatting | Send multiple `tool_result` blocks in ONE user message, not one per turn. See [Parallel tool use](https://platform.claude.com/docs/en/agents-and-tools/tool-use/parallel-tool-use). |
| `disable_parallel_tool_use` seems ignored | Set too late in the conversation | Set it on the request that returns `tool_use`. Setting it on a later request has no effect on earlier tool calls. |

## Cache keeps invalidating

| Symptom | Likely cause | Fix |
| ----- | ----- | ----- |
| Every request is a cache miss | `tool_choice`, the thinking configuration, or `output_config.effort` varying between requests | Keep `tool_choice` stable or place the `cache_control` breakpoint before the variation point; hold the thinking configuration and effort level constant for the life of a cached conversation. See [Tool use with prompt caching](https://platform.claude.com/docs/en/agents-and-tools/tool-use/tool-use-with-prompt-caching) and [Thinking context and caching](https://platform.claude.com/docs/en/build-with-claude/thinking/reference/context-and-caching#prompt-caching). |
| Adding a tool mid-conversation breaks cache | Tool prepended to the tools array | Declare the tool with `defer_loading: true` from the first request and let tool search load it inline, instead of adding it to the array later. |

## Errors at request time

The Error column shows part of each message, and `...` stands for text that varies.

| Error | Cause | Fix |
| ----- | ----- | ----- |
| `tool_use ids were found without tool_result blocks immediately after` | Missing `tool_result` for some `tool_use` IDs, or `tool_result` is not the first content block in the user message | Return one `tool_result` for every `tool_use` block in the assistant response. Put `tool_result` blocks before any text. See [Handle tool calls](https://platform.claude.com/docs/en/agents-and-tools/tool-use/handle-tool-calls) and [Parallel tool use](https://platform.claude.com/docs/en/agents-and-tools/tool-use/parallel-tool-use). |
| `was found without a corresponding ... block` | The follow-up request keeps a waiting server tool from running | See [A server tool call has no result block](https://platform.claude.com/docs/en/agents-and-tools/tool-use/troubleshooting-tool-use#a-server-tool-call-has-no-result-block). |
| `The block is bound to a different conversation` | On a [model with preserved thinking](https://platform.claude.com/docs/en/build-with-claude/preserved-thinking/prefix-checks#outcomes), you sent a thinking block back after changing the system prompt, the tools, or a message before the block | To continue the conversation, [drop the invalid thinking blocks](https://platform.claude.com/docs/en/build-with-claude/preserved-thinking/fix-bound-to-a-different-conversation). To prevent the error, [append updates instead of editing what you already sent](https://platform.claude.com/docs/en/build-with-claude/preserved-thinking/change-tools-or-instructions). |
| `Unsupported regex feature in pattern field: ...` | A strict tool’s `pattern` uses a regex feature that strict mode can’t compile, such as a backreference, a word boundary, or a large `{n,m}` range | Simplify the pattern. See [JSON Schema limitations](https://platform.claude.com/docs/en/build-with-claude/structured-outputs/schema-rules#json-schema-limitations). |
| `Invalid regex in pattern field: ...` | A strict tool’s `pattern` has a lookahead, a lookbehind, or a syntax error | Remove any lookahead or lookbehind and fix any syntax errors. See [JSON Schema limitations](https://platform.claude.com/docs/en/build-with-claude/structured-outputs/schema-rules#json-schema-limitations). |
| `At least one tool must have defer_loading=false` | Every tool has `defer_loading: true` | Remove `defer_loading` from at least one tool. Never defer the tool search tool itself. |

### A server tool call has no result block

A [server tool](https://platform.claude.com/docs/en/agents-and-tools/tool-use/server-tools) is still waiting to run when its `server_tool_use` or `mcp_tool_use` block has no result block. The error `was found without a corresponding ... block` means the follow-up request keeps the waiting tool from running. The error message and the previous `stop_reason` show why. Use the first case that matches:

* **The message ends with ``but no `<name>` tool was provided`` or `is not available after the last message`:** Here, `<name>` is the tool’s name, such as `web_search`. The request no longer defines the tool. Send the same `tools` array as before, and the same `mcp_servers` for an MCP tool.
* **The previous `stop_reason` was `tool_use`:** Your user message had content after the `tool_result` blocks. Send only the `tool_result` blocks, one for each client `tool_use` block.
* **The previous `stop_reason` was `pause_turn`:** You added a user message. Remove it so that the request ends with the paused response as an `assistant` message.

For the full steps, see [When a server tool is still waiting](https://platform.claude.com/docs/en/build-with-claude/handling-stop-reasons#when-a-server-tool-is-still-waiting) and the [`pause_turn` stop reason](https://platform.claude.com/docs/en/build-with-claude/handling-stop-reasons#pause-turn).

## Error: thinking blocks cannot be modified

If a request fails with a 400 `invalid_request_error` whose message contains `` `thinking` or `redacted_thinking` blocks in the latest assistant message cannot be modified `` when continuing a conversation after a tool call, your application is altering the assistant’s thinking blocks before sending them back. Send the entire assistant message back unchanged, then append your `tool_result`.

See [Thinking blocks cannot be modified](https://platform.claude.com/docs/en/api/errors#thinking-blocks-cannot-be-modified) for the full error and fix steps.

## Claude flags tool results as prompt injection

| Symptom | Likely cause | Fix |
| ----- | ----- | ----- |
| Claude refuses to act on a tool result, or asks the user to confirm instructions that came from it | Your own instructions are being delivered inside the `tool_result` content | Claude is trained to treat instructions inside tool results as potentially untrusted third-party content. Move your instructions out of the tool result: send them in a `user` turn after the `tool_result` block, or, on supported models, in a [mid-conversation system message](https://platform.claude.com/docs/en/build-with-claude/mid-conversation-system-messages). Keep the tool result to just the data. See [Mitigate jailbreaks and prompt injections](https://platform.claude.com/docs/en/test-and-evaluate/strengthen-guardrails/mitigate-jailbreaks#indirect-prompt-injection). |

## JSON escaping differences between model versions

| Symptom | Cause | Fix |
| ----- | ----- | ----- |
| String comparison on tool inputs fails with newer models | Unicode and forward-slash escaping differs between model versions | Parse with `json.loads()` or `JSON.parse()`. Never do raw string matching on serialized input. |

## Next steps

<CardGroup cols={3}>
  <Card title="Define tools" href="https://platform.claude.com/docs/en/agents-and-tools/tool-use/define-tools">
    Write schemas and descriptions that steer Claude toward the right tool.
  </Card>

  <Card title="Handle tool calls" href="https://platform.claude.com/docs/en/agents-and-tools/tool-use/handle-tool-calls">
    Run tools and return results in the required message format.
  </Card>

  <Card title="Tool reference" href="https://platform.claude.com/docs/en/agents-and-tools/tool-use/tool-reference">
    Full directory of Anthropic-provided tools and their version strings.
  </Card>
</CardGroup>