---
title: "Tutorial: Build a tool-using agent"
url: https://platform.claude.com/docs/en/agents-and-tools/tool-use/build-a-tool-using-agent
description: A guided walkthrough from a single tool call to a production-ready agentic loop.
---

This tutorial builds a calendar-management agent in five concentric rings. Each ring is a complete, runnable program that adds exactly one concept to the ring before it. By the end you will have written the agentic loop by hand and then replaced it with the tool runner SDK abstraction.

The example tool is `create_calendar_event`. Its schema uses nested objects, arrays, and optional fields, so you will see how Claude handles realistic input shapes rather than a single flat string.

<Note>
  Every ring runs standalone. Copy any ring into a fresh file and it will run without the code from earlier rings.
</Note>

## Ring 1: Single tool, single turn

The smallest possible tool-using program: one tool, one user message, one tool call, one result. The code is heavily commented so you can map each line to the [tool use lifecycle](https://platform.claude.com/docs/en/agents-and-tools/tool-use/how-tool-use-works).

The request sends a `tools` array alongside the user message. When Claude determines that a tool call is needed, the response comes back with `stop_reason: "tool_use"` and a `tool_use` content block containing the tool name, a unique `id`, and the structured `input`. Your code runs the tool, then sends the result back in a `tool_result` block whose `tool_use_id` matches the `id` from the call.

<CodeGroup exclude="shell:cURL, shell:CLI">
  <CodeGroupItem language="cURL">
    This workflow needs more logic than a single shell command. Use the [Anthropic SDK](https://platform.claude.com/docs/en/cli-sdks-libraries/overview) to run it.
  </CodeGroupItem>

  <CodeGroupItem language="CLI">
    This workflow needs more logic than a single shell command. Use the [Anthropic SDK](https://platform.claude.com/docs/en/cli-sdks-libraries/overview) to run it.
  </CodeGroupItem>

  ```python Python
  # Ring 1: Single tool, single turn.

  import json

  import anthropic

  # Create a client. It reads ANTHROPIC_API_KEY from the environment.
  client = anthropic.Anthropic()

  # Define one tool. The input_schema is a JSON Schema object describing
  # the arguments Claude should pass when it calls this tool. This schema
  # includes nested objects (recurrence), arrays (attendees), and optional
  # fields, which is closer to real-world tools than a flat string argument.
  tools = [
      {
          "name": "create_calendar_event",
          "description": "Create a calendar event with attendees and optional recurrence.",
          "input_schema": {
              "type": "object",
              "properties": {
                  "title": {"type": "string"},
                  "start": {"type": "string", "format": "date-time"},
                  "end": {"type": "string", "format": "date-time"},
                  "attendees": {
                      "type": "array",
                      "items": {"type": "string", "format": "email"},
                  },
                  "recurrence": {
                      "type": "object",
                      "properties": {
                          "frequency": {"enum": ["daily", "weekly", "monthly"]},
                          "count": {"type": "integer", "minimum": 1},
                      },
                  },
              },
              "required": ["title", "start", "end"],
          },
      }
  ]

  # Send the user's request along with the tool definition. Claude determines
  # whether to call the tool based on the request and the tool description.
  response = client.messages.create(
      model="claude-opus-5-6",
      max_tokens=1024,
      tools=tools,
      tool_choice={"type": "auto", "disable_parallel_tool_use": True},
      messages=[
          {
              "role": "user",
              "content": "Schedule a 30-minute sync with alice@example.com and bob@example.com on Monday, March 30, 2026 at 10am.",
          }
      ],
  )

  # When Claude calls a tool, the response has stop_reason "tool_use"
  # and the content array contains a tool_use block alongside any text.
  print(f"stop_reason: {response.stop_reason}")

  # Find the tool_use block. A response might contain text blocks before the
  # tool_use block, so scan the content array rather than assuming position.
  tool_use = next(block for block in response.content if block.type == "tool_use")
  print(f"Tool: {tool_use.name}")
  print(f"Input: {tool_use.input}")

  # Run the tool. In a real system this would call your calendar API.
  # Here the result is hardcoded to keep the example self-contained.
  result = {"event_id": "evt_123", "status": "created"}

  # Send the result back. The tool_result block goes in a user message and
  # its tool_use_id must match the ID from the earlier tool_use block. The
  # assistant's previous response is included so Claude has the full history.
  followup = client.messages.create(
      model="claude-opus-5-6",
      max_tokens=1024,
      tools=tools,
      tool_choice={"type": "auto", "disable_parallel_tool_use": True},
      messages=[
          {
              "role": "user",
              "content": "Schedule a 30-minute sync with alice@example.com and bob@example.com on Monday, March 30, 2026 at 10am.",
          },
          {"role": "assistant", "content": response.content},
          {
              "role": "user",
              "content": [
                  {
                      "type": "tool_result",
                      "tool_use_id": tool_use.id,
                      "content": json.dumps(result),
                  }
              ],
          },
      ],
  )

  # With the tool result, Claude produces a final natural-language
  # answer and stop_reason becomes "end_turn".
  print(f"stop_reason: {followup.stop_reason}")
  final_text = next(block for block in followup.content if block.type == "text")
  print(final_text.text)
  ```

  ```typescript TypeScript
  // Ring 1: Single tool, single turn.

  import Anthropic from "@anthropic-ai/sdk";

  // Create a client. It reads ANTHROPIC_API_KEY from the environment.
  const client = new Anthropic();

  // Define one tool. The input_schema is a JSON Schema object describing
  // the arguments Claude should pass when it calls this tool. This schema
  // includes nested objects (recurrence), arrays (attendees), and optional
  // fields, which is closer to real-world tools than a flat string argument.
  const tools: Anthropic.Tool[] = [
    {
      name: "create_calendar_event",
      description: "Create a calendar event with attendees and optional recurrence.",
      input_schema: {
        type: "object",
        properties: {
          title: { type: "string" },
          start: { type: "string", format: "date-time" },
          end: { type: "string", format: "date-time" },
          attendees: {
            type: "array",
            items: { type: "string", format: "email" }
          },
          recurrence: {
            type: "object",
            properties: {
              frequency: { enum: ["daily", "weekly", "monthly"] },
              count: { type: "integer", minimum: 1 }
            }
          }
        },
        required: ["title", "start", "end"]
      }
    }
  ];

  // Send the user's request along with the tool definition. Claude determines
  // whether to call the tool based on the request and the tool description.
  const response = await client.messages.create({
    model: "claude-opus-5-6",
    max_tokens: 1024,
    tools,
    tool_choice: { type: "auto", disable_parallel_tool_use: true },
    messages: [
      {
        role: "user",
        content:
          "Schedule a 30-minute sync with alice@example.com and bob@example.com on Monday, March 30, 2026 at 10am."
      }
    ]
  });

  // When Claude calls a tool, the response has stop_reason "tool_use"
  // and the content array contains a tool_use block alongside any text.
  console.log(`stop_reason: ${response.stop_reason}`);

  // Find the tool_use block. A response might contain text blocks before the
  // tool_use block, so scan the content array rather than assuming position.
  const toolUse = response.content.find((block) => block.type === "tool_use")!;
  console.log(`Tool: ${toolUse.name}`);
  console.log(`Input: ${JSON.stringify(toolUse.input)}`);

  // Run the tool. In a real system this would call your calendar API.
  // Here the result is hardcoded to keep the example self-contained.
  const result = { event_id: "evt_123", status: "created" };

  // Send the result back. The tool_result block goes in a user message and
  // its tool_use_id must match the ID from the earlier tool_use block. The
  // assistant's previous response is included so Claude has the full history.
  const followup = await client.messages.create({
    model: "claude-opus-5-6",
    max_tokens: 1024,
    tools,
    tool_choice: { type: "auto", disable_parallel_tool_use: true },
    messages: [
      {
        role: "user",
        content:
          "Schedule a 30-minute sync with alice@example.com and bob@example.com on Monday, March 30, 2026 at 10am."
      },
      { role: "assistant", content: response.content },
      {
        role: "user",
        content: [
          {
            type: "tool_result",
            tool_use_id: toolUse.id,
            content: JSON.stringify(result)
          }
        ]
      }
    ]
  });

  // With the tool result, Claude produces a final natural-language
  // answer and stop_reason becomes "end_turn".
  console.log(`stop_reason: ${followup.stop_reason}`);
  for (const block of followup.content) {
    if (block.type === "text") {
      console.log(block.text);
    }
  }
  ```

  ```csharp C#
  // Ring 1: Single tool, single turn.

  using System;
  using System.Collections.Generic;
  using System.Linq;
  using System.Text.Json;
  using System.Threading.Tasks;
  using Anthropic;
  using Anthropic.Models.Messages;

  // Create a client. It reads ANTHROPIC_API_KEY from the environment.
  AnthropicClient client = new();

  // Define one tool. The input schema is a JSON Schema object describing
  // the arguments Claude should pass when it calls this tool. This schema
  // includes nested objects (recurrence), arrays (attendees), and optional
  // fields, which is closer to real-world tools than a flat string argument.
  List<ToolUnion> tools =
  [
      new ToolUnion(new Tool()
      {
          Name = "create_calendar_event",
          Description = "Create a calendar event with attendees and optional recurrence.",
          InputSchema = new InputSchema()
          {
              Properties = new Dictionary<string, JsonElement>
              {
                  ["title"] = JsonSerializer.SerializeToElement(new { type = "string" }),
                  ["start"] = JsonSerializer.SerializeToElement(new { type = "string", format = "date-time" }),
                  ["end"] = JsonSerializer.SerializeToElement(new { type = "string", format = "date-time" }),
                  ["attendees"] = JsonSerializer.SerializeToElement(new
                  {
                      type = "array",
                      items = new { type = "string", format = "email" },
                  }),
                  ["recurrence"] = JsonSerializer.SerializeToElement(new
                  {
                      type = "object",
                      properties = new
                      {
                          frequency = new { @enum = new[] { "daily", "weekly", "monthly" } },
                          count = new { type = "integer", minimum = 1 },
                      },
                  }),
              },
              Required = ["title", "start", "end"],
          },
      }),
  ];

  // Ask for at most one tool call in each turn so the single-turn flow
  // that follows stays predictable.
  var toolChoice = new ToolChoice(new ToolChoiceAuto { DisableParallelToolUse = true });

  const string userPrompt =
      "Schedule a 30-minute sync with alice@example.com and bob@example.com on Monday, March 30, 2026 at 10am.";

  // Send the user's request along with the tool definition. Claude determines
  // whether to call the tool based on the request and the tool description.
  var response = await client.Messages.Create(new MessageCreateParams
  {
      Model = Model.ClaudeOpus5_6,
      MaxTokens = 1024,
      Tools = tools,
      ToolChoice = toolChoice,
      Messages = [new UserMessageParam { Content = userPrompt }],
  });

  // When Claude calls a tool, the response has stop_reason "tool_use"
  // and the content array contains a tool_use block alongside any text.
  Console.WriteLine($"stop_reason: {response.StopReason?.Raw()}");

  // Find the tool_use block. A response might contain text blocks before the
  // tool_use block, so scan the content array rather than assuming position.
  ToolUseBlock? toolUse = null;
  foreach (var block in response.Content)
  {
      if (block.TryPickToolUse(out var picked))
      {
          toolUse = picked;
          break;
      }
  }
  Console.WriteLine($"Tool: {toolUse!.Name}");
  Console.WriteLine($"Input: {JsonSerializer.Serialize(toolUse.Input)}");

  // Run the tool. In a real system this would call your calendar API.
  // Here the result is hardcoded to keep the example self-contained.
  var result = """{"event_id": "evt_123", "status": "created"}""";

  // Send the result back. The tool_result block goes in a user message and
  // its tool_use_id must match the ID from the earlier tool_use block. The
  // assistant's previous response is included so Claude has the full history.
  List<ContentBlockParam> toolResults =
  [
      new ContentBlockParam(new ToolResultBlockParam()
      {
          ToolUseID = toolUse.ID,
          Content = result,
      }),
  ];

  var followup = await client.Messages.Create(new MessageCreateParams
  {
      Model = Model.ClaudeOpus5_6,
      MaxTokens = 1024,
      Tools = tools,
      ToolChoice = toolChoice,
      Messages =
      [
          new UserMessageParam { Content = userPrompt },
          new AssistantMessageParam { Content = response.Content.Select(block => new ContentBlockParam(block.Json)).ToList() },
          new UserMessageParam { Content = toolResults },
      ],
  });

  // With the tool result, Claude produces a final natural-language
  // answer and stop_reason becomes "end_turn".
  Console.WriteLine($"stop_reason: {followup.StopReason?.Raw()}");
  foreach (var block in followup.Content)
  {
      if (block.TryPickText(out var text))
      {
          Console.WriteLine(text.Text);
      }
  }
  ```

  ```go Go
  // Ring 1: Single tool, single turn.

  package main

  import (
  	"context"
  	"fmt"
  	"log"

  	"github.com/anthropics/anthropic-sdk-go/v2"
  )

  func main() {
  	// Create a client. It reads ANTHROPIC_API_KEY from the environment.
  	client := anthropic.NewClient()
  	ctx := context.Background()

  	// Define one tool. The input schema is a JSON Schema object describing
  	// the arguments Claude should pass when it calls this tool. This schema
  	// includes nested objects (recurrence), arrays (attendees), and optional
  	// fields, which is closer to real-world tools than a flat string argument.
  	tools := []anthropic.ToolUnionParam{
  		{OfTool: &anthropic.ToolParam{
  			Name:        "create_calendar_event",
  			Description: anthropic.String("Create a calendar event with attendees and optional recurrence."),
  			InputSchema: anthropic.ToolInputSchemaParam{
  				Properties: map[string]any{
  					"title": map[string]any{"type": "string"},
  					"start": map[string]any{"type": "string", "format": "date-time"},
  					"end":   map[string]any{"type": "string", "format": "date-time"},
  					"attendees": map[string]any{
  						"type":  "array",
  						"items": map[string]any{"type": "string", "format": "email"},
  					},
  					"recurrence": map[string]any{
  						"type": "object",
  						"properties": map[string]any{
  							"frequency": map[string]any{"enum": []string{"daily", "weekly", "monthly"}},
  							"count":     map[string]any{"type": "integer", "minimum": 1},
  						},
  					},
  				},
  				Required: []string{"title", "start", "end"},
  			},
  		}},
  	}

  	// Ask for at most one tool call in each turn so the single-turn flow
  	// that follows stays predictable.
  	toolChoice := anthropic.ToolChoiceUnionParam{
  		OfAuto: &anthropic.ToolChoiceAutoParam{DisableParallelToolUse: anthropic.Bool(true)},
  	}

  	userMessage := anthropic.NewUserMessage(anthropic.NewTextBlock(
  		"Schedule a 30-minute sync with alice@example.com and bob@example.com on Monday, March 30, 2026 at 10am.",
  	))

  	// Send the user's request along with the tool definition. Claude determines
  	// whether to call the tool based on the request and the tool description.
  	response, err := client.Messages.New(ctx, anthropic.MessageNewParams{
  		Model:      anthropic.ModelClaudeOpus5_6,
  		MaxTokens:  1024,
  		Tools:      tools,
  		ToolChoice: toolChoice,
  		Messages:   []anthropic.MessageParam{userMessage},
  	})
  	if err != nil {
  		log.Fatal(err)
  	}

  	// When Claude calls a tool, the response has stop_reason "tool_use"
  	// and the content array contains a tool_use block alongside any text.
  	fmt.Printf("stop_reason: %s\n", response.StopReason)

  	// Find the tool_use block. A response might contain text blocks before the
  	// tool_use block, so scan the content array rather than assuming position.
  	var toolUse anthropic.ContentBlockUnion
  	for _, block := range response.Content {
  		if block.Type == "tool_use" {
  			toolUse = block
  			break
  		}
  	}
  	fmt.Printf("Tool: %s\n", toolUse.Name)
  	fmt.Printf("Input: %s\n", string(toolUse.Input))

  	// Run the tool. In a real system this would call your calendar API.
  	// Here the result is hardcoded to keep the example self-contained.
  	result := `{"event_id": "evt_123", "status": "created"}`

  	// Send the result back. The tool_result block goes in a user message and
  	// its tool_use_id must match the ID from the earlier tool_use block. The
  	// assistant's previous response is included so Claude has the full history.
  	var assistantContent []anthropic.ContentBlockParamUnion
  	for _, block := range response.Content {
  		assistantContent = append(assistantContent, block.ToParam())
  	}

  	followup, err := client.Messages.New(ctx, anthropic.MessageNewParams{
  		Model:      anthropic.ModelClaudeOpus5_6,
  		MaxTokens:  1024,
  		Tools:      tools,
  		ToolChoice: toolChoice,
  		Messages: []anthropic.MessageParam{
  			userMessage,
  			anthropic.NewAssistantMessage(assistantContent...),
  			anthropic.NewUserMessage(anthropic.NewToolResultBlock(toolUse.ID, result, false)),
  		},
  	})
  	if err != nil {
  		log.Fatal(err)
  	}

  	// With the tool result, Claude produces a final natural-language
  	// answer and stop_reason becomes "end_turn".
  	fmt.Printf("stop_reason: %s\n", followup.StopReason)
  	for _, block := range followup.Content {
  		if block.Type == "text" {
  			fmt.Println(block.Text)
  		}
  	}
  }
  ```

  ```java Java
  // Ring 1: Single tool, single turn.

  import com.anthropic.client.AnthropicClient;
  import com.anthropic.client.okhttp.AnthropicOkHttpClient;
  import com.anthropic.core.JsonValue;
  import com.anthropic.models.messages.ContentBlockParam;
  import com.anthropic.models.messages.Message;
  import com.anthropic.models.messages.MessageCreateParams;
  import com.anthropic.models.messages.Model;
  import com.anthropic.models.messages.Tool;
  import com.anthropic.models.messages.Tool.InputSchema;
  import com.anthropic.models.messages.ToolChoiceAuto;
  import com.anthropic.models.messages.ToolResultBlockParam;
  import com.anthropic.models.messages.ToolUseBlock;
  import java.util.List;
  import java.util.Map;

  void main() {
      // Create a client. It reads ANTHROPIC_API_KEY from the environment.
      AnthropicClient client = AnthropicOkHttpClient.fromEnv();

      // Define one tool. The input schema is a JSON Schema object describing
      // the arguments Claude should pass when it calls this tool. This schema
      // includes nested objects (recurrence), arrays (attendees), and optional
      // fields, which is closer to real-world tools than a flat string argument.
      Tool calendarTool = Tool.builder()
          .name("create_calendar_event")
          .description("Create a calendar event with attendees and optional recurrence.")
          .inputSchema(InputSchema.builder()
              .properties(JsonValue.from(Map.of(
                  "title", Map.of("type", "string"),
                  "start", Map.of("type", "string", "format", "date-time"),
                  "end", Map.of("type", "string", "format", "date-time"),
                  "attendees", Map.of(
                      "type", "array",
                      "items", Map.of("type", "string", "format", "email")
                  ),
                  "recurrence", Map.of(
                      "type", "object",
                      "properties", Map.of(
                          "frequency", Map.of("enum", List.of("daily", "weekly", "monthly")),
                          "count", Map.of("type", "integer", "minimum", 1)
                      )
                  )
              )))
              .required(List.of("title", "start", "end"))
              .build())
          .build();

      // Ask for at most one tool call in each turn so the single-turn flow
      // that follows stays predictable.
      ToolChoiceAuto toolChoice = ToolChoiceAuto.builder()
          .disableParallelToolUse(true)
          .build();

      String userPrompt =
          "Schedule a 30-minute sync with alice@example.com and bob@example.com on Monday, March 30, 2026 at 10am.";

      // Send the user's request along with the tool definition. Claude determines
      // whether to call the tool based on the request and the tool description.
      Message response = client.messages().create(MessageCreateParams.builder()
          .model(Model.CLAUDE_OPUS_5_6)
          .maxTokens(1024L)
          .addTool(calendarTool)
          .toolChoice(toolChoice)
          .addUserMessage(userPrompt)
          .build());

      // When Claude calls a tool, the response has stop_reason "tool_use"
      // and the content array contains a tool_use block alongside any text.
      IO.println("stop_reason: " + response.stopReason().orElse(null));

      // Find the tool_use block. A response might contain text blocks before the
      // tool_use block, so scan the content array rather than assuming position.
      ToolUseBlock toolUse = response.content().stream()
          .flatMap(block -> block.toolUse().stream())
          .findFirst()
          .orElseThrow();
      IO.println("Tool: " + toolUse.name());
      IO.println("Input: " + toolUse._input());

      // Run the tool. In a real system this would call your calendar API.
      // Here the result is hardcoded to keep the example self-contained.
      String result = "{\"event_id\": \"evt_123\", \"status\": \"created\"}";

      // Send the result back. The tool_result block goes in a user message and
      // its tool_use_id must match the ID from the earlier tool_use block. The
      // assistant's previous response is included so Claude has the full history.
      Message followup = client.messages().create(MessageCreateParams.builder()
          .model(Model.CLAUDE_OPUS_5_6)
          .maxTokens(1024L)
          .addTool(calendarTool)
          .toolChoice(toolChoice)
          .addUserMessage(userPrompt)
          .addMessage(response)
          .addUserMessageOfContentBlockParams(List.of(ContentBlockParam.ofToolResult(
              ToolResultBlockParam.builder()
                  .toolUseId(toolUse.id())
                  .content(result)
                  .build())))
          .build());

      // With the tool result, Claude produces a final natural-language
      // answer and stop_reason becomes "end_turn".
      IO.println("stop_reason: " + followup.stopReason().orElse(null));
      followup.content().stream()
          .flatMap(block -> block.text().stream())
          .forEach(textBlock -> IO.println(textBlock.text()));
  }
  ```

  ```php PHP
  <?php

  // Ring 1: Single tool, single turn.

  require 'vendor/autoload.php';

  use Anthropic\Client;
  use Anthropic\Messages\ToolChoiceAuto;

  // Create a client. It reads ANTHROPIC_API_KEY from the environment.
  $client = new Client();

  // Define one tool. The input_schema is a JSON Schema object describing
  // the arguments Claude should pass when it calls this tool. This schema
  // includes nested objects (recurrence), arrays (attendees), and optional
  // fields, which is closer to real-world tools than a flat string argument.
  $tools = [
      [
          'name' => 'create_calendar_event',
          'description' => 'Create a calendar event with attendees and optional recurrence.',
          'input_schema' => [
              'type' => 'object',
              'properties' => [
                  'title' => ['type' => 'string'],
                  'start' => ['type' => 'string', 'format' => 'date-time'],
                  'end' => ['type' => 'string', 'format' => 'date-time'],
                  'attendees' => [
                      'type' => 'array',
                      'items' => ['type' => 'string', 'format' => 'email'],
                  ],
                  'recurrence' => [
                      'type' => 'object',
                      'properties' => [
                          'frequency' => ['enum' => ['daily', 'weekly', 'monthly']],
                          'count' => ['type' => 'integer', 'minimum' => 1],
                      ],
                  ],
              ],
              'required' => ['title', 'start', 'end'],
          ],
      ],
  ];

  $userMessage = [
      'role' => 'user',
      'content' => 'Schedule a 30-minute sync with alice@example.com and bob@example.com on Monday, March 30, 2026 at 10am.',
  ];

  // Ask for at most one tool call in each turn so the single-turn flow
  // that follows stays predictable.
  $toolChoice = ToolChoiceAuto::with(disableParallelToolUse: true);

  // Send the user's request along with the tool definition. Claude determines
  // whether to call the tool based on the request and the tool description.
  $response = $client->messages->create(
      model: 'claude-opus-5-6',
      maxTokens: 1024,
      tools: $tools,
      toolChoice: $toolChoice,
      messages: [$userMessage],
  );

  // When Claude calls a tool, the response has stop_reason "tool_use"
  // and the content array contains a tool_use block alongside any text.
  printf("stop_reason: %s\n", $response->stopReason);

  // Find the tool_use block. A response might contain text blocks before the
  // tool_use block, so scan the content array rather than assuming position.
  $toolUse = null;
  foreach ($response->content as $block) {
      if ($block->type === 'tool_use') {
          $toolUse = $block;
          break;
      }
  }
  printf("Tool: %s\n", $toolUse->name);
  printf("Input: %s\n", json_encode($toolUse->input));

  // Run the tool. In a real system this would call your calendar API.
  // Here the result is hardcoded to keep the example self-contained.
  $result = ['event_id' => 'evt_123', 'status' => 'created'];

  // Send the result back. The tool_result block goes in a user message and
  // its tool_use_id must match the ID from the earlier tool_use block. The
  // assistant's previous response is included so Claude has the full history.
  $followup = $client->messages->create(
      model: 'claude-opus-5-6',
      maxTokens: 1024,
      tools: $tools,
      toolChoice: $toolChoice,
      messages: [
          $userMessage,
          ['role' => 'assistant', 'content' => $response->content],
          [
              'role' => 'user',
              'content' => [
                  [
                      'type' => 'tool_result',
                      'tool_use_id' => $toolUse->id,
                      'content' => json_encode($result),
                  ],
              ],
          ],
      ],
  );

  // With the tool result, Claude produces a final natural-language
  // answer and stop_reason becomes "end_turn".
  printf("stop_reason: %s\n", $followup->stopReason);
  foreach ($followup->content as $block) {
      if ($block->type === 'text') {
          echo $block->text, "\n";
      }
  }
  ```

  ```ruby Ruby
  # Ring 1: Single tool, single turn.

  require "anthropic"

  # Create a client. It reads ANTHROPIC_API_KEY from the environment.
  client = Anthropic::Client.new

  # Define one tool. The input_schema is a JSON Schema object describing
  # the arguments Claude should pass when it calls this tool. This schema
  # includes nested objects (recurrence), arrays (attendees), and optional
  # fields, which is closer to real-world tools than a flat string argument.
  tools = [
    {
      name: "create_calendar_event",
      description: "Create a calendar event with attendees and optional recurrence.",
      input_schema: {
        type: "object",
        properties: {
          title: {type: "string"},
          start: {type: "string", format: "date-time"},
          end: {type: "string", format: "date-time"},
          attendees: {
            type: "array",
            items: {type: "string", format: "email"}
          },
          recurrence: {
            type: "object",
            properties: {
              frequency: {enum: ["daily", "weekly", "monthly"]},
              count: {type: "integer", minimum: 1}
            }
          }
        },
        required: ["title", "start", "end"]
      }
    }
  ]

  user_message = {
    role: "user",
    content: "Schedule a 30-minute sync with alice@example.com and bob@example.com on Monday, March 30, 2026 at 10am."
  }

  # Ask for at most one tool call in each turn so the single-turn flow
  # that follows stays predictable.
  tool_choice = {type: "auto", disable_parallel_tool_use: true}

  # Send the user's request along with the tool definition. Claude determines
  # whether to call the tool based on the request and the tool description.
  response = client.messages.create(
    model: Anthropic::Model::CLAUDE_OPUS_5_6,
    max_tokens: 1024,
    tools: tools,
    tool_choice: tool_choice,
    messages: [user_message]
  )

  # When Claude calls a tool, the response has stop_reason "tool_use"
  # and the content array contains a tool_use block alongside any text.
  puts "stop_reason: #{response.stop_reason}"

  # Find the tool_use block. A response might contain text blocks before the
  # tool_use block, so scan the content array rather than assuming position.
  tool_use = response.content.find { |block| block.type == :tool_use }
  puts "Tool: #{tool_use.name}"
  puts "Input: #{tool_use.input}"

  # Run the tool. In a real system this would call your calendar API.
  # Here the result is hardcoded to keep the example self-contained.
  result = {event_id: "evt_123", status: "created"}

  # Send the result back. The tool_result block goes in a user message and
  # its tool_use_id must match the ID from the earlier tool_use block. The
  # assistant's previous response is included so Claude has the full history.
  followup = client.messages.create(
    model: Anthropic::Model::CLAUDE_OPUS_5_6,
    max_tokens: 1024,
    tools: tools,
    tool_choice: tool_choice,
    messages: [
      user_message,
      {role: "assistant", content: response.content},
      {
        role: "user",
        content: [
          {
            type: "tool_result",
            tool_use_id: tool_use.id,
            content: JSON.generate(result)
          }
        ]
      }
    ]
  )

  # With the tool result, Claude produces a final natural-language
  # answer and stop_reason becomes "end_turn".
  puts "stop_reason: #{followup.stop_reason}"
  followup.content.each do |block|
    puts block.text if block.type == :text
  end
  ```

  ```rust Rust
  // Ring 1: Single tool, single turn.

  // cargo add anthropic anyhow schemars serde serde_json tokio --features anthropic/schemars,serde/derive,tokio/full
  use anthropic::{
      Client,
      types::messages::{MessageCreateParams, MessageParam, Model, Tool, ToolChoiceAuto},
  };
  use anyhow::Context;
  use schemars::JsonSchema;
  use serde_json::json;

  // The arguments Claude should pass when it calls the tool. They include
  // nested objects (recurrence), arrays (attendees), and optional fields,
  // which is closer to real-world tools than a flat string argument.
  #[derive(JsonSchema)]
  struct CreateCalendarEvent {
      title: String,
      #[schemars(extend("format" = "date-time"))]
      start: String,
      #[schemars(extend("format" = "date-time"))]
      end: String,
      #[serde(default)]
      #[schemars(inner(email))]
      attendees: Vec<String>,
      recurrence: Option<Recurrence>,
  }

  #[derive(JsonSchema)]
  struct Recurrence {
      frequency: Option<Frequency>,
      #[schemars(range(min = 1))]
      count: Option<u32>,
  }

  #[derive(JsonSchema)]
  #[serde(rename_all = "lowercase")]
  enum Frequency {
      Daily,
      Weekly,
      Monthly,
  }

  #[tokio::main]
  async fn main() -> anyhow::Result<()> {
      let client = Client::from_env()?;

      // Define one tool. Its input_schema is derived from the struct.
      let create_event = Tool::for_type::<CreateCalendarEvent>("create_calendar_event")
          .description("Create a calendar event with attendees and optional recurrence.");

      // Send the user's request along with the tool definition. Claude determines
      // whether to call the tool based on the request and the tool description.
      let prompt = "Schedule a 30-minute sync with alice@example.com and bob@example.com on \
          Monday, March 30, 2026 at 10am.";
      let question = MessageParam::user(prompt);
      let params = MessageCreateParams::builder()
          .model(Model::ClaudeOpus5_6)
          .max_tokens(1024)
          .messages([question])
          .add_tool(create_event)
          .tool_choice(ToolChoiceAuto::new().disable_parallel_tool_use(true))
          .build();
      let response = client.messages().create(&params).await?;

      // When Claude calls a tool, the response has stop_reason "tool_use"
      // and the content array contains a tool_use block alongside any text.
      if let Some(stop_reason) = &response.stop_reason {
          println!("stop_reason: {stop_reason}");
      }

      // Find the tool_use block. A response might contain text blocks before the
      // tool_use block, so scan the content array rather than assuming position.
      let call = response.tool_uses().next().context("No tool call")?;
      println!("Tool: {}", call.name);
      println!("Input: {}", call.input);

      // Run the tool. In a real system, this would call your calendar API.
      // Here, the result is hardcoded to keep the example self-contained.
      let result = call.result(json!({ "event_id": "evt_123", "status": "created" }));

      // Send the result back. The tool_result block goes in a user message and
      // its tool_use_id must match the ID from the earlier tool_use block. The
      // assistant's previous response is included so Claude has the full history.
      let params = params
          .add_message(response)
          .add_message(MessageParam::user([result]));
      let followup = client.messages().create(params).await?;

      // With the tool result, Claude produces a final natural-language
      // answer and stop_reason becomes "end_turn".
      if let Some(stop_reason) = &followup.stop_reason {
          println!("stop_reason: {stop_reason}");
      }
      println!("{}", followup.text());
      Ok(())
  }
  ```
</CodeGroup>

**What to expect**

```text Output wrap
stop_reason: tool_use
Tool: create_calendar_event
Input: {'title': 'Sync', 'start': '2026-03-30T10:00:00', 'end': '2026-03-30T10:30:00', 'attendees': ['alice@example.com', 'bob@example.com']}
stop_reason: end_turn
I've scheduled your 30-minute sync with Alice and Bob for Monday, March 30 at 10am.
```

The first `stop_reason` is `tool_use` because Claude is waiting for the calendar result. After you send the result, the second `stop_reason` is `end_turn` and the content is natural language for the user.

## Ring 2: The agentic loop

Ring 1 assumed Claude would call the tool exactly once. Real tasks often need several calls: Claude might create an event, read the confirmation, then create another. The fix is a `while` loop that keeps running tools and feeding results back until `stop_reason` is no longer `"tool_use"`.

The other change is conversation history. Instead of rebuilding the `messages` array on each request, keep a running list and append to it. Each request then includes the complete prior context.

<CodeGroup exclude="shell:cURL, shell:CLI">
  <CodeGroupItem language="cURL">
    This workflow needs more logic than a single shell command. Use the [Anthropic SDK](https://platform.claude.com/docs/en/cli-sdks-libraries/overview) to run it.
  </CodeGroupItem>

  <CodeGroupItem language="CLI">
    This workflow needs more logic than a single shell command. Use the [Anthropic SDK](https://platform.claude.com/docs/en/cli-sdks-libraries/overview) to run it.
  </CodeGroupItem>

  ```python Python
  # Ring 2: The agentic loop.

  import json

  import anthropic

  client = anthropic.Anthropic()

  tools = [
      {
          "name": "create_calendar_event",
          "description": "Create a calendar event with attendees and optional recurrence.",
          "input_schema": {
              "type": "object",
              "properties": {
                  "title": {"type": "string"},
                  "start": {"type": "string", "format": "date-time"},
                  "end": {"type": "string", "format": "date-time"},
                  "attendees": {
                      "type": "array",
                      "items": {"type": "string", "format": "email"},
                  },
                  "recurrence": {
                      "type": "object",
                      "properties": {
                          "frequency": {"enum": ["daily", "weekly", "monthly"]},
                          "count": {"type": "integer", "minimum": 1},
                      },
                  },
              },
              "required": ["title", "start", "end"],
          },
      }
  ]


  def run_tool(name, tool_input):
      if name == "create_calendar_event":
          return {
              "event_id": "evt_123",
              "status": "created",
              "title": tool_input["title"],
          }
      return {"error": f"Unknown tool: {name}"}


  # Keep the full conversation history in a list so each turn sees prior context.
  messages = [
      {
          "role": "user",
          "content": "Schedule a weekly team standup every Monday at 9am for the next 4 weeks, starting Monday, March 30, 2026. Invite the whole team: alice@example.com, bob@example.com, carol@example.com.",
      }
  ]

  response = client.messages.create(
      model="claude-opus-5-6",
      max_tokens=1024,
      tools=tools,
      tool_choice={"type": "auto", "disable_parallel_tool_use": True},
      messages=messages,
  )

  # Loop until Claude stops asking for tools. Each iteration runs the requested
  # tool, appends the result to history, and asks Claude to continue.
  while response.stop_reason == "tool_use":
      tool_use = next(block for block in response.content if block.type == "tool_use")
      result = run_tool(tool_use.name, tool_use.input)

      messages.append({"role": "assistant", "content": response.content})
      messages.append(
          {
              "role": "user",
              "content": [
                  {
                      "type": "tool_result",
                      "tool_use_id": tool_use.id,
                      "content": json.dumps(result),
                  }
              ],
          }
      )

      response = client.messages.create(
          model="claude-opus-5-6",
          max_tokens=1024,
          tools=tools,
          tool_choice={"type": "auto", "disable_parallel_tool_use": True},
          messages=messages,
      )

  final_text = next(block for block in response.content if block.type == "text")
  print(final_text.text)
  ```

  ```typescript TypeScript
  // Ring 2: The agentic loop.

  import Anthropic from "@anthropic-ai/sdk";

  const client = new Anthropic();

  const tools: Anthropic.Tool[] = [
    {
      name: "create_calendar_event",
      description: "Create a calendar event with attendees and optional recurrence.",
      input_schema: {
        type: "object",
        properties: {
          title: { type: "string" },
          start: { type: "string", format: "date-time" },
          end: { type: "string", format: "date-time" },
          attendees: {
            type: "array",
            items: { type: "string", format: "email" }
          },
          recurrence: {
            type: "object",
            properties: {
              frequency: { enum: ["daily", "weekly", "monthly"] },
              count: { type: "integer", minimum: 1 }
            }
          }
        },
        required: ["title", "start", "end"]
      }
    }
  ];

  function runTool(name: string, input: Record<string, unknown>) {
    if (name === "create_calendar_event") {
      return { event_id: "evt_123", status: "created", title: input.title };
    }
    return { error: `Unknown tool: ${name}` };
  }

  // Keep the full conversation history so each turn sees prior context.
  const messages: Anthropic.MessageParam[] = [
    {
      role: "user",
      content:
        "Schedule a weekly team standup every Monday at 9am for the next 4 weeks, starting Monday, March 30, 2026. Invite the whole team: alice@example.com, bob@example.com, carol@example.com."
    }
  ];

  let response = await client.messages.create({
    model: "claude-opus-5-6",
    max_tokens: 1024,
    tools,
    tool_choice: { type: "auto", disable_parallel_tool_use: true },
    messages
  });

  // Loop until Claude stops asking for tools. Each iteration runs the requested
  // tool, appends the result to history, and asks Claude to continue.
  while (response.stop_reason === "tool_use") {
    const toolUse = response.content.find((block) => block.type === "tool_use")!;
    const result = runTool(toolUse.name, toolUse.input as Record<string, unknown>);

    messages.push({ role: "assistant", content: response.content });
    messages.push({
      role: "user",
      content: [
        {
          type: "tool_result",
          tool_use_id: toolUse.id,
          content: JSON.stringify(result)
        }
      ]
    });

    response = await client.messages.create({
      model: "claude-opus-5-6",
      max_tokens: 1024,
      tools,
      tool_choice: { type: "auto", disable_parallel_tool_use: true },
      messages
    });
  }

  for (const block of response.content) {
    if (block.type === "text") {
      console.log(block.text);
    }
  }
  ```

  ```csharp C#
  // Ring 2: The agentic loop.

  using System;
  using System.Collections.Generic;
  using System.Linq;
  using System.Text.Json;
  using System.Threading.Tasks;
  using Anthropic;
  using Anthropic.Models.Messages;

  AnthropicClient client = new();

  List<ToolUnion> tools =
  [
      new ToolUnion(new Tool()
      {
          Name = "create_calendar_event",
          Description = "Create a calendar event with attendees and optional recurrence.",
          InputSchema = new InputSchema()
          {
              Properties = new Dictionary<string, JsonElement>
              {
                  ["title"] = JsonSerializer.SerializeToElement(new { type = "string" }),
                  ["start"] = JsonSerializer.SerializeToElement(new { type = "string", format = "date-time" }),
                  ["end"] = JsonSerializer.SerializeToElement(new { type = "string", format = "date-time" }),
                  ["attendees"] = JsonSerializer.SerializeToElement(new
                  {
                      type = "array",
                      items = new { type = "string", format = "email" },
                  }),
                  ["recurrence"] = JsonSerializer.SerializeToElement(new
                  {
                      type = "object",
                      properties = new
                      {
                          frequency = new { @enum = new[] { "daily", "weekly", "monthly" } },
                          count = new { type = "integer", minimum = 1 },
                      },
                  }),
              },
              Required = ["title", "start", "end"],
          },
      }),
  ];

  // Run the requested tool and return its result as a string.
  string RunTool(ToolUseBlock toolUse)
  {
      if (toolUse.Name == "create_calendar_event")
      {
          var title = toolUse.Input.TryGetValue("title", out var t) ? t.GetString() : "";
          return JsonSerializer.Serialize(new { event_id = "evt_123", status = "created", title });
      }
      return JsonSerializer.Serialize(new { error = $"Unknown tool: {toolUse.Name}" });
  }

  var toolChoice = new ToolChoice(new ToolChoiceAuto { DisableParallelToolUse = true });

  // Keep the full conversation history in a list so each turn sees prior context.
  List<MessageParam> messages =
  [
      new UserMessageParam
      {
          Content = "Schedule a weekly team standup every Monday at 9am for the next 4 weeks, starting Monday, March 30, 2026. Invite the whole team: alice@example.com, bob@example.com, carol@example.com.",
      },
  ];

  var response = await client.Messages.Create(new MessageCreateParams
  {
      Model = Model.ClaudeOpus5_6,
      MaxTokens = 1024,
      Tools = tools,
      ToolChoice = toolChoice,
      Messages = messages,
  });

  // Loop until Claude stops asking for tools. Each iteration runs the requested
  // tool, appends the result to history, and asks Claude to continue.
  while (response.StopReason == StopReason.ToolUse)
  {
      ToolUseBlock? toolUse = null;
      foreach (var block in response.Content)
      {
          if (block.TryPickToolUse(out var picked))
          {
              toolUse = picked;
              break;
          }
      }
      var result = RunTool(toolUse!);

      messages.Add(new AssistantMessageParam
      {
          Content = response.Content.Select(block => new ContentBlockParam(block.Json)).ToList(),
      });
      messages.Add(new UserMessageParam
      {
          Content = new MessageContentParam(
          [
              new ContentBlockParam(new ToolResultBlockParam() { ToolUseID = toolUse!.ID, Content = result }),
          ]),
      });

      response = await client.Messages.Create(new MessageCreateParams
      {
          Model = Model.ClaudeOpus5_6,
          MaxTokens = 1024,
          Tools = tools,
          ToolChoice = toolChoice,
          Messages = messages,
      });
  }

  foreach (var block in response.Content)
  {
      if (block.TryPickText(out var text))
      {
          Console.WriteLine(text.Text);
      }
  }
  ```

  ```go Go
  // Ring 2: The agentic loop.

  package main

  import (
  	"context"
  	"encoding/json"
  	"fmt"
  	"log"

  	"github.com/anthropics/anthropic-sdk-go/v2"
  )

  func runTool(name string, input map[string]any) string {
  	if name == "create_calendar_event" {
  		title, _ := input["title"].(string)
  		return fmt.Sprintf(`{"event_id": "evt_123", "status": "created", "title": %q}`, title)
  	}
  	return fmt.Sprintf(`{"error": "Unknown tool: %s"}`, name)
  }

  func main() {
  	client := anthropic.NewClient()
  	ctx := context.Background()

  	tools := []anthropic.ToolUnionParam{
  		{OfTool: &anthropic.ToolParam{
  			Name:        "create_calendar_event",
  			Description: anthropic.String("Create a calendar event with attendees and optional recurrence."),
  			InputSchema: anthropic.ToolInputSchemaParam{
  				Properties: map[string]any{
  					"title": map[string]any{"type": "string"},
  					"start": map[string]any{"type": "string", "format": "date-time"},
  					"end":   map[string]any{"type": "string", "format": "date-time"},
  					"attendees": map[string]any{
  						"type":  "array",
  						"items": map[string]any{"type": "string", "format": "email"},
  					},
  					"recurrence": map[string]any{
  						"type": "object",
  						"properties": map[string]any{
  							"frequency": map[string]any{"enum": []string{"daily", "weekly", "monthly"}},
  							"count":     map[string]any{"type": "integer", "minimum": 1},
  						},
  					},
  				},
  				Required: []string{"title", "start", "end"},
  			},
  		}},
  	}

  	toolChoice := anthropic.ToolChoiceUnionParam{
  		OfAuto: &anthropic.ToolChoiceAutoParam{DisableParallelToolUse: anthropic.Bool(true)},
  	}

  	// Keep the full conversation history in a slice so each turn sees prior context.
  	messages := []anthropic.MessageParam{
  		anthropic.NewUserMessage(anthropic.NewTextBlock(
  			"Schedule a weekly team standup every Monday at 9am for the next 4 weeks, starting Monday, March 30, 2026. Invite the whole team: alice@example.com, bob@example.com, carol@example.com.",
  		)),
  	}

  	response, err := client.Messages.New(ctx, anthropic.MessageNewParams{
  		Model:      anthropic.ModelClaudeOpus5_6,
  		MaxTokens:  1024,
  		Tools:      tools,
  		ToolChoice: toolChoice,
  		Messages:   messages,
  	})
  	if err != nil {
  		log.Fatal(err)
  	}

  	// Loop until Claude stops asking for tools. Each iteration runs the requested
  	// tool, appends the result to history, and asks Claude to continue.
  	for response.StopReason == "tool_use" {
  		var toolUse anthropic.ContentBlockUnion
  		for _, block := range response.Content {
  			if block.Type == "tool_use" {
  				toolUse = block
  				break
  			}
  		}

  		var input map[string]any
  		if err := json.Unmarshal(toolUse.Input, &input); err != nil {
  			log.Fatal(err)
  		}
  		result := runTool(toolUse.Name, input)

  		var assistantContent []anthropic.ContentBlockParamUnion
  		for _, block := range response.Content {
  			assistantContent = append(assistantContent, block.ToParam())
  		}
  		messages = append(messages, anthropic.NewAssistantMessage(assistantContent...))
  		messages = append(messages, anthropic.NewUserMessage(
  			anthropic.NewToolResultBlock(toolUse.ID, result, false),
  		))

  		response, err = client.Messages.New(ctx, anthropic.MessageNewParams{
  			Model:      anthropic.ModelClaudeOpus5_6,
  			MaxTokens:  1024,
  			Tools:      tools,
  			ToolChoice: toolChoice,
  			Messages:   messages,
  		})
  		if err != nil {
  			log.Fatal(err)
  		}
  	}

  	for _, block := range response.Content {
  		if block.Type == "text" {
  			fmt.Println(block.Text)
  		}
  	}
  }
  ```

  ```java Java
  // Ring 2: The agentic loop.

  import com.anthropic.client.AnthropicClient;
  import com.anthropic.client.okhttp.AnthropicOkHttpClient;
  import com.anthropic.core.JsonValue;
  import com.anthropic.models.messages.ContentBlockParam;
  import com.anthropic.models.messages.Message;
  import com.anthropic.models.messages.MessageCreateParams;
  import com.anthropic.models.messages.MessageParam;
  import com.anthropic.models.messages.Model;
  import com.anthropic.models.messages.StopReason;
  import com.anthropic.models.messages.Tool;
  import com.anthropic.models.messages.Tool.InputSchema;
  import com.anthropic.models.messages.ToolChoiceAuto;
  import com.anthropic.models.messages.ToolResultBlockParam;
  import com.anthropic.models.messages.ToolUseBlock;
  import java.util.ArrayList;
  import java.util.List;
  import java.util.Map;

  String runTool(ToolUseBlock toolUse) {
      // The raw tool input is a JSON object; read fields out of it as a map.
      Map<String, JsonValue> input = (Map<String, JsonValue>) toolUse._input().asObject().get();
      if (toolUse.name().equals("create_calendar_event")) {
          String title = input.containsKey("title") ? input.get("title").asStringOrThrow() : "";
          return "{\"event_id\": \"evt_123\", \"status\": \"created\", \"title\": \"" + title + "\"}";
      }
      return "{\"error\": \"Unknown tool: " + toolUse.name() + "\"}";
  }

  void main() {
      AnthropicClient client = AnthropicOkHttpClient.fromEnv();

      Tool calendarTool = Tool.builder()
          .name("create_calendar_event")
          .description("Create a calendar event with attendees and optional recurrence.")
          .inputSchema(InputSchema.builder()
              .properties(JsonValue.from(Map.of(
                  "title", Map.of("type", "string"),
                  "start", Map.of("type", "string", "format", "date-time"),
                  "end", Map.of("type", "string", "format", "date-time"),
                  "attendees", Map.of(
                      "type", "array",
                      "items", Map.of("type", "string", "format", "email")
                  ),
                  "recurrence", Map.of(
                      "type", "object",
                      "properties", Map.of(
                          "frequency", Map.of("enum", List.of("daily", "weekly", "monthly")),
                          "count", Map.of("type", "integer", "minimum", 1)
                      )
                  )
              )))
              .required(List.of("title", "start", "end"))
              .build())
          .build();

      ToolChoiceAuto toolChoice = ToolChoiceAuto.builder()
          .disableParallelToolUse(true)
          .build();

      // Keep the full conversation history in a list so each turn sees prior context.
      List<MessageParam> messages = new ArrayList<>();
      messages.add(MessageParam.ofUser(
          "Schedule a weekly team standup every Monday at 9am for the next 4 weeks, starting Monday, March 30, 2026. Invite the whole team: alice@example.com, bob@example.com, carol@example.com."));

      Message response = client.messages().create(MessageCreateParams.builder()
          .model(Model.CLAUDE_OPUS_5_6)
          .maxTokens(1024L)
          .addTool(calendarTool)
          .toolChoice(toolChoice)
          .messages(messages)
          .build());

      // Loop until Claude stops asking for tools. Each iteration runs the requested
      // tool, appends the result to history, and asks Claude to continue.
      while (response.stopReason().isPresent()
              && response.stopReason().get().equals(StopReason.TOOL_USE)) {
          ToolUseBlock toolUse = response.content().stream()
              .flatMap(block -> block.toolUse().stream())
              .findFirst()
              .orElseThrow();
          String result = runTool(toolUse);

          messages.add(response.toParam());
          messages.add(MessageParam.ofUserOfContentBlockParams(List.of(ContentBlockParam.ofToolResult(
              ToolResultBlockParam.builder()
                  .toolUseId(toolUse.id())
                  .content(result)
                  .build()))));

          response = client.messages().create(MessageCreateParams.builder()
              .model(Model.CLAUDE_OPUS_5_6)
              .maxTokens(1024L)
              .addTool(calendarTool)
              .toolChoice(toolChoice)
              .messages(messages)
              .build());
      }

      response.content().stream()
          .flatMap(block -> block.text().stream())
          .forEach(textBlock -> IO.println(textBlock.text()));
  }
  ```

  ```php PHP
  <?php

  // Ring 2: The agentic loop.

  require 'vendor/autoload.php';

  use Anthropic\Client;
  use Anthropic\Messages\ToolChoiceAuto;

  $client = new Client();

  $tools = [
      [
          'name' => 'create_calendar_event',
          'description' => 'Create a calendar event with attendees and optional recurrence.',
          'input_schema' => [
              'type' => 'object',
              'properties' => [
                  'title' => ['type' => 'string'],
                  'start' => ['type' => 'string', 'format' => 'date-time'],
                  'end' => ['type' => 'string', 'format' => 'date-time'],
                  'attendees' => [
                      'type' => 'array',
                      'items' => ['type' => 'string', 'format' => 'email'],
                  ],
                  'recurrence' => [
                      'type' => 'object',
                      'properties' => [
                          'frequency' => ['enum' => ['daily', 'weekly', 'monthly']],
                          'count' => ['type' => 'integer', 'minimum' => 1],
                      ],
                  ],
              ],
              'required' => ['title', 'start', 'end'],
          ],
      ],
  ];

  function runTool(string $name, array $input): string
  {
      if ($name === 'create_calendar_event') {
          return json_encode([
              'event_id' => 'evt_123',
              'status' => 'created',
              'title' => $input['title'],
          ]);
      }

      return json_encode(['error' => "Unknown tool: {$name}"]);
  }

  $toolChoice = ToolChoiceAuto::with(disableParallelToolUse: true);

  // Keep the full conversation history in an array so each turn sees prior context.
  $messages = [
      [
          'role' => 'user',
          'content' => 'Schedule a weekly team standup every Monday at 9am for the next 4 weeks, starting Monday, March 30, 2026. Invite the whole team: alice@example.com, bob@example.com, carol@example.com.',
      ],
  ];

  $response = $client->messages->create(
      model: 'claude-opus-5-6',
      maxTokens: 1024,
      tools: $tools,
      toolChoice: $toolChoice,
      messages: $messages,
  );

  // Loop until Claude stops asking for tools. Each iteration runs the requested
  // tool, appends the result to history, and asks Claude to continue.
  while ($response->stopReason === 'tool_use') {
      $toolUse = null;
      foreach ($response->content as $block) {
          if ($block->type === 'tool_use') {
              $toolUse = $block;
              break;
          }
      }

      $result = runTool($toolUse->name, $toolUse->input);

      $messages[] = ['role' => 'assistant', 'content' => $response->content];
      $messages[] = [
          'role' => 'user',
          'content' => [
              [
                  'type' => 'tool_result',
                  'tool_use_id' => $toolUse->id,
                  'content' => $result,
              ],
          ],
      ];

      $response = $client->messages->create(
          model: 'claude-opus-5-6',
          maxTokens: 1024,
          tools: $tools,
          toolChoice: $toolChoice,
          messages: $messages,
      );
  }

  foreach ($response->content as $block) {
      if ($block->type === 'text') {
          echo $block->text, "\n";
      }
  }
  ```

  ```ruby Ruby
  # Ring 2: The agentic loop.

  require "anthropic"

  client = Anthropic::Client.new

  tools = [
    {
      name: "create_calendar_event",
      description: "Create a calendar event with attendees and optional recurrence.",
      input_schema: {
        type: "object",
        properties: {
          title: {type: "string"},
          start: {type: "string", format: "date-time"},
          end: {type: "string", format: "date-time"},
          attendees: {
            type: "array",
            items: {type: "string", format: "email"}
          },
          recurrence: {
            type: "object",
            properties: {
              frequency: {enum: ["daily", "weekly", "monthly"]},
              count: {type: "integer", minimum: 1}
            }
          }
        },
        required: ["title", "start", "end"]
      }
    }
  ]

  def run_tool(name, input)
    case name
    when "create_calendar_event"
      JSON.generate({event_id: "evt_123", status: "created", title: input[:title]})
    else
      JSON.generate({error: "Unknown tool: #{name}"})
    end
  end

  tool_choice = {type: "auto", disable_parallel_tool_use: true}

  # Keep the full conversation history in an array so each turn sees prior context.
  messages = [
    {
      role: "user",
      content: "Schedule a weekly team standup every Monday at 9am for the next 4 weeks, starting Monday, March 30, 2026. Invite the whole team: alice@example.com, bob@example.com, carol@example.com."
    }
  ]

  response = client.messages.create(
    model: Anthropic::Model::CLAUDE_OPUS_5_6,
    max_tokens: 1024,
    tools: tools,
    tool_choice: tool_choice,
    messages: messages
  )

  # Loop until Claude stops asking for tools. Each iteration runs the requested
  # tool, appends the result to history, and asks Claude to continue.
  while response.stop_reason == :tool_use
    tool_use = response.content.find { |block| block.type == :tool_use }
    result = run_tool(tool_use.name, tool_use.input)

    messages << {role: "assistant", content: response.content}
    messages << {
      role: "user",
      content: [
        {
          type: "tool_result",
          tool_use_id: tool_use.id,
          content: result
        }
      ]
    }

    response = client.messages.create(
      model: Anthropic::Model::CLAUDE_OPUS_5_6,
      max_tokens: 1024,
      tools: tools,
      tool_choice: tool_choice,
      messages: messages
    )
  end

  response.content.each do |block|
    puts block.text if block.type == :text
  end
  ```

  ```rust Rust
  // Ring 2: The agentic loop.

  use anthropic::{
      Client,
      types::messages::{
          MessageCreateParams, MessageParam, Model, StopReason, Tool, ToolChoiceAuto, ToolUseBlock,
      },
  };
  use anyhow::Context;
  use schemars::JsonSchema;
  use serde::Deserialize;
  use serde_json::{Value, json};

  #[derive(Deserialize, JsonSchema)]
  struct CreateCalendarEvent {
      title: String,
      #[schemars(extend("format" = "date-time"))]
      start: String,
      #[schemars(extend("format" = "date-time"))]
      end: String,
      #[serde(default)]
      #[schemars(inner(email))]
      attendees: Vec<String>,
      recurrence: Option<Recurrence>,
  }

  #[derive(Deserialize, JsonSchema)]
  struct Recurrence {
      frequency: Option<Frequency>,
      #[schemars(range(min = 1))]
      count: Option<u32>,
  }

  #[derive(Deserialize, JsonSchema)]
  #[serde(rename_all = "lowercase")]
  enum Frequency {
      Daily,
      Weekly,
      Monthly,
  }

  fn run_tool(call: &ToolUseBlock) -> anyhow::Result<Value> {
      match call.name.as_str() {
          "create_calendar_event" => {
              let CreateCalendarEvent { title, .. } = call.parse_input()?;
              Ok(json!({ "event_id": "evt_123", "status": "created", "title": title }))
          }
          name => Ok(json!({ "error": format!("Unknown tool: {name}") })),
      }
  }

  #[tokio::main]
  async fn main() -> anyhow::Result<()> {
      let client = Client::from_env()?;

      let create_event = Tool::for_type::<CreateCalendarEvent>("create_calendar_event")
          .description("Create a calendar event with attendees and optional recurrence.");

      let prompt = "Schedule a weekly team standup every Monday at 9am for the next 4 weeks, \
          starting Monday, March 30, 2026. Invite the whole team: alice@example.com, \
          bob@example.com, carol@example.com.";
      let question = MessageParam::user(prompt);
      // Keep the full conversation history in the parameters so each turn sees prior context.
      let mut params = MessageCreateParams::builder()
          .model(Model::ClaudeOpus5_6)
          .max_tokens(1024)
          .messages([question])
          .add_tool(create_event)
          .tool_choice(ToolChoiceAuto::new().disable_parallel_tool_use(true))
          .build();
      let mut response = client.messages().create(&params).await?;

      // Loop until Claude stops asking for tools. Each iteration runs the requested
      // tool, appends the result to history, and asks Claude to continue.
      while response.stop_reason == Some(StopReason::ToolUse) {
          let call = response.tool_uses().next().context("No tool call")?;
          let result = call.result(run_tool(call)?);

          params = params
              .add_message(response)
              .add_message(MessageParam::user([result]));
          response = client.messages().create(&params).await?;
      }

      println!("{}", response.text());
      Ok(())
  }
  ```
</CodeGroup>

**What to expect**

```text Output wrap
I've set up your weekly team standup for the next 4 Mondays at 9am with Alice, Bob, and Carol invited.
```

The loop might run once or several times depending on how Claude breaks down the task. Your code no longer needs to know in advance.

## Ring 3: Multiple tools, parallel calls

Agents rarely have just one capability. Add a second tool, `list_calendar_events`, so Claude can check the existing schedule before creating something new.

When Claude has multiple independent tool calls to make, it might return several `tool_use` blocks in a single response. Your loop needs to process all of them and send back all results together in one user message. Iterate over every `tool_use` block in `response.content`, not just the first.

<CodeGroup exclude="shell:cURL, shell:CLI">
  <CodeGroupItem language="cURL">
    This workflow needs more logic than a single shell command. Use the [Anthropic SDK](https://platform.claude.com/docs/en/cli-sdks-libraries/overview) to run it.
  </CodeGroupItem>

  <CodeGroupItem language="CLI">
    This workflow needs more logic than a single shell command. Use the [Anthropic SDK](https://platform.claude.com/docs/en/cli-sdks-libraries/overview) to run it.
  </CodeGroupItem>

  ```python Python
  # Ring 3: Multiple tools, parallel calls.

  import json

  import anthropic

  client = anthropic.Anthropic()

  tools = [
      {
          "name": "create_calendar_event",
          "description": "Create a calendar event with attendees and optional recurrence.",
          "input_schema": {
              "type": "object",
              "properties": {
                  "title": {"type": "string"},
                  "start": {"type": "string", "format": "date-time"},
                  "end": {"type": "string", "format": "date-time"},
                  "attendees": {
                      "type": "array",
                      "items": {"type": "string", "format": "email"},
                  },
                  "recurrence": {
                      "type": "object",
                      "properties": {
                          "frequency": {"enum": ["daily", "weekly", "monthly"]},
                          "count": {"type": "integer", "minimum": 1},
                      },
                  },
              },
              "required": ["title", "start", "end"],
          },
      },
      {
          "name": "list_calendar_events",
          "description": "List all calendar events on a given date.",
          "input_schema": {
              "type": "object",
              "properties": {
                  "date": {"type": "string", "format": "date"},
              },
              "required": ["date"],
          },
      },
  ]


  def run_tool(name, tool_input):
      if name == "create_calendar_event":
          return {
              "event_id": "evt_123",
              "status": "created",
              "title": tool_input["title"],
          }
      if name == "list_calendar_events":
          return {
              "events": [{"title": "Existing meeting", "start": "14:00", "end": "15:00"}]
          }
      return {"error": f"Unknown tool: {name}"}


  messages = [
      {
          "role": "user",
          "content": "Check what I have on Monday, March 30, 2026, then schedule a one-hour planning session that day that avoids any conflicts.",
      }
  ]

  response = client.messages.create(
      model="claude-opus-5-6",
      max_tokens=1024,
      tools=tools,
      messages=messages,
  )

  while response.stop_reason == "tool_use":
      # A single response can contain multiple tool_use blocks. Process all of
      # them and return all results together in one user message.
      tool_results = []
      for block in response.content:
          if block.type == "tool_use":
              result = run_tool(block.name, block.input)
              tool_results.append(
                  {
                      "type": "tool_result",
                      "tool_use_id": block.id,
                      "content": json.dumps(result),
                  }
              )

      messages.append({"role": "assistant", "content": response.content})
      messages.append({"role": "user", "content": tool_results})

      response = client.messages.create(
          model="claude-opus-5-6",
          max_tokens=1024,
          tools=tools,
          messages=messages,
      )

  final_text = next(block for block in response.content if block.type == "text")
  print(final_text.text)
  ```

  ```typescript TypeScript
  // Ring 3: Multiple tools, parallel calls.

  import Anthropic from "@anthropic-ai/sdk";

  const client = new Anthropic();

  const tools: Anthropic.Tool[] = [
    {
      name: "create_calendar_event",
      description: "Create a calendar event with attendees and optional recurrence.",
      input_schema: {
        type: "object",
        properties: {
          title: { type: "string" },
          start: { type: "string", format: "date-time" },
          end: { type: "string", format: "date-time" },
          attendees: {
            type: "array",
            items: { type: "string", format: "email" }
          },
          recurrence: {
            type: "object",
            properties: {
              frequency: { enum: ["daily", "weekly", "monthly"] },
              count: { type: "integer", minimum: 1 }
            }
          }
        },
        required: ["title", "start", "end"]
      }
    },
    {
      name: "list_calendar_events",
      description: "List all calendar events on a given date.",
      input_schema: {
        type: "object",
        properties: {
          date: { type: "string", format: "date" }
        },
        required: ["date"]
      }
    }
  ];

  function runTool(name: string, input: Record<string, unknown>) {
    if (name === "create_calendar_event") {
      return { event_id: "evt_123", status: "created", title: input.title };
    }
    if (name === "list_calendar_events") {
      return {
        events: [{ title: "Existing meeting", start: "14:00", end: "15:00" }]
      };
    }
    return { error: `Unknown tool: ${name}` };
  }

  const messages: Anthropic.MessageParam[] = [
    {
      role: "user",
      content:
        "Check what I have on Monday, March 30, 2026, then schedule a one-hour planning session that day that avoids any conflicts."
    }
  ];

  let response = await client.messages.create({
    model: "claude-opus-5-6",
    max_tokens: 1024,
    tools,
    messages
  });

  while (response.stop_reason === "tool_use") {
    // A single response can contain multiple tool_use blocks. Process all of
    // them and return all results together in one user message.
    const toolResults: Anthropic.ToolResultBlockParam[] = [];
    for (const block of response.content) {
      if (block.type === "tool_use") {
        const result = runTool(block.name, block.input as Record<string, unknown>);
        toolResults.push({
          type: "tool_result",
          tool_use_id: block.id,
          content: JSON.stringify(result)
        });
      }
    }

    messages.push({ role: "assistant", content: response.content });
    messages.push({ role: "user", content: toolResults });

    response = await client.messages.create({
      model: "claude-opus-5-6",
      max_tokens: 1024,
      tools,
      messages
    });
  }

  for (const block of response.content) {
    if (block.type === "text") {
      console.log(block.text);
    }
  }
  ```

  ```csharp C#
  // Ring 3: Multiple tools, parallel calls.

  using System;
  using System.Collections.Generic;
  using System.Linq;
  using System.Text.Json;
  using System.Threading.Tasks;
  using Anthropic;
  using Anthropic.Models.Messages;

  AnthropicClient client = new();

  List<ToolUnion> tools =
  [
      new ToolUnion(new Tool()
      {
          Name = "create_calendar_event",
          Description = "Create a calendar event with attendees and optional recurrence.",
          InputSchema = new InputSchema()
          {
              Properties = new Dictionary<string, JsonElement>
              {
                  ["title"] = JsonSerializer.SerializeToElement(new { type = "string" }),
                  ["start"] = JsonSerializer.SerializeToElement(new { type = "string", format = "date-time" }),
                  ["end"] = JsonSerializer.SerializeToElement(new { type = "string", format = "date-time" }),
                  ["attendees"] = JsonSerializer.SerializeToElement(new
                  {
                      type = "array",
                      items = new { type = "string", format = "email" },
                  }),
                  ["recurrence"] = JsonSerializer.SerializeToElement(new
                  {
                      type = "object",
                      properties = new
                      {
                          frequency = new { @enum = new[] { "daily", "weekly", "monthly" } },
                          count = new { type = "integer", minimum = 1 },
                      },
                  }),
              },
              Required = ["title", "start", "end"],
          },
      }),
      new ToolUnion(new Tool()
      {
          Name = "list_calendar_events",
          Description = "List all calendar events on a given date.",
          InputSchema = new InputSchema()
          {
              Properties = new Dictionary<string, JsonElement>
              {
                  ["date"] = JsonSerializer.SerializeToElement(new { type = "string", format = "date" }),
              },
              Required = ["date"],
          },
      }),
  ];

  string RunTool(ToolUseBlock toolUse)
  {
      if (toolUse.Name == "create_calendar_event")
      {
          var title = toolUse.Input.TryGetValue("title", out var t) ? t.GetString() : "";
          return JsonSerializer.Serialize(new { event_id = "evt_123", status = "created", title });
      }
      if (toolUse.Name == "list_calendar_events")
      {
          return """{"events": [{"title": "Existing meeting", "start": "14:00", "end": "15:00"}]}""";
      }
      return JsonSerializer.Serialize(new { error = $"Unknown tool: {toolUse.Name}" });
  }

  List<MessageParam> messages =
  [
      new UserMessageParam
      {
          Content = "Check what I have on Monday, March 30, 2026, then schedule a one-hour planning session that day that avoids any conflicts.",
      },
  ];

  var response = await client.Messages.Create(new MessageCreateParams
  {
      Model = Model.ClaudeOpus5_6,
      MaxTokens = 1024,
      Tools = tools,
      Messages = messages,
  });

  while (response.StopReason == StopReason.ToolUse)
  {
      // A single response can contain multiple tool_use blocks. Process all of
      // them and return all results together in one user message.
      List<ContentBlockParam> toolResults = [];
      foreach (var block in response.Content)
      {
          if (block.TryPickToolUse(out var toolUse))
          {
              toolResults.Add(new ContentBlockParam(new ToolResultBlockParam()
              {
                  ToolUseID = toolUse.ID,
                  Content = RunTool(toolUse),
              }));
          }
      }

      messages.Add(new AssistantMessageParam
      {
          Content = response.Content.Select(block => new ContentBlockParam(block.Json)).ToList(),
      });
      messages.Add(new UserMessageParam { Content = toolResults });

      response = await client.Messages.Create(new MessageCreateParams
      {
          Model = Model.ClaudeOpus5_6,
          MaxTokens = 1024,
          Tools = tools,
          Messages = messages,
      });
  }

  foreach (var block in response.Content)
  {
      if (block.TryPickText(out var text))
      {
          Console.WriteLine(text.Text);
      }
  }
  ```

  ```go Go
  // Ring 3: Multiple tools, parallel calls.

  package main

  import (
  	"context"
  	"encoding/json"
  	"fmt"
  	"log"

  	"github.com/anthropics/anthropic-sdk-go/v2"
  )

  func runTool(name string, input map[string]any) string {
  	if name == "create_calendar_event" {
  		title, _ := input["title"].(string)
  		return fmt.Sprintf(`{"event_id": "evt_123", "status": "created", "title": %q}`, title)
  	}
  	if name == "list_calendar_events" {
  		return `{"events": [{"title": "Existing meeting", "start": "14:00", "end": "15:00"}]}`
  	}
  	return fmt.Sprintf(`{"error": "Unknown tool: %s"}`, name)
  }

  func main() {
  	client := anthropic.NewClient()
  	ctx := context.Background()

  	tools := []anthropic.ToolUnionParam{
  		{OfTool: &anthropic.ToolParam{
  			Name:        "create_calendar_event",
  			Description: anthropic.String("Create a calendar event with attendees and optional recurrence."),
  			InputSchema: anthropic.ToolInputSchemaParam{
  				Properties: map[string]any{
  					"title": map[string]any{"type": "string"},
  					"start": map[string]any{"type": "string", "format": "date-time"},
  					"end":   map[string]any{"type": "string", "format": "date-time"},
  					"attendees": map[string]any{
  						"type":  "array",
  						"items": map[string]any{"type": "string", "format": "email"},
  					},
  					"recurrence": map[string]any{
  						"type": "object",
  						"properties": map[string]any{
  							"frequency": map[string]any{"enum": []string{"daily", "weekly", "monthly"}},
  							"count":     map[string]any{"type": "integer", "minimum": 1},
  						},
  					},
  				},
  				Required: []string{"title", "start", "end"},
  			},
  		}},
  		{OfTool: &anthropic.ToolParam{
  			Name:        "list_calendar_events",
  			Description: anthropic.String("List all calendar events on a given date."),
  			InputSchema: anthropic.ToolInputSchemaParam{
  				Properties: map[string]any{
  					"date": map[string]any{"type": "string", "format": "date"},
  				},
  				Required: []string{"date"},
  			},
  		}},
  	}

  	messages := []anthropic.MessageParam{
  		anthropic.NewUserMessage(anthropic.NewTextBlock(
  			"Check what I have on Monday, March 30, 2026, then schedule a one-hour planning session that day that avoids any conflicts.",
  		)),
  	}

  	response, err := client.Messages.New(ctx, anthropic.MessageNewParams{
  		Model:     anthropic.ModelClaudeOpus5_6,
  		MaxTokens: 1024,
  		Tools:     tools,
  		Messages:  messages,
  	})
  	if err != nil {
  		log.Fatal(err)
  	}

  	for response.StopReason == "tool_use" {
  		// A single response can contain multiple tool_use blocks. Process all of
  		// them and return all results together in one user message.
  		var toolResults []anthropic.ContentBlockParamUnion
  		for _, block := range response.Content {
  			if block.Type == "tool_use" {
  				var input map[string]any
  				if err := json.Unmarshal(block.Input, &input); err != nil {
  					log.Fatal(err)
  				}
  				result := runTool(block.Name, input)
  				toolResults = append(toolResults, anthropic.NewToolResultBlock(block.ID, result, false))
  			}
  		}

  		var assistantContent []anthropic.ContentBlockParamUnion
  		for _, block := range response.Content {
  			assistantContent = append(assistantContent, block.ToParam())
  		}
  		messages = append(messages, anthropic.NewAssistantMessage(assistantContent...))
  		messages = append(messages, anthropic.NewUserMessage(toolResults...))

  		response, err = client.Messages.New(ctx, anthropic.MessageNewParams{
  			Model:     anthropic.ModelClaudeOpus5_6,
  			MaxTokens: 1024,
  			Tools:     tools,
  			Messages:  messages,
  		})
  		if err != nil {
  			log.Fatal(err)
  		}
  	}

  	for _, block := range response.Content {
  		if block.Type == "text" {
  			fmt.Println(block.Text)
  		}
  	}
  }
  ```

  ```java Java
  // Ring 3: Multiple tools, parallel calls.

  import com.anthropic.client.AnthropicClient;
  import com.anthropic.client.okhttp.AnthropicOkHttpClient;
  import com.anthropic.core.JsonValue;
  import com.anthropic.models.messages.ContentBlock;
  import com.anthropic.models.messages.ContentBlockParam;
  import com.anthropic.models.messages.Message;
  import com.anthropic.models.messages.MessageCreateParams;
  import com.anthropic.models.messages.MessageParam;
  import com.anthropic.models.messages.Model;
  import com.anthropic.models.messages.StopReason;
  import com.anthropic.models.messages.Tool;
  import com.anthropic.models.messages.Tool.InputSchema;
  import com.anthropic.models.messages.ToolResultBlockParam;
  import com.anthropic.models.messages.ToolUseBlock;
  import java.util.ArrayList;
  import java.util.List;
  import java.util.Map;

  String runTool(ToolUseBlock toolUse) {
      // The raw tool input is a JSON object; read fields out of it as a map.
      Map<String, JsonValue> input = (Map<String, JsonValue>) toolUse._input().asObject().get();
      if (toolUse.name().equals("create_calendar_event")) {
          String title = input.containsKey("title") ? input.get("title").asStringOrThrow() : "";
          return "{\"event_id\": \"evt_123\", \"status\": \"created\", \"title\": \"" + title + "\"}";
      }
      if (toolUse.name().equals("list_calendar_events")) {
          return "{\"events\": [{\"title\": \"Existing meeting\", \"start\": \"14:00\", \"end\": \"15:00\"}]}";
      }
      return "{\"error\": \"Unknown tool: " + toolUse.name() + "\"}";
  }

  void main() {
      AnthropicClient client = AnthropicOkHttpClient.fromEnv();

      Tool calendarTool = Tool.builder()
          .name("create_calendar_event")
          .description("Create a calendar event with attendees and optional recurrence.")
          .inputSchema(InputSchema.builder()
              .properties(JsonValue.from(Map.of(
                  "title", Map.of("type", "string"),
                  "start", Map.of("type", "string", "format", "date-time"),
                  "end", Map.of("type", "string", "format", "date-time"),
                  "attendees", Map.of(
                      "type", "array",
                      "items", Map.of("type", "string", "format", "email")
                  ),
                  "recurrence", Map.of(
                      "type", "object",
                      "properties", Map.of(
                          "frequency", Map.of("enum", List.of("daily", "weekly", "monthly")),
                          "count", Map.of("type", "integer", "minimum", 1)
                      )
                  )
              )))
              .required(List.of("title", "start", "end"))
              .build())
          .build();

      Tool listTool = Tool.builder()
          .name("list_calendar_events")
          .description("List all calendar events on a given date.")
          .inputSchema(InputSchema.builder()
              .properties(JsonValue.from(Map.of(
                  "date", Map.of("type", "string", "format", "date")
              )))
              .required(List.of("date"))
              .build())
          .build();

      List<MessageParam> messages = new ArrayList<>();
      messages.add(MessageParam.ofUser(
          "Check what I have on Monday, March 30, 2026, then schedule a one-hour planning session that day that avoids any conflicts."));

      Message response = client.messages().create(MessageCreateParams.builder()
          .model(Model.CLAUDE_OPUS_5_6)
          .maxTokens(1024L)
          .addTool(calendarTool)
          .addTool(listTool)
          .messages(messages)
          .build());

      while (response.stopReason().isPresent()
              && response.stopReason().get().equals(StopReason.TOOL_USE)) {
          // A single response can contain multiple tool_use blocks. Process all of
          // them and return all results together in one user message.
          List<ContentBlockParam> toolResults = new ArrayList<>();
          for (ContentBlock block : response.content()) {
              if (block.toolUse().isPresent()) {
                  ToolUseBlock toolUse = block.toolUse().get();
                  toolResults.add(ContentBlockParam.ofToolResult(
                      ToolResultBlockParam.builder()
                          .toolUseId(toolUse.id())
                          .content(runTool(toolUse))
                          .build()));
              }
          }

          messages.add(response.toParam());
          messages.add(MessageParam.ofUserOfContentBlockParams(toolResults));

          response = client.messages().create(MessageCreateParams.builder()
              .model(Model.CLAUDE_OPUS_5_6)
              .maxTokens(1024L)
              .addTool(calendarTool)
              .addTool(listTool)
              .messages(messages)
              .build());
      }

      response.content().stream()
          .flatMap(block -> block.text().stream())
          .forEach(textBlock -> IO.println(textBlock.text()));
  }
  ```

  ```php PHP
  <?php

  // Ring 3: Multiple tools, parallel calls.

  require 'vendor/autoload.php';

  use Anthropic\Client;

  $client = new Client();

  $tools = [
      [
          'name' => 'create_calendar_event',
          'description' => 'Create a calendar event with attendees and optional recurrence.',
          'input_schema' => [
              'type' => 'object',
              'properties' => [
                  'title' => ['type' => 'string'],
                  'start' => ['type' => 'string', 'format' => 'date-time'],
                  'end' => ['type' => 'string', 'format' => 'date-time'],
                  'attendees' => [
                      'type' => 'array',
                      'items' => ['type' => 'string', 'format' => 'email'],
                  ],
                  'recurrence' => [
                      'type' => 'object',
                      'properties' => [
                          'frequency' => ['enum' => ['daily', 'weekly', 'monthly']],
                          'count' => ['type' => 'integer', 'minimum' => 1],
                      ],
                  ],
              ],
              'required' => ['title', 'start', 'end'],
          ],
      ],
      [
          'name' => 'list_calendar_events',
          'description' => 'List all calendar events on a given date.',
          'input_schema' => [
              'type' => 'object',
              'properties' => [
                  'date' => ['type' => 'string', 'format' => 'date'],
              ],
              'required' => ['date'],
          ],
      ],
  ];

  function runTool(string $name, array $input): string
  {
      if ($name === 'create_calendar_event') {
          return json_encode([
              'event_id' => 'evt_123',
              'status' => 'created',
              'title' => $input['title'],
          ]);
      }
      if ($name === 'list_calendar_events') {
          return json_encode([
              'events' => [['title' => 'Existing meeting', 'start' => '14:00', 'end' => '15:00']],
          ]);
      }

      return json_encode(['error' => "Unknown tool: {$name}"]);
  }

  $messages = [
      [
          'role' => 'user',
          'content' => 'Check what I have on Monday, March 30, 2026, then schedule a one-hour planning session that day that avoids any conflicts.',
      ],
  ];

  $response = $client->messages->create(
      model: 'claude-opus-5-6',
      maxTokens: 1024,
      tools: $tools,
      messages: $messages,
  );

  while ($response->stopReason === 'tool_use') {
      // A single response can contain multiple tool_use blocks. Process all of
      // them and return all results together in one user message.
      $toolResults = [];
      foreach ($response->content as $block) {
          if ($block->type === 'tool_use') {
              $toolResults[] = [
                  'type' => 'tool_result',
                  'tool_use_id' => $block->id,
                  'content' => runTool($block->name, $block->input),
              ];
          }
      }

      $messages[] = ['role' => 'assistant', 'content' => $response->content];
      $messages[] = ['role' => 'user', 'content' => $toolResults];

      $response = $client->messages->create(
          model: 'claude-opus-5-6',
          maxTokens: 1024,
          tools: $tools,
          messages: $messages,
      );
  }

  foreach ($response->content as $block) {
      if ($block->type === 'text') {
          echo $block->text, "\n";
      }
  }
  ```

  ```ruby Ruby
  # Ring 3: Multiple tools, parallel calls.

  require "anthropic"

  client = Anthropic::Client.new

  tools = [
    {
      name: "create_calendar_event",
      description: "Create a calendar event with attendees and optional recurrence.",
      input_schema: {
        type: "object",
        properties: {
          title: {type: "string"},
          start: {type: "string", format: "date-time"},
          end: {type: "string", format: "date-time"},
          attendees: {
            type: "array",
            items: {type: "string", format: "email"}
          },
          recurrence: {
            type: "object",
            properties: {
              frequency: {enum: ["daily", "weekly", "monthly"]},
              count: {type: "integer", minimum: 1}
            }
          }
        },
        required: ["title", "start", "end"]
      }
    },
    {
      name: "list_calendar_events",
      description: "List all calendar events on a given date.",
      input_schema: {
        type: "object",
        properties: {
          date: {type: "string", format: "date"}
        },
        required: ["date"]
      }
    }
  ]

  def run_tool(name, input)
    case name
    when "create_calendar_event"
      JSON.generate({event_id: "evt_123", status: "created", title: input[:title]})
    when "list_calendar_events"
      JSON.generate({events: [{title: "Existing meeting", start: "14:00", end: "15:00"}]})
    else
      JSON.generate({error: "Unknown tool: #{name}"})
    end
  end

  messages = [
    {
      role: "user",
      content: "Check what I have on Monday, March 30, 2026, then schedule a one-hour planning session that day that avoids any conflicts."
    }
  ]

  response = client.messages.create(
    model: Anthropic::Model::CLAUDE_OPUS_5_6,
    max_tokens: 1024,
    tools: tools,
    messages: messages
  )

  while response.stop_reason == :tool_use
    # A single response can contain multiple tool_use blocks. Process all of
    # them and return all results together in one user message.
    tool_results = response.content.select { |block| block.type == :tool_use }.map do |tool_use|
      {
        type: "tool_result",
        tool_use_id: tool_use.id,
        content: run_tool(tool_use.name, tool_use.input)
      }
    end

    messages << {role: "assistant", content: response.content}
    messages << {role: "user", content: tool_results}

    response = client.messages.create(
      model: Anthropic::Model::CLAUDE_OPUS_5_6,
      max_tokens: 1024,
      tools: tools,
      messages: messages
    )
  end

  response.content.each do |block|
    puts block.text if block.type == :text
  end
  ```

  ```rust Rust
  // Ring 3: Multiple tools, parallel calls.

  use anthropic::{
      Client,
      types::messages::{MessageCreateParams, MessageParam, Model, StopReason, Tool, ToolUseBlock},
  };
  use schemars::JsonSchema;
  use serde::Deserialize;
  use serde_json::{Value, json};

  #[derive(Deserialize, JsonSchema)]
  struct CreateCalendarEvent {
      title: String,
      #[schemars(extend("format" = "date-time"))]
      start: String,
      #[schemars(extend("format" = "date-time"))]
      end: String,
      #[serde(default)]
      #[schemars(inner(email))]
      attendees: Vec<String>,
      recurrence: Option<Recurrence>,
  }

  #[derive(Deserialize, JsonSchema)]
  struct Recurrence {
      frequency: Option<Frequency>,
      #[schemars(range(min = 1))]
      count: Option<u32>,
  }

  #[derive(Deserialize, JsonSchema)]
  #[serde(rename_all = "lowercase")]
  enum Frequency {
      Daily,
      Weekly,
      Monthly,
  }

  #[derive(JsonSchema)]
  struct ListCalendarEvents {
      #[schemars(extend("format" = "date"))]
      date: String,
  }

  fn run_tool(call: &ToolUseBlock) -> anyhow::Result<Value> {
      match call.name.as_str() {
          "create_calendar_event" => {
              let CreateCalendarEvent { title, .. } = call.parse_input()?;
              Ok(json!({ "event_id": "evt_123", "status": "created", "title": title }))
          }
          "list_calendar_events" => Ok(json!({
              "events": [{ "title": "Existing meeting", "start": "14:00", "end": "15:00" }],
          })),
          name => Ok(json!({ "error": format!("Unknown tool: {name}") })),
      }
  }

  #[tokio::main]
  async fn main() -> anyhow::Result<()> {
      let client = Client::from_env()?;

      let create_event = Tool::for_type::<CreateCalendarEvent>("create_calendar_event")
          .description("Create a calendar event with attendees and optional recurrence.");

      let list_events = Tool::for_type::<ListCalendarEvents>("list_calendar_events")
          .description("List all calendar events on a given date.");

      let prompt = "Check what I have on Monday, March 30, 2026, then schedule a one-hour \
          planning session that day that avoids any conflicts.";
      let question = MessageParam::user(prompt);
      let mut params = MessageCreateParams::builder()
          .model(Model::ClaudeOpus5_6)
          .max_tokens(1024)
          .messages([question])
          .tools([create_event, list_events])
          .build();
      let mut response = client.messages().create(&params).await?;

      while response.stop_reason == Some(StopReason::ToolUse) {
          // A single response can contain multiple tool_use blocks. Process all of
          // them and return all results together in one user message.
          let tool_results = response
              .tool_uses()
              .map(|call| Ok(call.result(run_tool(call)?)))
              .collect::<anyhow::Result<Vec<_>>>()?;

          params = params
              .add_message(response)
              .add_message(MessageParam::user(tool_results));
          response = client.messages().create(&params).await?;
      }

      println!("{}", response.text());
      Ok(())
  }
  ```
</CodeGroup>

**What to expect**

```text Output wrap
I checked your calendar for Monday, March 30 and found an existing meeting from 2pm to 3pm. I've scheduled the planning session for 10am to 11am to avoid the conflict.
```

For more on concurrent execution and ordering guarantees, see [Parallel tool use](https://platform.claude.com/docs/en/agents-and-tools/tool-use/parallel-tool-use).

## Ring 4: Error handling

Tools fail. A calendar API might reject an event with too many attendees, or a date might be malformed. When a tool raises an error, send the error message back with `is_error: true` instead of crashing. Claude reads the error and can retry with corrected input, ask the user for clarification, or explain the limitation.

<CodeGroup exclude="shell:cURL, shell:CLI">
  <CodeGroupItem language="cURL">
    This workflow needs more logic than a single shell command. Use the [Anthropic SDK](https://platform.claude.com/docs/en/cli-sdks-libraries/overview) to run it.
  </CodeGroupItem>

  <CodeGroupItem language="CLI">
    This workflow needs more logic than a single shell command. Use the [Anthropic SDK](https://platform.claude.com/docs/en/cli-sdks-libraries/overview) to run it.
  </CodeGroupItem>

  ```python Python
  # Ring 4: Error handling.

  import json

  import anthropic

  client = anthropic.Anthropic()

  tools = [
      {
          "name": "create_calendar_event",
          "description": "Create a calendar event with attendees and optional recurrence.",
          "input_schema": {
              "type": "object",
              "properties": {
                  "title": {"type": "string"},
                  "start": {"type": "string", "format": "date-time"},
                  "end": {"type": "string", "format": "date-time"},
                  "attendees": {
                      "type": "array",
                      "items": {"type": "string", "format": "email"},
                  },
                  "recurrence": {
                      "type": "object",
                      "properties": {
                          "frequency": {"enum": ["daily", "weekly", "monthly"]},
                          "count": {"type": "integer", "minimum": 1},
                      },
                  },
              },
              "required": ["title", "start", "end"],
          },
      },
      {
          "name": "list_calendar_events",
          "description": "List all calendar events on a given date.",
          "input_schema": {
              "type": "object",
              "properties": {
                  "date": {"type": "string", "format": "date"},
              },
              "required": ["date"],
          },
      },
  ]


  def run_tool(name, tool_input):
      if name == "create_calendar_event":
          if "attendees" in tool_input and len(tool_input["attendees"]) > 10:
              raise ValueError("Too many attendees (max 10)")
          return {
              "event_id": "evt_123",
              "status": "created",
              "title": tool_input["title"],
          }
      if name == "list_calendar_events":
          return {
              "events": [{"title": "Existing meeting", "start": "14:00", "end": "15:00"}]
          }
      raise ValueError(f"Unknown tool: {name}")


  messages = [
      {
          "role": "user",
          "content": "Schedule a one-hour all-hands on Monday, March 30, 2026 at 10am with everyone: "
          + ", ".join(f"user{i}@example.com" for i in range(15)),
      }
  ]

  response = client.messages.create(
      model="claude-opus-5-6",
      max_tokens=1024,
      tools=tools,
      messages=messages,
  )

  while response.stop_reason == "tool_use":
      tool_results = []
      for block in response.content:
          if block.type == "tool_use":
              try:
                  result = run_tool(block.name, block.input)
                  tool_results.append(
                      {
                          "type": "tool_result",
                          "tool_use_id": block.id,
                          "content": json.dumps(result),
                      }
                  )
              except Exception as exc:
                  # Signal failure so Claude can retry or ask for clarification.
                  tool_results.append(
                      {
                          "type": "tool_result",
                          "tool_use_id": block.id,
                          "content": str(exc),
                          "is_error": True,
                      }
                  )

      messages.append({"role": "assistant", "content": response.content})
      messages.append({"role": "user", "content": tool_results})

      response = client.messages.create(
          model="claude-opus-5-6",
          max_tokens=1024,
          tools=tools,
          messages=messages,
      )

  final_text = next(block for block in response.content if block.type == "text")
  print(final_text.text)
  ```

  ```typescript TypeScript
  // Ring 4: Error handling.

  import Anthropic from "@anthropic-ai/sdk";

  const client = new Anthropic();

  const tools: Anthropic.Tool[] = [
    {
      name: "create_calendar_event",
      description: "Create a calendar event with attendees and optional recurrence.",
      input_schema: {
        type: "object",
        properties: {
          title: { type: "string" },
          start: { type: "string", format: "date-time" },
          end: { type: "string", format: "date-time" },
          attendees: {
            type: "array",
            items: { type: "string", format: "email" }
          },
          recurrence: {
            type: "object",
            properties: {
              frequency: { enum: ["daily", "weekly", "monthly"] },
              count: { type: "integer", minimum: 1 }
            }
          }
        },
        required: ["title", "start", "end"]
      }
    },
    {
      name: "list_calendar_events",
      description: "List all calendar events on a given date.",
      input_schema: {
        type: "object",
        properties: {
          date: { type: "string", format: "date" }
        },
        required: ["date"]
      }
    }
  ];

  function runTool(name: string, input: Record<string, unknown>) {
    if (name === "create_calendar_event") {
      const attendees = input.attendees as string[] | undefined;
      if (attendees && attendees.length > 10) {
        throw new Error("Too many attendees (max 10)");
      }
      return { event_id: "evt_123", status: "created", title: input.title };
    }
    if (name === "list_calendar_events") {
      return {
        events: [{ title: "Existing meeting", start: "14:00", end: "15:00" }]
      };
    }
    throw new Error(`Unknown tool: ${name}`);
  }

  const emails = Array.from({ length: 15 }, (_, i) => `user${i}@example.com`).join(", ");
  const messages: Anthropic.MessageParam[] = [
    {
      role: "user",
      content: `Schedule a one-hour all-hands on Monday, March 30, 2026 at 10am with everyone: ${emails}`
    }
  ];

  let response = await client.messages.create({
    model: "claude-opus-5-6",
    max_tokens: 1024,
    tools,
    messages
  });

  while (response.stop_reason === "tool_use") {
    const toolResults: Anthropic.ToolResultBlockParam[] = [];
    for (const block of response.content) {
      if (block.type === "tool_use") {
        try {
          const result = runTool(block.name, block.input as Record<string, unknown>);
          toolResults.push({
            type: "tool_result",
            tool_use_id: block.id,
            content: JSON.stringify(result)
          });
        } catch (err) {
          // Signal failure so Claude can retry or ask for clarification.
          toolResults.push({
            type: "tool_result",
            tool_use_id: block.id,
            content: String(err),
            is_error: true
          });
        }
      }
    }

    messages.push({ role: "assistant", content: response.content });
    messages.push({ role: "user", content: toolResults });

    response = await client.messages.create({
      model: "claude-opus-5-6",
      max_tokens: 1024,
      tools,
      messages
    });
  }

  for (const block of response.content) {
    if (block.type === "text") {
      console.log(block.text);
    }
  }
  ```

  ```csharp C#
  // Ring 4: Error handling.

  using System;
  using System.Collections.Generic;
  using System.Linq;
  using System.Text.Json;
  using System.Threading.Tasks;
  using Anthropic;
  using Anthropic.Models.Messages;

  AnthropicClient client = new();

  List<ToolUnion> tools =
  [
      new ToolUnion(new Tool()
      {
          Name = "create_calendar_event",
          Description = "Create a calendar event with attendees and optional recurrence.",
          InputSchema = new InputSchema()
          {
              Properties = new Dictionary<string, JsonElement>
              {
                  ["title"] = JsonSerializer.SerializeToElement(new { type = "string" }),
                  ["start"] = JsonSerializer.SerializeToElement(new { type = "string", format = "date-time" }),
                  ["end"] = JsonSerializer.SerializeToElement(new { type = "string", format = "date-time" }),
                  ["attendees"] = JsonSerializer.SerializeToElement(new
                  {
                      type = "array",
                      items = new { type = "string", format = "email" },
                  }),
                  ["recurrence"] = JsonSerializer.SerializeToElement(new
                  {
                      type = "object",
                      properties = new
                      {
                          frequency = new { @enum = new[] { "daily", "weekly", "monthly" } },
                          count = new { type = "integer", minimum = 1 },
                      },
                  }),
              },
              Required = ["title", "start", "end"],
          },
      }),
      new ToolUnion(new Tool()
      {
          Name = "list_calendar_events",
          Description = "List all calendar events on a given date.",
          InputSchema = new InputSchema()
          {
              Properties = new Dictionary<string, JsonElement>
              {
                  ["date"] = JsonSerializer.SerializeToElement(new { type = "string", format = "date" }),
              },
              Required = ["date"],
          },
      }),
  ];

  string RunTool(ToolUseBlock toolUse)
  {
      if (toolUse.Name == "create_calendar_event")
      {
          if (toolUse.Input.TryGetValue("attendees", out var attendees) && attendees.GetArrayLength() > 10)
          {
              throw new InvalidOperationException("Too many attendees (max 10)");
          }
          var title = toolUse.Input.TryGetValue("title", out var t) ? t.GetString() : "";
          return JsonSerializer.Serialize(new { event_id = "evt_123", status = "created", title });
      }
      if (toolUse.Name == "list_calendar_events")
      {
          return """{"events": [{"title": "Existing meeting", "start": "14:00", "end": "15:00"}]}""";
      }
      throw new InvalidOperationException($"Unknown tool: {toolUse.Name}");
  }

  // Build a request that exceeds the tool's attendee limit so the error path runs.
  var emails = string.Join(", ", Enumerable.Range(0, 15).Select(i => $"user{i}@example.com"));

  List<MessageParam> messages =
  [
      new UserMessageParam { Content = $"Schedule a one-hour all-hands on Monday, March 30, 2026 at 10am with everyone: {emails}" },
  ];

  var response = await client.Messages.Create(new MessageCreateParams
  {
      Model = Model.ClaudeOpus5_6,
      MaxTokens = 1024,
      Tools = tools,
      Messages = messages,
  });

  while (response.StopReason == StopReason.ToolUse)
  {
      List<ContentBlockParam> toolResults = [];
      foreach (var block in response.Content)
      {
          if (block.TryPickToolUse(out var toolUse))
          {
              ToolResultBlockParam toolResult;
              try
              {
                  toolResult = new ToolResultBlockParam() { ToolUseID = toolUse.ID, Content = RunTool(toolUse) };
              }
              catch (Exception e)
              {
                  // Signal failure so Claude can retry or ask for clarification.
                  toolResult = new ToolResultBlockParam()
                  {
                      ToolUseID = toolUse.ID,
                      Content = e.Message,
                      IsError = true,
                  };
              }
              toolResults.Add(new ContentBlockParam(toolResult));
          }
      }

      messages.Add(new AssistantMessageParam
      {
          Content = response.Content.Select(block => new ContentBlockParam(block.Json)).ToList(),
      });
      messages.Add(new UserMessageParam { Content = toolResults });

      response = await client.Messages.Create(new MessageCreateParams
      {
          Model = Model.ClaudeOpus5_6,
          MaxTokens = 1024,
          Tools = tools,
          Messages = messages,
      });
  }

  foreach (var block in response.Content)
  {
      if (block.TryPickText(out var text))
      {
          Console.WriteLine(text.Text);
      }
  }
  ```

  ```go Go
  // Ring 4: Error handling.

  package main

  import (
  	"context"
  	"encoding/json"
  	"fmt"
  	"log"
  	"strings"

  	"github.com/anthropics/anthropic-sdk-go/v2"
  )

  func runTool(name string, input map[string]any) (string, error) {
  	if name == "create_calendar_event" {
  		if attendees, ok := input["attendees"].([]any); ok && len(attendees) > 10 {
  			return "", fmt.Errorf("too many attendees (max 10)")
  		}
  		title, _ := input["title"].(string)
  		return fmt.Sprintf(`{"event_id": "evt_123", "status": "created", "title": %q}`, title), nil
  	}
  	if name == "list_calendar_events" {
  		return `{"events": [{"title": "Existing meeting", "start": "14:00", "end": "15:00"}]}`, nil
  	}
  	return "", fmt.Errorf("unknown tool: %s", name)
  }

  func main() {
  	client := anthropic.NewClient()
  	ctx := context.Background()

  	tools := []anthropic.ToolUnionParam{
  		{OfTool: &anthropic.ToolParam{
  			Name:        "create_calendar_event",
  			Description: anthropic.String("Create a calendar event with attendees and optional recurrence."),
  			InputSchema: anthropic.ToolInputSchemaParam{
  				Properties: map[string]any{
  					"title": map[string]any{"type": "string"},
  					"start": map[string]any{"type": "string", "format": "date-time"},
  					"end":   map[string]any{"type": "string", "format": "date-time"},
  					"attendees": map[string]any{
  						"type":  "array",
  						"items": map[string]any{"type": "string", "format": "email"},
  					},
  					"recurrence": map[string]any{
  						"type": "object",
  						"properties": map[string]any{
  							"frequency": map[string]any{"enum": []string{"daily", "weekly", "monthly"}},
  							"count":     map[string]any{"type": "integer", "minimum": 1},
  						},
  					},
  				},
  				Required: []string{"title", "start", "end"},
  			},
  		}},
  		{OfTool: &anthropic.ToolParam{
  			Name:        "list_calendar_events",
  			Description: anthropic.String("List all calendar events on a given date."),
  			InputSchema: anthropic.ToolInputSchemaParam{
  				Properties: map[string]any{
  					"date": map[string]any{"type": "string", "format": "date"},
  				},
  				Required: []string{"date"},
  			},
  		}},
  	}

  	// Build a request that exceeds the tool's attendee limit so the error path runs.
  	emails := make([]string, 15)
  	for i := range emails {
  		emails[i] = fmt.Sprintf("user%d@example.com", i)
  	}
  	messages := []anthropic.MessageParam{
  		anthropic.NewUserMessage(anthropic.NewTextBlock(
  			"Schedule a one-hour all-hands on Monday, March 30, 2026 at 10am with everyone: " + strings.Join(emails, ", "),
  		)),
  	}

  	response, err := client.Messages.New(ctx, anthropic.MessageNewParams{
  		Model:     anthropic.ModelClaudeOpus5_6,
  		MaxTokens: 1024,
  		Tools:     tools,
  		Messages:  messages,
  	})
  	if err != nil {
  		log.Fatal(err)
  	}

  	for response.StopReason == "tool_use" {
  		var toolResults []anthropic.ContentBlockParamUnion
  		for _, block := range response.Content {
  			if block.Type == "tool_use" {
  				var input map[string]any
  				if err := json.Unmarshal(block.Input, &input); err != nil {
  					log.Fatal(err)
  				}
  				result, toolErr := runTool(block.Name, input)
  				if toolErr != nil {
  					// Signal failure so Claude can retry or ask for clarification.
  					toolResults = append(toolResults, anthropic.NewToolResultBlock(block.ID, toolErr.Error(), true))
  				} else {
  					toolResults = append(toolResults, anthropic.NewToolResultBlock(block.ID, result, false))
  				}
  			}
  		}

  		var assistantContent []anthropic.ContentBlockParamUnion
  		for _, block := range response.Content {
  			assistantContent = append(assistantContent, block.ToParam())
  		}
  		messages = append(messages, anthropic.NewAssistantMessage(assistantContent...))
  		messages = append(messages, anthropic.NewUserMessage(toolResults...))

  		response, err = client.Messages.New(ctx, anthropic.MessageNewParams{
  			Model:     anthropic.ModelClaudeOpus5_6,
  			MaxTokens: 1024,
  			Tools:     tools,
  			Messages:  messages,
  		})
  		if err != nil {
  			log.Fatal(err)
  		}
  	}

  	for _, block := range response.Content {
  		if block.Type == "text" {
  			fmt.Println(block.Text)
  		}
  	}
  }
  ```

  ```java Java
  // Ring 4: Error handling.

  import com.anthropic.client.AnthropicClient;
  import com.anthropic.client.okhttp.AnthropicOkHttpClient;
  import com.anthropic.core.JsonValue;
  import com.anthropic.models.messages.ContentBlock;
  import com.anthropic.models.messages.ContentBlockParam;
  import com.anthropic.models.messages.Message;
  import com.anthropic.models.messages.MessageCreateParams;
  import com.anthropic.models.messages.MessageParam;
  import com.anthropic.models.messages.Model;
  import com.anthropic.models.messages.StopReason;
  import com.anthropic.models.messages.Tool;
  import com.anthropic.models.messages.Tool.InputSchema;
  import com.anthropic.models.messages.ToolResultBlockParam;
  import com.anthropic.models.messages.ToolUseBlock;
  import java.util.ArrayList;
  import java.util.List;
  import java.util.Map;
  import java.util.stream.Collectors;
  import java.util.stream.IntStream;

  String runTool(ToolUseBlock toolUse) {
      // The raw tool input is a JSON object; read fields out of it as a map.
      Map<String, JsonValue> input = (Map<String, JsonValue>) toolUse._input().asObject().get();
      if (toolUse.name().equals("create_calendar_event")) {
          int attendeeCount = input.containsKey("attendees")
              ? ((List<?>) input.get("attendees").asArray().get()).size()
              : 0;
          if (attendeeCount > 10) {
              throw new IllegalArgumentException("Too many attendees (max 10)");
          }
          String title = input.containsKey("title") ? input.get("title").asStringOrThrow() : "";
          return "{\"event_id\": \"evt_123\", \"status\": \"created\", \"title\": \"" + title + "\"}";
      }
      if (toolUse.name().equals("list_calendar_events")) {
          return "{\"events\": [{\"title\": \"Existing meeting\", \"start\": \"14:00\", \"end\": \"15:00\"}]}";
      }
      throw new IllegalArgumentException("Unknown tool: " + toolUse.name());
  }

  void main() {
      AnthropicClient client = AnthropicOkHttpClient.fromEnv();

      Tool calendarTool = Tool.builder()
          .name("create_calendar_event")
          .description("Create a calendar event with attendees and optional recurrence.")
          .inputSchema(InputSchema.builder()
              .properties(JsonValue.from(Map.of(
                  "title", Map.of("type", "string"),
                  "start", Map.of("type", "string", "format", "date-time"),
                  "end", Map.of("type", "string", "format", "date-time"),
                  "attendees", Map.of(
                      "type", "array",
                      "items", Map.of("type", "string", "format", "email")
                  ),
                  "recurrence", Map.of(
                      "type", "object",
                      "properties", Map.of(
                          "frequency", Map.of("enum", List.of("daily", "weekly", "monthly")),
                          "count", Map.of("type", "integer", "minimum", 1)
                      )
                  )
              )))
              .required(List.of("title", "start", "end"))
              .build())
          .build();

      Tool listTool = Tool.builder()
          .name("list_calendar_events")
          .description("List all calendar events on a given date.")
          .inputSchema(InputSchema.builder()
              .properties(JsonValue.from(Map.of(
                  "date", Map.of("type", "string", "format", "date")
              )))
              .required(List.of("date"))
              .build())
          .build();

      // Build a request that exceeds the tool's attendee limit so the error path runs.
      String emails = IntStream.range(0, 15)
          .mapToObj(i -> "user" + i + "@example.com")
          .collect(Collectors.joining(", "));

      List<MessageParam> messages = new ArrayList<>();
      messages.add(MessageParam.ofUser(
          "Schedule a one-hour all-hands on Monday, March 30, 2026 at 10am with everyone: " + emails));

      Message response = client.messages().create(MessageCreateParams.builder()
          .model(Model.CLAUDE_OPUS_5_6)
          .maxTokens(1024L)
          .addTool(calendarTool)
          .addTool(listTool)
          .messages(messages)
          .build());

      while (response.stopReason().isPresent()
              && response.stopReason().get().equals(StopReason.TOOL_USE)) {
          List<ContentBlockParam> toolResults = new ArrayList<>();
          for (ContentBlock block : response.content()) {
              if (block.toolUse().isPresent()) {
                  ToolUseBlock toolUse = block.toolUse().get();
                  ToolResultBlockParam.Builder resultBuilder = ToolResultBlockParam.builder()
                      .toolUseId(toolUse.id());
                  try {
                      resultBuilder.content(runTool(toolUse));
                  } catch (Exception e) {
                      // Signal failure so Claude can retry or ask for clarification.
                      resultBuilder.content(e.getMessage()).isError(true);
                  }
                  toolResults.add(ContentBlockParam.ofToolResult(resultBuilder.build()));
              }
          }

          messages.add(response.toParam());
          messages.add(MessageParam.ofUserOfContentBlockParams(toolResults));

          response = client.messages().create(MessageCreateParams.builder()
              .model(Model.CLAUDE_OPUS_5_6)
              .maxTokens(1024L)
              .addTool(calendarTool)
              .addTool(listTool)
              .messages(messages)
              .build());
      }

      response.content().stream()
          .flatMap(block -> block.text().stream())
          .forEach(textBlock -> IO.println(textBlock.text()));
  }
  ```

  ```php PHP
  <?php

  // Ring 4: Error handling.

  require 'vendor/autoload.php';

  use Anthropic\Client;

  $client = new Client();

  $tools = [
      [
          'name' => 'create_calendar_event',
          'description' => 'Create a calendar event with attendees and optional recurrence.',
          'input_schema' => [
              'type' => 'object',
              'properties' => [
                  'title' => ['type' => 'string'],
                  'start' => ['type' => 'string', 'format' => 'date-time'],
                  'end' => ['type' => 'string', 'format' => 'date-time'],
                  'attendees' => [
                      'type' => 'array',
                      'items' => ['type' => 'string', 'format' => 'email'],
                  ],
                  'recurrence' => [
                      'type' => 'object',
                      'properties' => [
                          'frequency' => ['enum' => ['daily', 'weekly', 'monthly']],
                          'count' => ['type' => 'integer', 'minimum' => 1],
                      ],
                  ],
              ],
              'required' => ['title', 'start', 'end'],
          ],
      ],
      [
          'name' => 'list_calendar_events',
          'description' => 'List all calendar events on a given date.',
          'input_schema' => [
              'type' => 'object',
              'properties' => [
                  'date' => ['type' => 'string', 'format' => 'date'],
              ],
              'required' => ['date'],
          ],
      ],
  ];

  function runTool(string $name, array $input): string
  {
      if ($name === 'create_calendar_event') {
          if (count($input['attendees'] ?? []) > 10) {
              throw new \InvalidArgumentException('Too many attendees (max 10)');
          }

          return json_encode([
              'event_id' => 'evt_123',
              'status' => 'created',
              'title' => $input['title'],
          ]);
      }
      if ($name === 'list_calendar_events') {
          return json_encode([
              'events' => [['title' => 'Existing meeting', 'start' => '14:00', 'end' => '15:00']],
          ]);
      }

      throw new \InvalidArgumentException("Unknown tool: {$name}");
  }

  // Build a request that exceeds the tool's attendee limit so the error path runs.
  $emails = array_map(fn (int $i): string => "user{$i}@example.com", range(0, 14));
  $messages = [
      [
          'role' => 'user',
          'content' => 'Schedule a one-hour all-hands on Monday, March 30, 2026 at 10am with everyone: ' . implode(', ', $emails),
      ],
  ];

  $response = $client->messages->create(
      model: 'claude-opus-5-6',
      maxTokens: 1024,
      tools: $tools,
      messages: $messages,
  );

  while ($response->stopReason === 'tool_use') {
      $toolResults = [];
      foreach ($response->content as $block) {
          if ($block->type === 'tool_use') {
              try {
                  $toolResults[] = [
                      'type' => 'tool_result',
                      'tool_use_id' => $block->id,
                      'content' => runTool($block->name, $block->input),
                  ];
              } catch (\Exception $e) {
                  // Signal failure so Claude can retry or ask for clarification.
                  $toolResults[] = [
                      'type' => 'tool_result',
                      'tool_use_id' => $block->id,
                      'content' => $e->getMessage(),
                      'is_error' => true,
                  ];
              }
          }
      }

      $messages[] = ['role' => 'assistant', 'content' => $response->content];
      $messages[] = ['role' => 'user', 'content' => $toolResults];

      $response = $client->messages->create(
          model: 'claude-opus-5-6',
          maxTokens: 1024,
          tools: $tools,
          messages: $messages,
      );
  }

  foreach ($response->content as $block) {
      if ($block->type === 'text') {
          echo $block->text, "\n";
      }
  }
  ```

  ```ruby Ruby
  # Ring 4: Error handling.

  require "anthropic"

  client = Anthropic::Client.new

  tools = [
    {
      name: "create_calendar_event",
      description: "Create a calendar event with attendees and optional recurrence.",
      input_schema: {
        type: "object",
        properties: {
          title: {type: "string"},
          start: {type: "string", format: "date-time"},
          end: {type: "string", format: "date-time"},
          attendees: {
            type: "array",
            items: {type: "string", format: "email"}
          },
          recurrence: {
            type: "object",
            properties: {
              frequency: {enum: ["daily", "weekly", "monthly"]},
              count: {type: "integer", minimum: 1}
            }
          }
        },
        required: ["title", "start", "end"]
      }
    },
    {
      name: "list_calendar_events",
      description: "List all calendar events on a given date.",
      input_schema: {
        type: "object",
        properties: {
          date: {type: "string", format: "date"}
        },
        required: ["date"]
      }
    }
  ]

  def run_tool(name, input)
    case name
    when "create_calendar_event"
      attendees = input[:attendees]
      raise ArgumentError, "Too many attendees (max 10)" if attendees && attendees.length > 10
      JSON.generate({event_id: "evt_123", status: "created", title: input[:title]})
    when "list_calendar_events"
      JSON.generate({events: [{title: "Existing meeting", start: "14:00", end: "15:00"}]})
    else
      raise ArgumentError, "Unknown tool: #{name}"
    end
  end

  # Build a request that exceeds the tool's attendee limit so the error path runs.
  emails = (0...15).map { |i| "user#{i}@example.com" }
  messages = [
    {
      role: "user",
      content: "Schedule a one-hour all-hands on Monday, March 30, 2026 at 10am with everyone: #{emails.join(", ")}"
    }
  ]

  response = client.messages.create(
    model: Anthropic::Model::CLAUDE_OPUS_5_6,
    max_tokens: 1024,
    tools: tools,
    messages: messages
  )

  while response.stop_reason == :tool_use
    tool_results = response.content.select { |block| block.type == :tool_use }.map do |tool_use|
      begin
        {
          type: "tool_result",
          tool_use_id: tool_use.id,
          content: run_tool(tool_use.name, tool_use.input)
        }
      rescue => e
        # Signal failure so Claude can retry or ask for clarification.
        {
          type: "tool_result",
          tool_use_id: tool_use.id,
          content: e.message,
          is_error: true
        }
      end
    end

    messages << {role: "assistant", content: response.content}
    messages << {role: "user", content: tool_results}

    response = client.messages.create(
      model: Anthropic::Model::CLAUDE_OPUS_5_6,
      max_tokens: 1024,
      tools: tools,
      messages: messages
    )
  end

  response.content.each do |block|
    puts block.text if block.type == :text
  end
  ```

  ```rust Rust
  // Ring 4: Error handling.

  use anthropic::{
      Client,
      types::messages::{MessageCreateParams, MessageParam, Model, StopReason, Tool, ToolUseBlock},
  };
  use anyhow::{bail, ensure};
  use schemars::JsonSchema;
  use serde::Deserialize;
  use serde_json::{Value, json};

  #[derive(Deserialize, JsonSchema)]
  struct CreateCalendarEvent {
      title: String,
      #[schemars(extend("format" = "date-time"))]
      start: String,
      #[schemars(extend("format" = "date-time"))]
      end: String,
      #[serde(default)]
      #[schemars(inner(email))]
      attendees: Vec<String>,
      recurrence: Option<Recurrence>,
  }

  #[derive(Deserialize, JsonSchema)]
  struct Recurrence {
      frequency: Option<Frequency>,
      #[schemars(range(min = 1))]
      count: Option<u32>,
  }

  #[derive(Deserialize, JsonSchema)]
  #[serde(rename_all = "lowercase")]
  enum Frequency {
      Daily,
      Weekly,
      Monthly,
  }

  #[derive(JsonSchema)]
  struct ListCalendarEvents {
      #[schemars(extend("format" = "date"))]
      date: String,
  }

  fn run_tool(call: &ToolUseBlock) -> anyhow::Result<Value> {
      match call.name.as_str() {
          "create_calendar_event" => {
              let CreateCalendarEvent {
                  title, attendees, ..
              } = call.parse_input()?;
              ensure!(attendees.len() <= 10, "Too many attendees (max 10)");
              Ok(json!({ "event_id": "evt_123", "status": "created", "title": title }))
          }
          "list_calendar_events" => Ok(json!({
              "events": [{ "title": "Existing meeting", "start": "14:00", "end": "15:00" }],
          })),
          name => bail!("Unknown tool: {name}"),
      }
  }

  #[tokio::main]
  async fn main() -> anthropic::Result<()> {
      let client = Client::from_env()?;

      let create_event = Tool::for_type::<CreateCalendarEvent>("create_calendar_event")
          .description("Create a calendar event with attendees and optional recurrence.");

      let list_events = Tool::for_type::<ListCalendarEvents>("list_calendar_events")
          .description("List all calendar events on a given date.");

      let everyone = Vec::from_fn(15, |number| format!("user{number}@example.com"));
      let prompt = format!(
          "Schedule a one-hour all-hands on Monday, March 30, 2026 at 10am with everyone: {}",
          everyone.join(", ")
      );
      let question = MessageParam::user(prompt);
      let mut params = MessageCreateParams::builder()
          .model(Model::ClaudeOpus5_6)
          .max_tokens(1024)
          .messages([question])
          .tools([create_event, list_events])
          .build();
      let mut response = client.messages().create(&params).await?;

      while response.stop_reason == Some(StopReason::ToolUse) {
          let tool_results: Vec<_> = response
              .tool_uses()
              .map(|call| match run_tool(call) {
                  Ok(result) => call.result(result),
                  // Signal failure so Claude can retry or ask for clarification.
                  Err(error) => call.error_result(error.to_string()),
              })
              .collect();

          params = params
              .add_message(response)
              .add_message(MessageParam::user(tool_results));
          response = client.messages().create(&params).await?;
      }

      println!("{}", response.text());
      Ok(())
  }
  ```
</CodeGroup>

**What to expect**

```text Output wrap
I tried to schedule the all-hands but the calendar only allows 10 attendees per event. I can split this into two sessions, or you can let me know which 10 people to prioritize.
```

The `is_error` flag is the only difference from a successful result. Claude receives the flag and the error text, and responds accordingly. See [Handle tool calls](https://platform.claude.com/docs/en/agents-and-tools/tool-use/handle-tool-calls) for the full error-handling reference.

## Ring 5: The tool runner SDK abstraction

Rings 2 through 4 wrote the same loop by hand: call the API, check `stop_reason`, run tools, append results, repeat. The tool runner does this for you. Define each tool as a function, pass the list to `client.beta.messages.tool_runner()` (typescript: `client.beta.messages.toolRunner()`; java: `client.beta().messages().toolRunner()`; php: `$client->beta->messages->toolRunner()`; csharp: `client.Beta.Messages.ToolRunner()`; go: `client.Beta.Messages.NewToolRunner()`), and retrieve the final message once the loop completes. Error wrapping, result formatting, and conversation management are handled internally.

The SDK provides a helper that turns an ordinary function into a runnable tool and derives the input schema from its signature; the following example shows the idiomatic form.

<CodeGroup exclude="shell:cURL, shell:CLI">
  <CodeGroupItem language="cURL">
    The tool runner is a helper in the [Anthropic SDK](https://platform.claude.com/docs/en/cli-sdks-libraries/overview). Raw HTTP requests have no equivalent.
  </CodeGroupItem>

  <CodeGroupItem language="CLI">
    The tool runner is a helper in the [Anthropic SDK](https://platform.claude.com/docs/en/cli-sdks-libraries/overview). The `ant` CLI has no equivalent.
  </CodeGroupItem>

  ```python Python
  # Ring 5: The tool runner SDK abstraction.

  import json

  import anthropic
  from anthropic import beta_tool

  client = anthropic.Anthropic()


  @beta_tool
  def create_calendar_event(
      title: str,
      start: str,
      end: str,
      attendees: list[str] | None = None,
      recurrence: dict | None = None,
  ) -> str:
      """Create a calendar event with attendees and optional recurrence.

      Args:
          title: Event title.
          start: Start time in ISO 8601 format.
          end: End time in ISO 8601 format.
          attendees: Email addresses to invite.
          recurrence: Dict with 'frequency' (daily, weekly, monthly) and 'count'.
      """
      if attendees and len(attendees) > 10:
          raise ValueError("Too many attendees (max 10)")
      return json.dumps({"event_id": "evt_123", "status": "created", "title": title})


  @beta_tool
  def list_calendar_events(date: str) -> str:
      """List all calendar events on a given date.

      Args:
          date: Date in YYYY-MM-DD format.
      """
      return json.dumps(
          {"events": [{"title": "Existing meeting", "start": "14:00", "end": "15:00"}]}
      )


  final_message = client.beta.messages.tool_runner(
      model="claude-opus-5-6",
      max_tokens=1024,
      tools=[create_calendar_event, list_calendar_events],
      messages=[
          {
              "role": "user",
              "content": "Check what I have on Monday, March 30, 2026, then schedule a one-hour planning session that day that avoids any conflicts.",
          }
      ],
  ).until_done()

  for block in final_message.content:
      if block.type == "text":
          print(block.text)
  ```

  ```typescript TypeScript
  // Ring 5: The tool runner SDK abstraction.

  import Anthropic from "@anthropic-ai/sdk";
  import { betaZodTool } from "@anthropic-ai/sdk/helpers/beta/zod";
  import { z } from "zod";

  const client = new Anthropic();

  const createCalendarEvent = betaZodTool({
    name: "create_calendar_event",
    description: "Create a calendar event with attendees and optional recurrence.",
    inputSchema: z.object({
      title: z.string(),
      start: z.string().datetime(),
      end: z.string().datetime(),
      attendees: z.array(z.string().email()).optional(),
      recurrence: z
        .object({
          frequency: z.enum(["daily", "weekly", "monthly"]),
          count: z.number().int().min(1)
        })
        .optional()
    }),
    run: async (input) => {
      if (input.attendees && input.attendees.length > 10) {
        throw new Error("Too many attendees (max 10)");
      }
      return JSON.stringify({
        event_id: "evt_123",
        status: "created",
        title: input.title
      });
    }
  });

  const listCalendarEvents = betaZodTool({
    name: "list_calendar_events",
    description: "List all calendar events on a given date.",
    inputSchema: z.object({
      date: z.string().date()
    }),
    run: async () => {
      return JSON.stringify({
        events: [{ title: "Existing meeting", start: "14:00", end: "15:00" }]
      });
    }
  });

  const finalMessage = await client.beta.messages.toolRunner({
    model: "claude-opus-5-6",
    max_tokens: 1024,
    tools: [createCalendarEvent, listCalendarEvents],
    messages: [
      {
        role: "user",
        content:
          "Check what I have on Monday, March 30, 2026, then schedule a one-hour planning session that day that avoids any conflicts."
      }
    ]
  });

  for (const block of finalMessage.content) {
    if (block.type === "text") {
      console.log(block.text);
    }
  }
  ```

  ```csharp C#
  // Ring 5: The tool runner SDK abstraction.

  using System;
  using System.Collections.Generic;
  using System.Text.Json;
  using System.Threading.Tasks;
  using Anthropic;
  using Anthropic.Helpers.Beta;
  using Anthropic.Models.Beta.Messages;
  using MessageCreateParams = Anthropic.Models.Beta.Messages.MessageCreateParams;
  using InputSchema = Anthropic.Models.Beta.Messages.InputSchema;
  using Model = Anthropic.Models.Messages.Model;

  AnthropicClient client = new();

  // Define each tool as a runnable tool: the definition carries the JSON Schema
  // and the Run callback holds the implementation. Throwing an exception sends
  // the message back to Claude as a tool result with is_error set.
  var createCalendarEvent = new BetaRunnableTool
  {
      Name = "create_calendar_event",
      Definition = new BetaTool
      {
          Name = "create_calendar_event",
          Description = "Create a calendar event with attendees and optional recurrence.",
          InputSchema = new InputSchema
          {
              Properties = new Dictionary<string, JsonElement>
              {
                  ["title"] = JsonSerializer.SerializeToElement(new { type = "string", description = "Event title" }),
                  ["start"] = JsonSerializer.SerializeToElement(new { type = "string", description = "Start time in ISO 8601 format" }),
                  ["end"] = JsonSerializer.SerializeToElement(new { type = "string", description = "End time in ISO 8601 format" }),
                  ["attendees"] = JsonSerializer.SerializeToElement(new
                  {
                      type = "array",
                      items = new { type = "string" },
                      description = "Email addresses to invite",
                  }),
                  ["recurrence"] = JsonSerializer.SerializeToElement(new
                  {
                      type = "object",
                      properties = new
                      {
                          frequency = new { @enum = new[] { "daily", "weekly", "monthly" } },
                          count = new { type = "integer", minimum = 1 },
                      },
                  }),
              },
              Required = ["title", "start", "end"],
          },
      },
      Run = (toolUse, _) =>
      {
          if (toolUse.Input.TryGetValue("attendees", out var attendees) && attendees.GetArrayLength() > 10)
          {
              throw new InvalidOperationException("Too many attendees (max 10)");
          }
          var title = toolUse.Input.TryGetValue("title", out var t) ? t.GetString() : "";
          return Task.FromResult<BetaToolResultBlockParamContent>(
              JsonSerializer.Serialize(new { event_id = "evt_123", status = "created", title })
          );
      },
  };

  var listCalendarEvents = new BetaRunnableTool
  {
      Name = "list_calendar_events",
      Definition = new BetaTool
      {
          Name = "list_calendar_events",
          Description = "List all calendar events on a given date.",
          InputSchema = new InputSchema
          {
              Properties = new Dictionary<string, JsonElement>
              {
                  ["date"] = JsonSerializer.SerializeToElement(new { type = "string", description = "Date in YYYY-MM-DD format" }),
              },
              Required = ["date"],
          },
      },
      Run = (toolUse, _) => Task.FromResult<BetaToolResultBlockParamContent>(
          """{"events": [{"title": "Existing meeting", "start": "14:00", "end": "15:00"}]}"""
      ),
  };

  // The runner calls the API, runs requested tools, and feeds results back
  // until Claude produces a final answer.
  var runner = client.Beta.Messages.ToolRunner(
      new MessageCreateParams
      {
          Model = Model.ClaudeOpus5_6,
          MaxTokens = 1024,
          Messages =
          [
              new BetaUserMessageParam
              {
                  Content = "Check what I have on Monday, March 30, 2026, then schedule a one-hour planning session that day that avoids any conflicts.",
              },
          ],
      },
      [createCalendarEvent, listCalendarEvents]
  );

  BetaMessage? finalMessage = null;
  await foreach (var message in runner)
  {
      finalMessage = message;
  }

  foreach (var block in finalMessage!.Content)
  {
      if (block.TryPickText(out var text))
      {
          Console.WriteLine(text.Text);
      }
  }
  ```

  ```go Go
  // Ring 5: The tool runner SDK abstraction.

  package main

  import (
  	"context"
  	"fmt"
  	"log"

  	"github.com/anthropics/anthropic-sdk-go/v2"
  	"github.com/anthropics/anthropic-sdk-go/v2/toolrunner"
  )

  // The input structs define each tool's schema. The tool runner generates the
  // JSON Schema from the struct fields and their jsonschema tags.
  type RecurrenceInput struct {
  	Frequency string `json:"frequency,omitempty" jsonschema:"enum=daily,enum=weekly,enum=monthly,description=How often the event repeats"`
  	Count     int    `json:"count,omitempty" jsonschema:"description=Number of occurrences"`
  }

  type CreateCalendarEventInput struct {
  	Title      string           `json:"title" jsonschema:"required,description=Event title"`
  	Start      string           `json:"start" jsonschema:"required,description=Start time in ISO 8601 format"`
  	End        string           `json:"end" jsonschema:"required,description=End time in ISO 8601 format"`
  	Attendees  []string         `json:"attendees,omitempty" jsonschema:"description=Email addresses to invite"`
  	Recurrence *RecurrenceInput `json:"recurrence,omitempty"`
  }

  type ListCalendarEventsInput struct {
  	Date string `json:"date" jsonschema:"required,description=Date in YYYY-MM-DD format"`
  }

  func main() {
  	client := anthropic.NewClient()
  	ctx := context.Background()

  	// Define each tool as a handler function. Returning an error sends the
  	// message back to Claude as a tool result with is_error set.
  	createCalendarEvent, err := toolrunner.NewBetaToolFromJSONSchema(
  		"create_calendar_event",
  		"Create a calendar event with attendees and optional recurrence.",
  		func(ctx context.Context, input CreateCalendarEventInput) (anthropic.BetaToolResultBlockParamContentUnion, error) {
  			if len(input.Attendees) > 10 {
  				return anthropic.BetaToolResultBlockParamContentUnion{}, fmt.Errorf("too many attendees (max 10)")
  			}
  			return anthropic.BetaToolResultBlockParamContentUnion{
  				OfText: &anthropic.BetaTextBlockParam{
  					Text: fmt.Sprintf(`{"event_id": "evt_123", "status": "created", "title": %q}`, input.Title),
  				},
  			}, nil
  		},
  	)
  	if err != nil {
  		log.Fatal(err)
  	}

  	listCalendarEvents, err := toolrunner.NewBetaToolFromJSONSchema(
  		"list_calendar_events",
  		"List all calendar events on a given date.",
  		func(ctx context.Context, input ListCalendarEventsInput) (anthropic.BetaToolResultBlockParamContentUnion, error) {
  			return anthropic.BetaToolResultBlockParamContentUnion{
  				OfText: &anthropic.BetaTextBlockParam{
  					Text: `{"events": [{"title": "Existing meeting", "start": "14:00", "end": "15:00"}]}`,
  				},
  			}, nil
  		},
  	)
  	if err != nil {
  		log.Fatal(err)
  	}

  	// The runner calls the API, runs requested tools, and feeds results back
  	// until Claude produces a final answer.
  	runner := client.Beta.Messages.NewToolRunner(
  		[]anthropic.BetaTool{createCalendarEvent, listCalendarEvents},
  		anthropic.BetaToolRunnerParams{
  			BetaMessageNewParams: anthropic.BetaMessageNewParams{
  				Model:     anthropic.ModelClaudeOpus5_6,
  				MaxTokens: 1024,
  				Messages: []anthropic.BetaMessageParam{
  					anthropic.NewBetaUserMessage(anthropic.NewBetaTextBlock(
  						"Check what I have on Monday, March 30, 2026, then schedule a one-hour planning session that day that avoids any conflicts.",
  					)),
  				},
  			},
  		},
  	)

  	var finalMessage *anthropic.BetaMessage
  	for message, err := range runner.All(ctx) {
  		if err != nil {
  			log.Fatal(err)
  		}
  		finalMessage = message
  	}

  	for _, block := range finalMessage.Content {
  		if block.Type == "text" {
  			fmt.Println(block.Text)
  		}
  	}
  }
  ```

  ```java Java
  // Ring 5: The tool runner SDK abstraction.

  import com.anthropic.client.AnthropicClient;
  import com.anthropic.client.okhttp.AnthropicOkHttpClient;
  import com.anthropic.helpers.BetaToolRunner;
  import com.anthropic.models.beta.messages.BetaMessage;
  import com.anthropic.models.beta.messages.MessageCreateParams;
  import com.anthropic.models.messages.Model;
  import com.fasterxml.jackson.annotation.JsonClassDescription;
  import com.fasterxml.jackson.annotation.JsonPropertyDescription;
  import io.swagger.v3.oas.annotations.media.Schema;
  import java.util.List;
  import java.util.Optional;
  import java.util.function.Supplier;

  // Define each tool as a class: the fields describe the input schema, and the
  // get() method holds the implementation. Throwing an exception sends the
  // message back to Claude as a tool result with is_error set.
  @JsonClassDescription("Create a calendar event with attendees and optional recurrence.")
  static class CreateCalendarEvent implements Supplier<String> {
      @JsonPropertyDescription("Event title")
      public String title;

      @JsonPropertyDescription("Start time in ISO 8601 format")
      public String start;

      @JsonPropertyDescription("End time in ISO 8601 format")
      public String end;

      @JsonPropertyDescription("Email addresses to invite")
      public List<String> attendees;

      // The schema marks every field as required. Optional lets Claude send null.
      @JsonPropertyDescription("Optional recurrence rule")
      public Optional<Recurrence> recurrence;

      @Override
      public String get() {
          if (attendees != null && attendees.size() > 10) {
              throw new IllegalArgumentException("Too many attendees (max 10)");
          }
          return "{\"event_id\": \"evt_123\", \"status\": \"created\", \"title\": \"" + title + "\"}";
      }
  }

  static class Recurrence {
      // allowableValues becomes the field's enum in the schema.
      @JsonPropertyDescription("How often the event repeats")
      @Schema(allowableValues = {"daily", "weekly", "monthly"})
      public String frequency;

      @JsonPropertyDescription("Number of occurrences")
      public int count;
  }

  @JsonClassDescription("List all calendar events on a given date.")
  static class ListCalendarEvents implements Supplier<String> {
      @JsonPropertyDescription("Date in YYYY-MM-DD format")
      public String date;

      @Override
      public String get() {
          return "{\"events\": [{\"title\": \"Existing meeting\", \"start\": \"14:00\", \"end\": \"15:00\"}]}";
      }
  }

  void main() {
      AnthropicClient client = AnthropicOkHttpClient.fromEnv();

      // The runner calls the API, runs requested tools, and feeds results back
      // until Claude produces a final answer.
      BetaToolRunner runner = client.beta()
          .messages()
          .toolRunner(MessageCreateParams.builder()
              .model(Model.CLAUDE_OPUS_5_6)
              .maxTokens(1024)
              .addUserMessage("Check what I have on Monday, March 30, 2026, then schedule a one-hour planning session that day that avoids any conflicts.")
              .addTool(CreateCalendarEvent.class)
              .addTool(ListCalendarEvents.class)
              .build());

      BetaMessage finalMessage = null;
      for (BetaMessage message : runner) {
          finalMessage = message;
      }

      finalMessage.content().stream()
          .flatMap(block -> block.text().stream())
          .forEach(textBlock -> IO.println(textBlock.text()));
  }
  ```

  ```php PHP
  <?php

  // Ring 5: The tool runner SDK abstraction.

  require 'vendor/autoload.php';

  use Anthropic\Client;
  use Anthropic\Lib\Tools\BetaRunnableTool;
  use Anthropic\Messages\Model;

  $client = new Client();

  // Define each tool as a runnable tool: the definition carries the JSON Schema
  // and the run closure holds the implementation. Throwing an exception sends the
  // message back to Claude as a tool result with is_error set.
  $createCalendarEvent = new BetaRunnableTool(
      definition: [
          'name' => 'create_calendar_event',
          'description' => 'Create a calendar event with attendees and optional recurrence.',
          'input_schema' => [
              'type' => 'object',
              'properties' => [
                  'title' => ['type' => 'string', 'description' => 'Event title'],
                  'start' => ['type' => 'string', 'description' => 'Start time in ISO 8601 format'],
                  'end' => ['type' => 'string', 'description' => 'End time in ISO 8601 format'],
                  'attendees' => [
                      'type' => 'array',
                      'items' => ['type' => 'string'],
                      'description' => 'Email addresses to invite',
                  ],
                  'recurrence' => [
                      'type' => 'object',
                      'properties' => [
                          'frequency' => ['enum' => ['daily', 'weekly', 'monthly']],
                          'count' => ['type' => 'integer', 'minimum' => 1],
                      ],
                  ],
              ],
              'required' => ['title', 'start', 'end'],
          ],
      ],
      run: function (array $input): string {
          if (count($input['attendees'] ?? []) > 10) {
              throw new \InvalidArgumentException('Too many attendees (max 10)');
          }

          return json_encode([
              'event_id' => 'evt_123',
              'status' => 'created',
              'title' => $input['title'],
          ]);
      },
  );

  $listCalendarEvents = new BetaRunnableTool(
      definition: [
          'name' => 'list_calendar_events',
          'description' => 'List all calendar events on a given date.',
          'input_schema' => [
              'type' => 'object',
              'properties' => [
                  'date' => ['type' => 'string', 'description' => 'Date in YYYY-MM-DD format'],
              ],
              'required' => ['date'],
          ],
      ],
      run: fn (array $input): string => json_encode([
          'events' => [['title' => 'Existing meeting', 'start' => '14:00', 'end' => '15:00']],
      ]),
  );

  // The runner calls the API, runs requested tools, and feeds results back
  // until Claude produces a final answer.
  $runner = $client->beta->messages->toolRunner(
      maxTokens: 1024,
      messages: [
          [
              'role' => 'user',
              'content' => 'Check what I have on Monday, March 30, 2026, then schedule a one-hour planning session that day that avoids any conflicts.',
          ],
      ],
      model: Model::CLAUDE_OPUS_5_6,
      tools: [$createCalendarEvent, $listCalendarEvents],
  );

  $finalMessage = null;
  foreach ($runner as $message) {
      $finalMessage = $message;
  }

  foreach ($finalMessage->content as $block) {
      if ($block->type === 'text') {
          echo $block->text, "\n";
      }
  }
  ```

  ```ruby Ruby
  # Ring 5: The tool runner SDK abstraction.

  require "anthropic"

  client = Anthropic::Client.new

  # Define each tool as a class: a typed input model describes the schema, and
  # the call method holds the implementation. Raising an error sends the message
  # back to Claude as a tool result with is_error set.
  class RecurrenceInput < Anthropic::BaseModel
    optional :frequency, Anthropic::InputSchema::EnumOf["daily", "weekly", "monthly"],
             doc: "How often the event repeats"
    optional :count, Integer, doc: "Number of occurrences"
  end

  class CreateCalendarEventInput < Anthropic::BaseModel
    required :title, String, doc: "Event title"
    required :start, String, doc: "Start time in ISO 8601 format"
    required :end, String, doc: "End time in ISO 8601 format"
    optional :attendees, Anthropic::InputSchema::ArrayOf[String], doc: "Email addresses to invite"
    optional :recurrence, RecurrenceInput, doc: "Optional recurrence rule"
  end

  class CreateCalendarEvent < Anthropic::BaseTool
    doc "Create a calendar event with attendees and optional recurrence."
    input_schema CreateCalendarEventInput

    def call(input)
      raise ArgumentError, "Too many attendees (max 10)" if input.attendees && input.attendees.length > 10
      JSON.generate({event_id: "evt_123", status: "created", title: input.title})
    end
  end

  class ListCalendarEventsInput < Anthropic::BaseModel
    required :date, String, doc: "Date in YYYY-MM-DD format"
  end

  class ListCalendarEvents < Anthropic::BaseTool
    doc "List all calendar events on a given date."
    input_schema ListCalendarEventsInput

    def call(input)
      JSON.generate({events: [{title: "Existing meeting", start: "14:00", end: "15:00"}]})
    end
  end

  # The runner calls the API, runs requested tools, and feeds results back
  # until Claude produces a final answer.
  runner = client.beta.messages.tool_runner(
    model: Anthropic::Model::CLAUDE_OPUS_5_6,
    max_tokens: 1024,
    tools: [CreateCalendarEvent.new, ListCalendarEvents.new],
    messages: [
      {
        role: "user",
        content: "Check what I have on Monday, March 30, 2026, then schedule a one-hour planning session that day that avoids any conflicts."
      }
    ]
  )

  final_message = nil
  runner.each_message { |message| final_message = message }

  final_message.content.each do |block|
    puts block.text if block.type == :text
  end
  ```

  <CodeGroupItem language="Rust">
    The Rust SDK doesn’t have a tool runner. Use the loop from [Ring 4: Error handling](https://platform.claude.com/docs/en/agents-and-tools/tool-use/build-a-tool-using-agent#ring-4-error-handling) instead.
  </CodeGroupItem>
</CodeGroup>

**What to expect**

```text Output wrap
I checked your calendar for Monday, March 30 and found an existing meeting from 2pm to 3pm. I've scheduled the planning session for 10am to 11am to avoid the conflict.
```

The output is identical to Ring 3. The difference is in the code: roughly half the lines, no manual loop, and a schema that lives next to the implementation.

## What you built

You started with a single hardcoded tool call and ended with a production-shaped agent that handles multiple tools, parallel calls, and errors, then collapsed all of that into the tool runner. Along the way you saw every piece of the tool-use protocol: `tool_use` blocks, `tool_result` blocks, `tool_use_id` matching, `stop_reason` checking, and `is_error` signaling.

## Next steps

<CardGroup>
  <Card href="https://platform.claude.com/docs/en/agents-and-tools/tool-use/define-tools" title="Define tools">
    Schema specification and best practices.
  </Card>

  <Card href="https://platform.claude.com/docs/en/agents-and-tools/tool-use/tool-runner" title="Tool runner">
    The full SDK abstraction reference.
  </Card>

  <Card href="https://platform.claude.com/docs/en/agents-and-tools/tool-use/troubleshooting-tool-use" title="Troubleshooting">
    Fix common tool-use errors.
  </Card>
</CardGroup>