---
title: Web fetch tool
url: https://platform.claude.com/docs/en/agents-and-tools/tool-use/web-fetch-tool
description: Fetch and read content from specific URLs to augment Claude's context with live web content.
featureMetadata:
  status: stable
  zdr:
    eligibility: eligible
    note: 'Restrictions apply to [Covered Models](https://platform.claude.com/docs/en/manage-claude/api-and-data-retention#model-specific-data-retention-requirements). `web_fetch_20260209` and later versions are not eligible for Legacy ZDR or EFS ZDR by default because they use dynamic filtering. To turn off dynamic filtering, set `"allowed_callers": ["direct"]` on the tool. Fetched web content returned in the API response. Website publishers might retain request data (such as fetched URLs and request metadata) according to their own policies.'
  supportedModels:
    - claude-fable-5-2
    - claude-mythos-5-2
    - claude-fable-5-1
    - claude-mythos-5-1
    - claude-fable-5
    - claude-mythos-5
    - claude-mythos-preview
    - claude-opus-5-6
    - claude-opus-5-5
    - claude-opus-5
    - claude-sonnet-5-6
    - claude-sonnet-5-5
    - claude-sonnet-5
    - claude-haiku-5-5
    - claude-haiku-4-5-20251001
    - claude-opus-4-8
    - claude-opus-4-7
    - claude-opus-4-6
    - claude-sonnet-4-6
    - claude-opus-4-5-20251101
  supportedPlatforms:
    Claude API: stable
    Claude Platform on AWS: stable
    Claude Models on Google Cloud (Anthropic managed): stable
    Microsoft Foundry:
      availability: stable
      note: "Deployments hosted on Azure support only `web_fetch_20250910`: no dynamic filtering, response inclusion or cache bypass."
---

**API support**: Usage differs by product.

* **Messages API**: Add a `web_fetch` tool to the request’s `tools`.
* **Managed Agents**: On by default in the agent toolset, without `max_uses`, `citations` or `cache_control`.

The web fetch tool allows Claude to retrieve full content from specified webpages and PDF documents.

The latest web fetch tool version (`web_fetch_20260318`) supports **dynamic filtering**: Claude can write and run code to filter fetched content before it reaches the context window, keeping only relevant information and discarding the rest. This reduces token consumption while maintaining response quality. Dynamic filtering is available with Claude 4.6 and later models and [Claude Mythos Preview](https://anthropic.com/glasswing). `web_fetch_20260318` also adds [response inclusion](https://platform.claude.com/docs/en/agents-and-tools/tool-use/web-fetch-tool#response-inclusion) control for agentic workflows. The other versions (`web_fetch_20260309` for dynamic filtering and [cache bypass](https://platform.claude.com/docs/en/agents-and-tools/tool-use/web-fetch-tool#cache-bypass), `web_fetch_20260209` for dynamic filtering only, `web_fetch_20250910` for basic fetch) are available.

Web fetch (with and without dynamic filtering) is available on the Claude API, [Claude Platform on AWS](https://platform.claude.com/docs/en/build-with-claude/claude-platform-on-aws), [Claude Models on Google Cloud (Anthropic managed)](https://platform.claude.com/docs/en/build-with-claude/claude-models-on-google-cloud/anthropic-managed), and [Microsoft Foundry](https://platform.claude.com/docs/en/build-with-claude/claude-in-microsoft-foundry). On Microsoft Foundry, deployments [hosted on Azure](https://platform.claude.com/docs/en/build-with-claude/claude-in-microsoft-foundry#additional-features-not-supported-when-hosted-on-azure) support only the basic web fetch tool (`web_fetch_20250910`, without dynamic filtering). Deployments hosted on Anthropic support all versions.

<Note>
  For [Claude Mythos Preview](https://anthropic.com/glasswing), web fetch is available on the Claude API and Microsoft Foundry.
</Note>

<Note>
  Use the [feedback form](https://forms.gle/NhWcgmkcvPCMmPE86) to provide feedback on the quality of the model responses, the API itself, or the quality of the documentation.
</Note>

For Zero Data Retention eligibility and the `allowed_callers` workaround, see [Server tools](https://platform.claude.com/docs/en/agents-and-tools/tool-use/server-tools#zdr-and-allowed-callers).

<Warning>
  Enabling the web fetch tool in environments where Claude processes untrusted input alongside sensitive data poses data exfiltration risks. Only use this tool in trusted environments or when handling non-sensitive data.

  To minimize exfiltration risks, Claude cannot fetch URLs that appear only in its own output. Claude can only fetch URLs that have previously appeared in the conversation: URLs in user messages, URLs in client-side tool results, and URLs from previous web search or web fetch results (see [URL validation](https://platform.claude.com/docs/en/agents-and-tools/tool-use/web-fetch-tool#url-validation)). Claude also cannot fetch a URL that appears to contain a credential, such as an API key or a password, unless that credential appears in the system prompt or in the text of a user message.

  However, there is still residual risk that you should carefully consider when using this tool.

  If data exfiltration is a concern, consider:

  * Disabling the web fetch tool entirely
  * Using the [`max_uses`](https://platform.claude.com/docs/en/agents-and-tools/tool-use/web-fetch-tool#max-uses) parameter to limit the number of fetches in a turn
  * Using the `allowed_domains` parameter to restrict to known safe domains
  * Using the `url_sources` parameter to stop client-side tool results from counting as a source (see [URL sources](https://platform.claude.com/docs/en/agents-and-tools/tool-use/web-fetch-tool#url-sources))

  With [Resumable Messages](https://platform.claude.com/docs/en/build-with-claude/resumption), which are in beta, a turn that you resume with a resumption token can exceed [`max_uses`](https://platform.claude.com/docs/en/agents-and-tools/tool-use/web-fetch-tool#max-uses).
</Warning>

For model support, see the [Tool reference](https://platform.claude.com/docs/en/agents-and-tools/tool-use/tool-reference).

## How web fetch works

Web fetch is a [server tool](https://platform.claude.com/docs/en/agents-and-tools/tool-use/server-tools): the API fetches the content during the request and inserts the results into the conversation. You don’t run anything or return a `tool_result`. The exception is when Claude calls web fetch and one of your client tools in the same group of parallel tool calls: the API returns the response with `stop_reason: "tool_use"` before that fetch has run, then runs the fetch when you send back the client `tool_result` blocks. See [Mixing server tools and client tools in one turn](https://platform.claude.com/docs/en/agents-and-tools/tool-use/server-tools#mixing-server-tools-and-client-tools-in-one-turn).

When you add the web fetch tool to your API request:

1. Claude determines when to fetch content based on the prompt and available URLs.
2. The API retrieves the full text content from the specified URL.
3. For PDFs, the API returns the content as base64-encoded data and processes it like a directly attached PDF document.
4. Claude analyzes the fetched content and provides a response with optional citations.

<Note>
  The web fetch tool currently does not support websites dynamically rendered with JavaScript. For pages that need a real browser (JavaScript rendering, clicking, or filling forms), consider the [browser use tool](https://platform.claude.com/docs/en/agents-and-tools/tool-use/browser-use-tool), a client tool where your application drives the browser and returns page text or screenshots to Claude as tool results.
</Note>

### When Claude fetches

Claude fetches when the request points at a specific page or document:

* A URL is provided in the conversation (or a previous tool result)
* The user names a specific resource (a particular article, README, pricing page, or documentation section) without a URL, and the [web search tool](https://platform.claude.com/docs/en/agents-and-tools/tool-use/web-search-tool) is also enabled so Claude can locate it first (see [Combined search and fetch](https://platform.claude.com/docs/en/agents-and-tools/tool-use/web-fetch-tool#combined-search-and-fetch))

Claude does **not** fetch for general-knowledge or open-ended questions that don’t reference a specific page. “Summarize this article: `<url>`” triggers a fetch. “What are best practices for REST API design?” is answered directly.

### Dynamic filtering

Fetching full webpages and PDFs can quickly consume tokens, especially when only specific information is needed from large documents. With `web_fetch_20260209` or later, Claude can write and run code to filter the fetched content before loading it into context.

This dynamic filtering is particularly useful for:

* Extracting specific sections from long documents
* Processing structured data from webpages
* Filtering relevant information from PDFs
* Reducing token costs when working with large documents

<Note>
  Dynamic filtering runs on the [code execution tool](https://platform.claude.com/docs/en/agents-and-tools/tool-use/code-execution-tool), which the API enables automatically for the request. You don’t need to add the code execution tool to the `tools` array.
</Note>

To enable dynamic filtering, use `web_fetch_20260209` or any later version. The following examples use `web_fetch_20260318`:

<CodeGroup>
  ```bash cURL
  curl https://api.anthropic.com/v1/messages \
    -H "x-api-key: $ANTHROPIC_API_KEY" \
    -H "anthropic-version: 2026-10-21" \
    -H "content-type: application/json" \
    -d '{
      "model": "claude-opus-5-6",
      "max_tokens": 4096,
      "messages": [
        {
          "role": "user",
          "content": "Fetch the content at https://example.com/research-paper and extract the key findings."
        }
      ],
      "tools": [{
        "type": "web_fetch_20260318",
        "name": "web_fetch"
      }]
    }'
  ```

  ```bash CLI
  ant messages create \
    --model claude-opus-5-6 \
    --max-tokens 4096 \
    --message '{role: user, content: "Fetch the content at https://example.com/research-paper and extract the key findings."}' \
    --tool '{type: web_fetch_20260318, name: web_fetch}'
  ```

  ```python Python
  client = anthropic.Anthropic()

  response = client.messages.create(
      model="claude-opus-5-6",
      max_tokens=4096,
      messages=[
          {
              "role": "user",
              "content": "Fetch the content at https://example.com/research-paper and extract the key findings.",
          }
      ],
      tools=[{"type": "web_fetch_20260318", "name": "web_fetch"}],
  )
  print(response)
  ```

  ```typescript TypeScript
  const client = new Anthropic();

  const response = await client.messages.create({
    model: "claude-opus-5-6",
    max_tokens: 4096,
    messages: [
      {
        role: "user",
        content:
          "Fetch the content at https://example.com/research-paper and extract the key findings."
      }
    ],
    tools: [{ type: "web_fetch_20260318", name: "web_fetch" }]
  });

  console.log(response);
  ```

  ```csharp C#
  AnthropicClient client = new();

  var parameters = new MessageCreateParams
  {
      Model = Model.ClaudeOpus5_6,
      MaxTokens = 4096,
      Messages = [new UserMessageParam { Content = "Fetch the content at https://example.com/research-paper and extract the key findings." }],
      Tools = [new ToolUnion(new WebFetchTool20260318())]
  };

  var message = await client.Messages.Create(parameters);
  Console.WriteLine(message);
  ```

  ```go Go
  client := anthropic.NewClient()

  response, err := client.Messages.New(context.TODO(), anthropic.MessageNewParams{
  	Model:     anthropic.ModelClaudeOpus5_6,
  	MaxTokens: 4096,
  	Messages: []anthropic.MessageParam{
  		anthropic.NewUserMessage(anthropic.NewTextBlock("Fetch the content at https://example.com/research-paper and extract the key findings.")),
  	},
  	Tools: []anthropic.ToolUnionParam{
  		{OfWebFetchTool20260318: &anthropic.WebFetchTool20260318Param{}},
  	},
  })
  if err != nil {
  	log.Fatal(err)
  }
  fmt.Println(response.RawJSON())
  ```

  ```java Java
  import com.anthropic.models.messages.WebFetchTool20260318;

  void main() {
      AnthropicClient client = AnthropicOkHttpClient.fromEnv();

      MessageCreateParams params = MessageCreateParams.builder()
          .model(Model.CLAUDE_OPUS_5_6)
          .maxTokens(4096L)
          .addUserMessage("Fetch the content at https://example.com/research-paper and extract the key findings.")
          .addTool(WebFetchTool20260318.builder().build())
          .build();

      Message response = client.messages().create(params);
      IO.println(response);
  }
  ```

  ```php PHP
  $client = new Client();

  $message = $client->messages->create(
      maxTokens: 4096,
      messages: [
          ['role' => 'user', 'content' => 'Fetch the content at https://example.com/research-paper and extract the key findings.']
      ],
      model: Model::CLAUDE_OPUS_5_6,
      tools: [[
          'type' => 'web_fetch_20260318',
          'name' => 'web_fetch',
      ]],
  );
  echo $message;
  ```

  ```ruby Ruby
  client = Anthropic::Client.new

  message = client.messages.create(
    model: Anthropic::Model::CLAUDE_OPUS_5_6,
    max_tokens: 4096,
    messages: [
      { role: "user", content: "Fetch the content at https://example.com/research-paper and extract the key findings." }
    ],
    tools: [{
      type: "web_fetch_20260318",
      name: "web_fetch"
    }]
  )
  puts message
  ```

  ```rust Rust
  let client = Client::from_env()?;

  let question = MessageParam::user(
      "Fetch the content at https://example.com/research-paper and extract the key findings.",
  );
  let params = MessageCreateParams::builder()
      .model(Model::ClaudeOpus5_6)
      .max_tokens(4096)
      .messages([question])
      .add_tool(WebFetchTool20260318::new())
      .build();
  let response = client.messages().create(params).await?;
  println!("{response:#?}");
  ```
</CodeGroup>

## How to use web fetch

<Note>
  An organization admin can turn off web fetch for your organization on the [**Capabilities**](https://platform.claude.com/settings/capabilities) page of the Claude Console. With web fetch off, a Messages API request that includes the tool fails with a 400 `invalid_request_error` that says web fetch is not enabled. With web fetch on, the admin can also set allowed or blocked domains for web fetch on the same page. For how those lists apply to a request, see [Domain filtering](https://platform.claude.com/docs/en/agents-and-tools/tool-use/server-tools#domain-filtering).
</Note>

For how your organization’s web fetch settings apply in Claude Managed Agents sessions, see [Restrict web search and web fetch domains](https://platform.claude.com/docs/en/managed-agents/tools-web-restrictions).

Provide the web fetch tool in your API request:

<CodeGroup>
  ```bash cURL
  curl https://api.anthropic.com/v1/messages \
    -H "x-api-key: $ANTHROPIC_API_KEY" \
    -H "anthropic-version: 2026-10-21" \
    -H "content-type: application/json" \
    -d '{
      "model": "claude-opus-5-6",
      "max_tokens": 4096,
      "messages": [
        {
          "role": "user",
          "content": "Please analyze the content at https://example.com/article"
        }
      ],
      "tools": [{
        "type": "web_fetch_20250910",
        "name": "web_fetch",
        "max_uses": 5
      }]
    }'
  ```

  ```bash CLI
  ant messages create \
    --model claude-opus-5-6 \
    --max-tokens 4096 \
    --message '{role: user, content: "Please analyze the content at https://example.com/article"}' \
    --tool '{type: web_fetch_20250910, name: web_fetch, max_uses: 5}'
  ```

  ```python Python
  client = anthropic.Anthropic()

  response = client.messages.create(
      model="claude-opus-5-6",
      max_tokens=4096,
      messages=[
          {
              "role": "user",
              "content": "Please analyze the content at https://example.com/article",
          }
      ],
      tools=[{"type": "web_fetch_20250910", "name": "web_fetch", "max_uses": 5}],
  )
  print(response)
  ```

  ```typescript TypeScript
  const client = new Anthropic();

  const response = await client.messages.create({
    model: "claude-opus-5-6",
    max_tokens: 4096,
    messages: [
      {
        role: "user",
        content: "Please analyze the content at https://example.com/article"
      }
    ],
    tools: [
      {
        type: "web_fetch_20250910",
        name: "web_fetch",
        max_uses: 5
      }
    ]
  });

  console.log(response);
  ```

  ```csharp C#
  AnthropicClient client = new();

  var parameters = new MessageCreateParams
  {
      Model = Model.ClaudeOpus5_6,
      MaxTokens = 4096,
      Messages = [new UserMessageParam { Content = "Please analyze the content at https://example.com/article" }],
      Tools = [new ToolUnion(new WebFetchTool20250910() { MaxUses = 5 })]
  };

  var message = await client.Messages.Create(parameters);
  Console.WriteLine(message);
  ```

  ```go Go
  client := anthropic.NewClient()

  response, err := client.Messages.New(context.TODO(), anthropic.MessageNewParams{
  	Model:     anthropic.ModelClaudeOpus5_6,
  	MaxTokens: 4096,
  	Messages: []anthropic.MessageParam{
  		anthropic.NewUserMessage(anthropic.NewTextBlock("Please analyze the content at https://example.com/article")),
  	},
  	Tools: []anthropic.ToolUnionParam{
  		{OfWebFetchTool20250910: &anthropic.WebFetchTool20250910Param{
  			MaxUses: anthropic.Int(5),
  		}},
  	},
  })
  if err != nil {
  	log.Fatal(err)
  }
  fmt.Println(response.RawJSON())
  ```

  ```java Java
  import com.anthropic.models.messages.WebFetchTool20250910;

  void main() {
      AnthropicClient client = AnthropicOkHttpClient.fromEnv();

      MessageCreateParams params = MessageCreateParams.builder()
          .model(Model.CLAUDE_OPUS_5_6)
          .maxTokens(4096L)
          .addUserMessage("Please analyze the content at https://example.com/article")
          .addTool(WebFetchTool20250910.builder()
              .maxUses(5L)
              .build())
          .build();

      Message response = client.messages().create(params);
      IO.println(response);
  }
  ```

  ```php PHP
  $client = new Client();

  $message = $client->messages->create(
      maxTokens: 4096,
      messages: [
          ['role' => 'user', 'content' => 'Please analyze the content at https://example.com/article']
      ],
      model: Model::CLAUDE_OPUS_5_6,
      tools: [[
          'type' => 'web_fetch_20250910',
          'name' => 'web_fetch',
          'max_uses' => 5,
      ]],
  );
  echo $message;
  ```

  ```ruby Ruby
  client = Anthropic::Client.new

  message = client.messages.create(
    model: Anthropic::Model::CLAUDE_OPUS_5_6,
    max_tokens: 4096,
    messages: [
      { role: "user", content: "Please analyze the content at https://example.com/article" }
    ],
    tools: [{
      type: "web_fetch_20250910",
      name: "web_fetch",
      max_uses: 5
    }]
  )
  puts message
  ```

  ```rust Rust
  let client = Client::from_env()?;

  let question = MessageParam::user("Please analyze the content at https://example.com/article");
  let params = MessageCreateParams::builder()
      .model(Model::ClaudeOpus5_6)
      .max_tokens(4096)
      .messages([question])
      .add_tool(WebFetchTool20250910::new().max_uses(5))
      .build();
  let response = client.messages().create(params).await?;
  println!("{response:#?}");
  ```
</CodeGroup>

## Tool definition

The web fetch tool supports the following parameters:

```json JSON
{
  "type": "web_fetch_20250910",
  "name": "web_fetch",

  // Optional: Limit the number of fetches
  "max_uses": 10,

  // Optional: Only fetch from these domains
  "allowed_domains": ["example.com", "docs.example.com"],

  // Optional: Never fetch from these domains (cannot be combined with allowed_domains)
  "blocked_domains": ["private.example.com"],

  // Optional: Don't fetch URLs that appear only in client-side tool results
  "url_sources": {
    "client_tool_results": { "type": "none" }
  },

  // Optional: Enable citations for fetched content
  "citations": {
    "enabled": true
  },

  // Optional: Maximum content length in tokens
  "max_content_tokens": 100000
}
```

Later tool versions add two more optional parameters: `use_cache` requires `web_fetch_20260309` or later (see [Cache bypass](https://platform.claude.com/docs/en/agents-and-tools/tool-use/web-fetch-tool#cache-bypass)), and `response_inclusion` requires `web_fetch_20260318` or later (see [Response inclusion](https://platform.claude.com/docs/en/agents-and-tools/tool-use/web-fetch-tool#response-inclusion)).

### Max uses

The `max_uses` parameter limits the number of web fetches in a single turn. Failed fetches count against the limit. If Claude calls web fetch directly more times than allowed, the `web_fetch_tool_result` is an error with the `max_uses_exceeded` error code. If Claude calls web fetch from code execution more times than allowed, the code execution run ends with an error. There is no default limit.

A turn can span several requests. A request continues a turn when it resumes after [`pause_turn`](https://platform.claude.com/docs/en/agents-and-tools/tool-use/server-tools#the-server-side-loop-and-pause-turn) or when its last message contains only `tool_result` blocks. Fetches from earlier requests in that turn count against the limit, unless Claude ran them from code execution through [dynamic filtering](https://platform.claude.com/docs/en/agents-and-tools/tool-use/web-fetch-tool#dynamic-filtering).

If you resume a turn with a resumption token, `max_uses` applies to each request, not to the whole turn. The turn can then make more than `max_uses` calls. For Resumable Messages, which are in beta, see [Controlling spend](https://platform.claude.com/docs/en/build-with-claude/resumption-pricing#controlling-spend) in Resumable Messages pricing.

### Domain filtering

For domain filtering with `allowed_domains` and `blocked_domains`, see [Server tools](https://platform.claude.com/docs/en/agents-and-tools/tool-use/server-tools#domain-filtering).

On [Claude Managed Agents](https://platform.claude.com/docs/en/managed-agents/overview), set these fields on the `web_fetch` entry of the agent toolset; see [Restrict web search and web fetch domains](https://platform.claude.com/docs/en/managed-agents/tools-web-restrictions).

### Content limits

The `max_content_tokens` parameter limits the amount of content included in the context. If the fetched content exceeds this limit, the tool truncates it. This helps control token usage when fetching large documents. The limit is approximate: the actual number of input tokens used can vary by a small amount. The limit applies to text content, not to binary content such as PDFs.

If a fetched PDF would make the request exceed the [PDF page or size limits](https://platform.claude.com/docs/en/build-with-claude/pdf-support#check-pdf-requirements), the `web_fetch_tool_result` is an error with the `content_too_large` error code. PDFs and images already in the conversation count toward those limits, so removing them can let the fetch succeed.

A fetch can also return content that isn’t text, HTML, or PDF, such as a ZIP file. If the API estimates that this content won’t fit in the remaining [context window](https://platform.claude.com/docs/en/build-with-claude/context-windows), the result can be a `content_too_large` error. This check doesn’t apply to fetches from [dynamic filtering](https://platform.claude.com/docs/en/agents-and-tools/tool-use/web-fetch-tool#dynamic-filtering).

On Claude Managed Agents, the `web_fetch` entry of the agent toolset also accepts `max_content_tokens`; see the [web tool settings](https://platform.claude.com/docs/en/managed-agents/tools-web-restrictions#settings).

### Cache bypass

<Note>
  Requires `web_fetch_20260309` or later (including `web_fetch_20260318`).
</Note>

The `use_cache` parameter controls whether cached content may be returned. Set `"use_cache": false` to bypass the cache and fetch fresh content. The default is `true`. Only disable caching when the user explicitly requests fresh content or when fetching rapidly changing sources, because bypassing the cache increases latency.

```json
{
  "tools": [
    {
      "type": "web_fetch_20260309",
      "name": "web_fetch",
      "use_cache": false
    }
  ]
}
```

### Response inclusion

<Note>
  Requires `web_fetch_20260318` or later.
</Note>

The `response_inclusion` parameter controls how fetch result blocks appear in the API response when a completed [code execution](https://platform.claude.com/docs/en/agents-and-tools/tool-use/code-execution-tool) call in the same response consumed the result. Set `"response_inclusion": "excluded"` to drop those nested `server_tool_use` and result block pairs entirely from the response, for agentic workflows that don’t need the raw page content. Token usage is unaffected, because Claude reads the code’s output rather than these blocks. The default is `"full"`. The API always returns results from direct calls, or from code execution calls that paused before completing, in full so that you can send them back in the next request.

```json
{
  "tools": [
    {
      "type": "web_fetch_20260318",
      "name": "web_fetch",
      "response_inclusion": "excluded"
    }
  ]
}
```

### Citations

Unlike web search, where citations are always enabled, citations are optional for web fetch and disabled by default. Set `"citations": {"enabled": true}` to allow Claude to cite specific passages from fetched documents.

<Note>
  When displaying API outputs directly to end users, include citations to the original source. If you are making modifications to API outputs, including by reprocessing or combining them with your own material before displaying them to end users, display citations as appropriate based on consultation with your legal team.
</Note>

## Response

Here’s an example response structure:

```json Output
{
  "role": "assistant",
  "content": [
    // 1. Claude's decision to fetch
    {
      "type": "text",
      "text": "I'll fetch the content from the article to analyze it."
    },
    // 2. The fetch request
    {
      "type": "server_tool_use",
      "id": "srvtoolu_01234567890abcdef",
      "name": "web_fetch",
      "input": {
        "url": "https://example.com/article"
      }
    },
    // 3. Fetch results
    {
      "type": "web_fetch_tool_result",
      "tool_use_id": "srvtoolu_01234567890abcdef",
      "content": {
        "type": "web_fetch_result",
        "url": "https://example.com/article",
        "content": {
          "type": "document",
          "source": {
            "type": "text",
            "media_type": "text/plain",
            "data": "Full text content of the article..."
          },
          "title": "Article Title",
          "citations": { "enabled": true }
        },
        "retrieved_at": "2025-08-25T10:30:00Z"
      }
    },
    // 4. Claude's analysis with citations (if enabled)
    {
      "text": "Based on the article, ",
      "type": "text"
    },
    {
      "text": "the main argument presented is that artificial intelligence will transform healthcare",
      "type": "text",
      "citations": [
        {
          "type": "char_location",
          "document_index": 0,
          "document_title": "Article Title",
          "start_char_index": 1234,
          "end_char_index": 1456,
          "cited_text": "Artificial intelligence is poised to revolutionize healthcare delivery..."
        }
      ]
    }
  ],
  "id": "msg_a930390d3a",
  "usage": {
    "input_tokens": 25039,
    "output_tokens": 931,
    "server_tool_use": {
      "web_fetch_requests": 1
    }
  },
  "stop_reason": "end_turn"
}
```

### Fetch results

Fetch results include:

* `url`: The URL that was fetched
* `content`: A document block containing the fetched content
* `retrieved_at`: Timestamp when the content was retrieved

<Note>
  The web fetch tool caches results to improve performance and reduce redundant requests. The content returned might not always reflect the latest version available at the URL. The cache behavior is managed automatically and may change over time to optimize for different content types and usage patterns. To fetch fresh content, set `"use_cache": false` (see [Cache bypass](https://platform.claude.com/docs/en/agents-and-tools/tool-use/web-fetch-tool#cache-bypass)).
</Note>

For PDF documents, content is returned as base64-encoded data:

```json Output
{
  "type": "web_fetch_tool_result",
  "tool_use_id": "srvtoolu_02",
  "content": {
    "type": "web_fetch_result",
    "url": "https://example.com/paper.pdf",
    "content": {
      "type": "document",
      "source": {
        "type": "base64",
        "media_type": "application/pdf",
        "data": "JVBERi0xLjQKJcOkw7zDtsOfCjIgMCBvYmo..."
      },
      "citations": { "enabled": true }
    },
    "retrieved_at": "2025-08-25T10:30:02Z"
  }
}
```

### Errors

When the web fetch tool encounters an error, the Claude API returns a 200 (success) response with the error represented in the response body. Claude receives the error result and continues the turn. For example:

```json Output
{
  "type": "web_fetch_tool_result",
  "tool_use_id": "srvtoolu_a93jad",
  "content": {
    "type": "web_fetch_tool_result_error",
    "error_code": "url_not_accessible"
  }
}
```

These are the possible error codes:

* `invalid_tool_input`: Invalid tool input, such as a malformed URL or a non-HTTP(S) scheme
* `url_too_long`: URL exceeds maximum length (250 characters)
* `url_not_allowed`: URL blocked by domain filtering rules (including your organization’s settings) or by Anthropic-side restrictions, such as private addresses, `robots.txt`, and URLs that appear to contain a credential you did not provide
* `url_not_in_prior_context`: URL did not appear earlier in the conversation, or appeared only in sources that `url_sources` excludes (see [URL validation](https://platform.claude.com/docs/en/agents-and-tools/tool-use/web-fetch-tool#url-validation))
* `url_not_accessible`: Failed to fetch content (HTTP error)
* `too_many_requests`: Rate limit exceeded
* `unsupported_content_type`: Content type not supported (text, HTML, and PDF are supported, and this set can expand without notice, so don’t rely on this error to block other types)
* `content_too_large`: Fetched PDF would make the request exceed the PDF page or size limits, or content that isn’t text, HTML, or PDF doesn’t fit in the context window (see [Content limits](https://platform.claude.com/docs/en/agents-and-tools/tool-use/web-fetch-tool#content-limits))
* `max_uses_exceeded`: Maximum web fetch tool uses exceeded
* `unavailable`: An internal error occurred

## URL validation

For security reasons, the web fetch tool can only fetch URLs that have previously appeared in the conversation context. This includes:

* URLs in user messages
* URLs in client-side tool results
* URLs from previous web search or web fetch results

The tool cannot fetch URLs that appear only in Claude’s own output or only in the system prompt. To make a URL from the system prompt fetchable, also include it in a user message. Results of other server-side tools, such as [code execution](https://platform.claude.com/docs/en/agents-and-tools/tool-use/code-execution-tool), the [MCP connector](https://platform.claude.com/docs/en/agents-and-tools/mcp-connector), or [tool search](https://platform.claude.com/docs/en/agents-and-tools/tool-use/tool-search-tool), are not an allowed source either. By default, client-side tool results are an allowed source even when they echo text that Claude produced (for example, a command that prints its input, or an error message that quotes it).

The tool also refuses a URL that appears to contain a credential, such as an API key or a password, unless that credential appears in the system prompt or in the text of a user message. A credential that appears only in a tool result does not count. The result is a `url_not_allowed` error. To fetch such a URL, include it in a user message.

### URL sources

<Note>
  Works with `web_fetch_20250910`, `web_fetch_20260209`, `web_fetch_20260309`, and `web_fetch_20260318`.
</Note>

The optional `url_sources` parameter lets you turn off any of the three allowed sources, or limit tool results to certain tools. It has one key for each source, and every key defaults to `{"type": "all"}`:

* `user_input`: URLs in user messages. Its `type` is `"all"` or `"none"`.
* `client_tool_results`: URLs in client-side tool results. Its `type` is `"all"`, `"none"`, or an `"only"` or `"except"` filter that names tools, as in the following example.
* `server_tool_results`: URLs from previous web search or web fetch results. It takes the same values, and its filters name `web_search` or `web_fetch`.

For example, a tool that runs code Claude wrote returns whatever that code prints, including any URL Claude put in it. To stop that tool’s results from counting as a source, name it in an `"except"` filter:

```json
{
  "tools": [
    {
      "type": "web_fetch_20260318",
      "name": "web_fetch",
      "url_sources": {
        "client_tool_results": {
          "type": "except",
          "tools": [{ "type": "tool_reference", "name": "run_code" }]
        }
      }
    },
    {
      "name": "run_code",
      "description": "Run Python code and return its output",
      "input_schema": {
        "type": "object",
        "properties": { "code": { "type": "string" } },
        "required": ["code"]
      }
    }
  ]
}
```

A filter lists tools as `tool_reference` objects. Each name must match a tool in the request’s `tools` array: a client tool for `client_tool_results`, or a server tool for `server_tool_results`. Otherwise, the request fails with an error. Under `"except"`, a tool you add to `tools` later counts as a source. Under `"only"`, it doesn’t.

Client-side tools other than `run_code` can also return text Claude wrote, for example in an error message that quotes it. To exclude all client-side tool results, set `client_tool_results` to `{"type": "none"}`.

If a URL appeared only in sources that `url_sources` excludes, fetching it returns the `url_not_in_prior_context` error.

## Combined search and fetch

When both the web search and web fetch tools are enabled, and the user names a specific page or document without providing a URL (for example, “read the README from the anthropics/anthropic-sdk-python repository”), Claude uses web search to locate it, then fetches the result. The following example asks for a search and an analysis in one request:

<CodeGroup>
  ```bash cURL
  curl https://api.anthropic.com/v1/messages \
    -H "x-api-key: $ANTHROPIC_API_KEY" \
    -H "anthropic-version: 2026-10-21" \
    -H "content-type: application/json" \
    -d '{
      "model": "claude-opus-5-6",
      "max_tokens": 4096,
      "messages": [
        {
          "role": "user",
          "content": "Find recent articles about quantum computing and analyze the most relevant one in detail"
        }
      ],
      "tools": [
        {
          "type": "web_search_20250305",
          "name": "web_search",
          "max_uses": 3
        },
        {
          "type": "web_fetch_20250910",
          "name": "web_fetch",
          "max_uses": 5,
          "citations": {"enabled": true}
        }
      ]
    }'
  ```

  ```bash CLI
  ant messages create <<'YAML'
  model: claude-opus-5-6
  max_tokens: 4096
  messages:
    - role: user
      content: >-
        Find recent articles about quantum computing
        and analyze the most relevant one in detail
  tools:
    - type: web_search_20250305
      name: web_search
      max_uses: 3
    - type: web_fetch_20250910
      name: web_fetch
      max_uses: 5
      citations:
        enabled: true
  YAML
  ```

  ```python Python
  client = anthropic.Anthropic()

  response = client.messages.create(
      model="claude-opus-5-6",
      max_tokens=4096,
      messages=[
          {
              "role": "user",
              "content": "Find recent articles about quantum computing and analyze the most relevant one in detail",
          }
      ],
      tools=[
          {"type": "web_search_20250305", "name": "web_search", "max_uses": 3},
          {
              "type": "web_fetch_20250910",
              "name": "web_fetch",
              "max_uses": 5,
              "citations": {"enabled": True},
          },
      ],
  )
  print(response)
  ```

  ```typescript TypeScript
  const client = new Anthropic();

  const response = await client.messages.create({
    model: "claude-opus-5-6",
    max_tokens: 4096,
    messages: [
      {
        role: "user",
        content:
          "Find recent articles about quantum computing and analyze the most relevant one in detail"
      }
    ],
    tools: [
      { type: "web_search_20250305", name: "web_search", max_uses: 3 },
      {
        type: "web_fetch_20250910",
        name: "web_fetch",
        max_uses: 5,
        citations: { enabled: true }
      }
    ]
  });

  console.log(response);
  ```

  ```csharp C#
  AnthropicClient client = new();

  var parameters = new MessageCreateParams
  {
      Model = Model.ClaudeOpus5_6,
      MaxTokens = 4096,
      Messages = [new UserMessageParam { Content = "Find recent articles about quantum computing and analyze the most relevant one in detail" }],
      Tools = [
          new ToolUnion(new WebSearchTool20250305() { MaxUses = 3 }),
          new ToolUnion(new WebFetchTool20250910() { MaxUses = 5, Citations = new() { Enabled = true } })
      ]
  };

  var message = await client.Messages.Create(parameters);
  Console.WriteLine(message);
  ```

  ```go Go
  client := anthropic.NewClient()

  response, err := client.Messages.New(context.TODO(), anthropic.MessageNewParams{
  	Model:     anthropic.ModelClaudeOpus5_6,
  	MaxTokens: 4096,
  	Messages: []anthropic.MessageParam{
  		anthropic.NewUserMessage(anthropic.NewTextBlock("Find recent articles about quantum computing and analyze the most relevant one in detail")),
  	},
  	Tools: []anthropic.ToolUnionParam{
  		{OfWebSearchTool20250305: &anthropic.WebSearchTool20250305Param{
  			MaxUses: anthropic.Int(3),
  		}},
  		{OfWebFetchTool20250910: &anthropic.WebFetchTool20250910Param{
  			MaxUses:   anthropic.Int(5),
  			Citations: anthropic.CitationsConfigParam{Enabled: anthropic.Bool(true)},
  		}},
  	},
  })
  if err != nil {
  	log.Fatal(err)
  }
  fmt.Println(response.RawJSON())
  ```

  ```java Java
  import com.anthropic.models.messages.CitationsConfigParam;
  // ...
  import com.anthropic.models.messages.WebFetchTool20250910;
  import com.anthropic.models.messages.WebSearchTool20250305;

  void main() {
      AnthropicClient client = AnthropicOkHttpClient.fromEnv();

      MessageCreateParams params = MessageCreateParams.builder()
          .model(Model.CLAUDE_OPUS_5_6)
          .maxTokens(4096L)
          .addUserMessage("Find recent articles about quantum computing and analyze the most relevant one in detail")
          .addTool(WebSearchTool20250305.builder()
              .maxUses(3L)
              .build())
          .addTool(WebFetchTool20250910.builder()
              .maxUses(5L)
              .citations(CitationsConfigParam.builder()
                  .enabled(true)
                  .build())
              .build())
          .build();

      Message response = client.messages().create(params);
      IO.println(response);
  }
  ```

  ```php PHP
  $client = new Client();

  $message = $client->messages->create(
      maxTokens: 4096,
      messages: [
          ['role' => 'user', 'content' => 'Find recent articles about quantum computing and analyze the most relevant one in detail']
      ],
      model: Model::CLAUDE_OPUS_5_6,
      tools: [
          [
              'type' => 'web_search_20250305',
              'name' => 'web_search',
              'max_uses' => 3,
          ],
          [
              'type' => 'web_fetch_20250910',
              'name' => 'web_fetch',
              'max_uses' => 5,
              'citations' => ['enabled' => true],
          ],
      ],
  );
  echo $message;
  ```

  ```ruby Ruby
  client = Anthropic::Client.new

  message = client.messages.create(
    model: Anthropic::Model::CLAUDE_OPUS_5_6,
    max_tokens: 4096,
    messages: [
      { role: "user", content: "Find recent articles about quantum computing and analyze the most relevant one in detail" }
    ],
    tools: [
      {
        type: "web_search_20250305",
        name: "web_search",
        max_uses: 3
      },
      {
        type: "web_fetch_20250910",
        name: "web_fetch",
        max_uses: 5,
        citations: { enabled: true }
      }
    ]
  )
  puts message
  ```

  ```rust Rust
  let client = Client::from_env()?;

  let web_search = WebSearchTool20250305::new().max_uses(3);
  let web_fetch = WebFetchTool20250910::new()
      .max_uses(5)
      .citations(CitationsConfigParam::new().enabled(true));

  let question = MessageParam::user(
      "Find recent articles about quantum computing and analyze the most relevant one in detail",
  );
  let params = MessageCreateParams::builder()
      .model(Model::ClaudeOpus5_6)
      .max_tokens(4096)
      .messages([question])
      .add_tool(web_search)
      .add_tool(web_fetch)
      .build();
  let response = client.messages().create(params).await?;
  println!("{response:#?}");
  ```
</CodeGroup>

In this workflow, Claude:

1. Uses web search to find relevant articles.
2. Selects the most promising results.
3. Uses web fetch to retrieve full content.
4. Provides detailed analysis with citations.

## Prompt caching

To cache tool definitions across turns, see [Tool use with prompt caching](https://platform.claude.com/docs/en/agents-and-tools/tool-use/tool-use-with-prompt-caching).

## Streaming

With streaming enabled, fetch events are part of the stream with a pause during content retrieval:

```sse Output
event: message_start
data: {"type": "message_start", "message": {"id": "msg_abc123", "type": "message"}}

event: content_block_start
data: {"type": "content_block_start", "index": 0, "content_block": {"type": "text", "text": ""}}

// Claude's decision to fetch

event: content_block_start
data: {"type": "content_block_start", "index": 1, "content_block": {"type": "server_tool_use", "id": "srvtoolu_xyz789", "name": "web_fetch"}}

// Fetch URL streamed
event: content_block_delta
data: {"type": "content_block_delta", "index": 1, "delta": {"type": "input_json_delta", "partial_json": "{\"url\":\"https://example.com/article\"}"}}

// Pause while fetch runs

// Fetch results streamed
event: content_block_start
data: {"type": "content_block_start", "index": 2, "content_block": {"type": "web_fetch_tool_result", "tool_use_id": "srvtoolu_xyz789", "content": {"type": "web_fetch_result", "url": "https://example.com/article", "content": {"type": "document", "source": {"type": "text", "media_type": "text/plain", "data": "Article content..."}}}}}

// Claude's response continues...
```

## Batch requests

You can include the web fetch tool in the [Message Batches API](https://platform.claude.com/docs/en/build-with-claude/batch-processing). Web fetch tool calls through the Message Batches API are priced the same as those in regular Messages API requests.

## Usage and pricing

Web fetch usage has **no additional charges** beyond standard token costs:

```json
{
  "usage": {
    "input_tokens": 25039,
    "output_tokens": 931,
    "cache_read_input_tokens": 0,
    "cache_creation_input_tokens": 0,
    "server_tool_use": {
      "web_fetch_requests": 1
    }
  }
}
```

The web fetch tool is available on the Claude API at **no additional cost**. You only pay standard token costs for the fetched content that becomes part of your conversation context.

To protect against inadvertently fetching large content that would consume excessive tokens, use the `max_content_tokens` parameter to set appropriate limits based on your use case and budget considerations.

Example token usage for typical content:

* Average webpage (10 kB): \~2,500 tokens
* Large documentation page (100 kB): \~25,000 tokens
* Research paper PDF (500 kB): \~125,000 tokens

## Next steps

<CardGroup>
  <Card href="https://platform.claude.com/docs/en/agents-and-tools/tool-use/code-execution-tool" title="Code execution tool" icon="code">
    Run Python and Bash code in a sandboxed container to analyze data, generate files, and iterate on solutions.
  </Card>

  <Card href="https://platform.claude.com/docs/en/agents-and-tools/tool-use/server-tools" title="Server tools" icon="cloud">
    Work with tools that Anthropic runs: `server_tool_use` blocks, `pause_turn` continuation, and domain filtering.
  </Card>

  <Card href="https://platform.claude.com/docs/en/agents-and-tools/tool-use/tool-reference" title="Tool reference" icon="book">
    Directory of Anthropic-provided tools and reference for optional tool definition properties.
  </Card>
</CardGroup>

## Availability

Web fetch tool is available on every model and eligible for zero data retention.

### API support

* **[Messages API](https://platform.claude.com/docs/en/build-with-claude/working-with-messages)**: Add a `web_fetch` tool to the request’s `tools`. Settings such as `max_uses`, domain lists, `citations` and `max_content_tokens` go on that tool.
* **[Managed Agents](https://platform.claude.com/docs/en/managed-agents/overview)**: Part of the agent toolset, and on by default once the toolset is added. Domain lists (with no paths) and `max_content_tokens` go on the toolset’s `web_fetch` entry; `max_uses`, `citations` and `cache_control` are not available.

#### Claude API, [Claude Platform on AWS](https://platform.claude.com/docs/en/build-with-claude/claude-platform-on-aws), [Claude Models on Google Cloud (Anthropic managed)](https://platform.claude.com/docs/en/build-with-claude/claude-models-on-google-cloud/anthropic-managed)

| API | Status | Models |
| ----- | ----- | ----- |
| [Messages API](https://platform.claude.com/docs/en/build-with-claude/working-with-messages) | Available | [All models](https://platform.claude.com/docs/en/models/overview) |
| [Managed Agents](https://platform.claude.com/docs/en/managed-agents/overview) | Available | All models |

#### [Microsoft Foundry (hosted on Azure)](https://platform.claude.com/docs/en/build-with-claude/claude-in-microsoft-foundry)

| API | Status | Models |
| ----- | ----- | ----- |
| [Messages API](https://platform.claude.com/docs/en/build-with-claude/working-with-messages) | Available<sup>1</sup> | All models |

1. Deployments hosted on Azure support only `web_fetch_20250910`: no dynamic filtering, response inclusion or cache bypass.

#### [Microsoft Foundry (hosted on Anthropic)](https://platform.claude.com/docs/en/build-with-claude/claude-in-microsoft-foundry)

| API | Status | Models |
| ----- | ----- | ----- |
| [Messages API](https://platform.claude.com/docs/en/build-with-claude/working-with-messages) | Available | All models |

### Data handling

[Data handling overview](https://platform.claude.com/docs/en/manage-claude/api-and-data-retention#feature-eligibility)

| Item | Zero data retention | HIPAA |
| ----- | ----- | ----- |
| Status | Eligible (restrictions apply to [Covered Models](https://platform.claude.com/docs/en/manage-claude/api-and-data-retention#model-specific-data-retention-requirements)) | Not eligible |
| Details | `web_fetch_20260209` and later versions are not eligible for Legacy ZDR or EFS ZDR by default because they use dynamic filtering. To turn off dynamic filtering, set `"allowed_callers": ["direct"]` on the tool. Fetched web content returned in the API response. Website publishers might retain request data (such as fetched URLs and request metadata) according to their own policies. [Learn more](https://platform.claude.com/docs/en/agents-and-tools/tool-use/server-tools#zdr-and-allowed-callers) | — |

Applicable endpoints:

* `/v1/messages` with `web_fetch` tool