---
title: Async tool errors
url: https://platform.claude.com/docs/en/agents-and-tools/tool-use/async-tool-errors
description: Find the fix and the cause of 400 errors that a Messages API request with async tools can return.
---

This page lists errors that the Messages API returns for a request that uses [async tools](https://platform.claude.com/docs/en/agents-and-tools/tool-use/async-tools).

For a Claude Managed Agents session, see [Errors in sessions with async tools](https://platform.claude.com/docs/en/managed-agents/async-tools-errors).

## What the errors have in common

Keep these points in mind when you look up an error:

* Each error that has a heading on this page is a 400 `invalid_request_error`. The API returns it before it calls Claude.
* Each heading quotes part of the error’s message.
* Most messages start with the path of the block or field that caused the error. In this example, it’s the first block of the third message:

```text wrap
messages.2.content.0: a `tool_result` can set `status: "running"`, or follow an earlier result of the same call, only when the call's tool is a custom tool that the request defines.
```

On a [message thread](https://platform.claude.com/docs/en/build-with-claude/message-threads), a request that sends a result can also get a 404 error, `thread_not_found`. See [Async tools on a message thread](https://platform.claude.com/docs/en/agents-and-tools/tool-use/async-tools-with-other-features#async-tools-on-a-message-thread).

[Batch processing](https://platform.claude.com/docs/en/build-with-claude/batch-processing) doesn’t support async tools. In a batch, a request with the wait tool or a `tool_result` block’s `status` field ends with an `errored` result instead of a 400 error. Send such a request outside a batch.

### Terms

For the words that this page uses, see [Terms](https://platform.claude.com/docs/en/agents-and-tools/tool-use/async-tools#terms) in Async tools. A request uses async tools if it has the wait tool, a running result, or a late result.

### Turn async calls into ordinary calls

Some fixes on this page ask you to turn a conversation’s async calls into ordinary calls that each have one final result. If a fix names one call, apply the steps to that call alone. On a [message thread](https://platform.claude.com/docs/en/build-with-claude/message-threads), edit your own copy and [replay the conversation](https://platform.claude.com/docs/en/build-with-claude/message-threads#recover) in a new create request.

The following edits invalidate the prompt cache from the first edited message on. If you remove the wait tool, they invalidate it from the start. If responses have thinking blocks, the edits can also fail the prefix check: see [Preserved thinking](https://platform.claude.com/docs/en/agents-and-tools/tool-use/async-tools-with-other-features#preserved-thinking) in Async tools with other features.

To turn the calls into ordinary calls, follow these steps:

1. End each running call. Wait for its final result or [end the call yourself](https://platform.claude.com/docs/en/agents-and-tools/tool-use/manage-async-tool-calls#end-a-call-early).
2. In `messages`, replace each async call’s first result with one final result that contains the output that Claude should keep. Leave out text that says that the call is running.
3. Remove the call’s late results from `messages` and drop any `user` message that this leaves empty. If `messages` then end with a response from Claude, add a `user` message after it.
4. If the fix says so, remove the wait tool from `tools`. In that case, also remove any `tool_addition` or `tool_removal` block that refers to it. Earlier wait calls and their results can stay in `messages`.

## Tools, models, and parameters

### `a request with a running or late result needs an entry for the wait tool`

Add the wait tool to `tools`: see [Declare the wait tool](https://platform.claude.com/docs/en/agents-and-tools/tool-use/make-tool-calls-async#declare-the-wait-tool). If `tools` has a custom tool named `wait`, first rename that tool and its earlier calls in `messages`. It doesn’t count as the wait tool. On a message thread, a continue request can’t send `tools`, so [replay the conversation](https://platform.claude.com/docs/en/build-with-claude/message-threads#recover) in a new create request that declares the wait tool.

**Cause:** `messages` contain a running result or a late result, and `tools` has no entry for the wait tool.

### `must leave the wait tool available after its last message`

The fix depends on which [mid-conversation tool change](https://platform.claude.com/docs/en/build-with-claude/mid-conversation-system-messages#mid-conversation-tool-changes) took the wait tool away.

If a `tool_removal` block withdrew the wait tool, add the tool back with a `tool_addition` block as in this section’s example. On a message thread, send the block in the continue request that sends the result.

If a `tool_addition` block defined a custom tool named `wait`, which replaced the wait tool, the fix edits a `system` message. If you have already sent it, the edit [invalidates the prompt cache](https://platform.claude.com/docs/en/build-with-claude/mid-conversation-system-messages#combining-with-prompt-caching) from that point on. It can also fail the [prefix check](https://platform.claude.com/docs/en/build-with-claude/preserved-thinking/prefix-checks) for later thinking blocks. Follow these steps:

1. Give the custom tool another name in every block that defines it and rename its earlier calls in `messages`. If Claude never called that tool, you can remove the block instead. The error message names that fix. Until you rename the tool or remove the block, a later reference to `wait` doesn’t bring the wait tool back.
2. If a `tool_removal` block also withdrew the wait tool, add it back too.
3. On a message thread, [replay the conversation](https://platform.claude.com/docs/en/build-with-claude/message-threads#recover) in a new create request.

To add the wait tool back, put the block in a `system` message at the end of `messages` after the last `user` message:

```json
{
  "role": "system",
  "content": [
    {
      "type": "tool_addition",
      "tool": { "type": "tool_reference", "name": "wait" }
    }
  ]
}
```

The reference names the wait tool’s entry in `tools`, so keep that entry: a `tool_addition` block can’t define the wait tool. Without a thread, keep this message in `messages` on later requests too. [Limitations of mid-conversation system messages](https://platform.claude.com/docs/en/build-with-claude/mid-conversation-system-messages#limitations) lists where a `system` message can go.

**Cause:** The wait tool has to be available after the last message for as long as `messages` contain a running result or a late result. This applies even after every call has ended.

### `Tool names must be unique`

Give each custom tool its own name. The wait tool’s name is always `wait`, so rename a custom tool that has that name. If you rename a tool, rename its earlier calls in `messages` too.

**Cause:** Two tools in `tools` share a name, for example, the wait tool and a custom tool named `wait`.

### `does not support async tools`

Use a [model that supports async tools](https://platform.claude.com/docs/en/agents-and-tools/tool-use/async-tools#availability-feature-support).

To keep the model, [turn the async calls into ordinary calls](https://platform.claude.com/docs/en/agents-and-tools/tool-use/async-tool-errors#turn-async-calls-into-ordinary-calls) and remove the wait tool from `tools`.

**Cause:** The request uses async tools, and its model doesn’t support them.

### `not available for HIPAA-configured organizations`

[Turn the async calls into ordinary calls](https://platform.claude.com/docs/en/agents-and-tools/tool-use/async-tool-errors#turn-async-calls-into-ordinary-calls) and remove the wait tool from `tools`.

**Cause:** The request uses async tools, and its organization has HIPAA readiness enabled. Async tools aren’t available to such an organization.

### `uses async tools, which that model does not support`

For each model in the [`fallbacks` list](https://platform.claude.com/docs/en/build-with-claude/refusals-and-fallback/server-side-fallback#name-your-own-fallback-models) that doesn’t support async tools, remove it or replace it with a [model that supports async tools](https://platform.claude.com/docs/en/agents-and-tools/tool-use/async-tools#availability-feature-support). If none is left, leave `fallbacks` out.

**Cause:** The request uses async tools, and one of its fallback models doesn’t support them.

### `cannot be used as an advisor in a request that uses async tools`

Set the [advisor tool](https://platform.claude.com/docs/en/agents-and-tools/tool-use/advisor-tool)’s `model` to an advisor model that [supports async tools](https://platform.claude.com/docs/en/agents-and-tools/tool-use/async-tools#availability-feature-support) or remove the advisor tool from `tools`. If `messages` have thinking blocks, either change can fail the [prefix check](https://platform.claude.com/docs/en/build-with-claude/preserved-thinking/prefix-checks). Removing the tool also has conditions of its own. Read [Multi-turn conversations](https://platform.claude.com/docs/en/agents-and-tools/tool-use/advisor-tool#multi-turn-conversations) on the advisor tool page first.

**Cause:** The request uses async tools, and the advisor tool’s `model` doesn’t support them.

### `` `compaction` cannot be used with a running or late `tool_result` ``

Leave the `compaction` parameter out. How you can still shorten the conversation depends on whether `messages` contain a `compaction` block that [compaction on demand](https://platform.claude.com/docs/en/build-with-claude/compaction-on-demand) returned:

* **`messages` contain no such block:** Use [compaction at a token threshold](https://platform.claude.com/docs/en/build-with-claude/compaction-threshold). It’s a `context_management` edit, and it works with async tools.
* **`messages` contain such a block:** The API rejects compaction at a token threshold on such a request. To use the `compaction` parameter again, [turn the async calls into ordinary calls](https://platform.claude.com/docs/en/agents-and-tools/tool-use/async-tool-errors#turn-async-calls-into-ordinary-calls).

**Cause:** The request sets the `compaction` parameter, which belongs to compaction on demand, and `messages` contain a running result or a late result. This applies even after every call has ended.

## Results

### `only when the call's tool is a custom tool that the request defines`

The fix depends on the call’s tool:

* **The tool isn’t a custom tool, such as the wait tool or the bash tool:** In `messages`, replace the call’s results with one final result. As for any tool call, send it once the tool has finished. Such a tool’s calls [can’t be async](https://platform.claude.com/docs/en/agents-and-tools/tool-use/make-tool-calls-async#which-calls-can-be-async).
* **You removed the custom tool’s definition from the request:** Put the definition back. Keep it in every later request even after the call has ended. The running result needs the definition too, so dropping only a late result doesn’t help.

The path points to the call’s running result. It can be an old one even in a request that sends no new result.

**Cause:** A call that has a running result needs its tool defined as a custom tool for as long as that result is in `messages`.

To stop Claude from calling a custom tool, see [how to withdraw a tool](https://platform.claude.com/docs/en/agents-and-tools/tool-use/async-tools-with-other-features#mid-conversation-tool-changes) in Async tools with other features.

### ``a `tool_result` for a call made by a program``

Send a final result in place of the running result. Code that Claude wrote made this call ([programmatic tool calling](https://platform.claude.com/docs/en/agents-and-tools/tool-use/programmatic-tool-calling)). The code waits about 4 minutes for the result: see [Container expiration during tool call](https://platform.claude.com/docs/en/agents-and-tools/tool-use/programmatic-tool-calling#container-expiration-during-tool-call) on that page. What to send depends on the work:

* **It ends within that time:** Send one final result when the work is done.
* **It takes longer:** Send one final result within that time and say in it that the work continues. Claude can get the output from a later tool call, for example, a call to a tool that reports the work’s status.

**Cause:** The call’s result has `status: "running"`. A call that code makes [can’t be async](https://platform.claude.com/docs/en/agents-and-tools/tool-use/make-tool-calls-async#which-calls-can-be-async).

To avoid the error with a slow tool, set the tool’s [`allowed_callers` field](https://platform.claude.com/docs/en/agents-and-tools/tool-use/programmatic-tool-calling#the-allowed-callers-field) to `["direct"]` or leave the field out. Claude then calls the tool directly, and a direct call can be async.

### ``a `tool_result` that holds a `tool_reference` block``

The fix depends on which result has the [`tool_reference` blocks](https://platform.claude.com/docs/en/agents-and-tools/tool-use/tool-search-tool#custom-tool-search-implementation):

* **A call’s first result:** Send one final result in its place once the tool has finished. Put only the `tool_reference` blocks in it. With other content beside them, the request returns the [`cannot be mixed with other content`](https://platform.claude.com/docs/en/agents-and-tools/tool-use/async-tool-errors#cannot-be-mixed-with-other-content) error.
* **A progress update:** Remove the `tool_reference` blocks. If the result has no other content, remove the result too. If that leaves the `user` message empty, don’t send the request. Send the call’s next result when it’s ready.
* **A late result that ends the call:** Remove the `tool_reference` blocks. If that leaves the result with no `content`, add short text to its `content` that says how the call ended.

In the last two cases, Claude might need the blocks. If so, [turn the call into an ordinary call](https://platform.claude.com/docs/en/agents-and-tools/tool-use/async-tool-errors#turn-async-calls-into-ordinary-calls) instead and put only those blocks in its one final result. Other calls can stay async, and the wait tool stays in `tools`.

Claude doesn’t receive what you remove. [`was sent after the call ended`](https://platform.claude.com/docs/en/agents-and-tools/tool-use/async-tool-errors#was-sent-after-the-call-ended) says how Claude can still get the output.

**Cause:** A running result or a late result has a `tool_reference` block in its `content`. This applies even if it’s the only block. A call that returns `tool_reference` blocks accepts one result only.

### `cannot be mixed with other content`

Remove the other blocks from the result’s `content` so that it has only the [`tool_reference` blocks](https://platform.claude.com/docs/en/agents-and-tools/tool-use/tool-search-tool#custom-tool-search-implementation).

[`was sent after the call ended`](https://platform.claude.com/docs/en/agents-and-tools/tool-use/async-tool-errors#was-sent-after-the-call-ended) says how Claude can still get the output that you remove.

**Cause:** A tool result can’t have text, an image, or a document beside `tool_reference` blocks. For a running result or a late result, the request returns the [``a `tool_result` that holds a `tool_reference` block``](https://platform.claude.com/docs/en/agents-and-tools/tool-use/async-tool-errors#a-tool-result-that-holds-a-tool-reference-block) error instead.

To avoid the error, answer each call to a tool that can return `tool_reference` blocks with one final result once the tool has finished. Keep other blocks out of that result.

### `` `status` and `is_error` cannot be sent together ``

Keep `status` and remove `is_error` from the block. For a result that failed, set `status` to `"failed"`. [The values of `status`](https://platform.claude.com/docs/en/agents-and-tools/tool-use/make-tool-calls-async#the-values-of-status) says what each value means.

If an SDK helper sets `is_error` for you, build the `tool_result` block yourself without the helper.

**Cause:** One block has both fields. `is_error: false` counts.

### ``content cannot be empty if `is_error` is true``

Say what failed in `content`.

**Cause:** A result with `status: "failed"` or `is_error: true` has no `content`, or its `content` is empty.

### ``all content must be type `text` if `is_error` is true``

Send only text in the result’s `content`.

**Cause:** A result with `status: "failed"` or `is_error: true` has a block of another type in `content`, such as an image.

### `Input should be 'running', 'completed' or 'failed'`

Set `status` to one of those three values. [The values of `status`](https://platform.claude.com/docs/en/agents-and-tools/tool-use/make-tool-calls-async#the-values-of-status) says what each means.

**Cause:** The block’s `status` has another value.

### `` `tool_use` ids were found without `tool_result` blocks immediately after ``

In the message right after Claude’s response, answer every call of that response ahead of any other content. A wait call needs an answer too. See [Answer a wait call](https://platform.claude.com/docs/en/agents-and-tools/tool-use/make-tool-calls-async#answer-a-wait-call).

**Cause:** A call in one of Claude’s responses has no result in the message right after it or has other content ahead of its result. It can be the wait call in the last response.

## Late results

Most of the [errors under Results](https://platform.claude.com/docs/en/agents-and-tools/tool-use/async-tool-errors#results) apply to a late result too.

### `each tool_use must have a single result`

Find the two results for one call that have no response from Claude between them in `messages`. The fix depends on the older of the two:

* **It’s the call’s first running result:** If the newer result is final, replace the two results with the newer one alone. If the newer one is running too, remove it instead and send its output after Claude’s next response.
* **It’s a progress update:** Replace the two results with one block that has the output of both and the `status` of the newer result.
* **It’s a final result:** Drop the newer one. A call accepts no more results after its final result.

[After a response that you leave out](https://platform.claude.com/docs/en/agents-and-tools/tool-use/manage-async-tool-calls#after-a-response-that-you-leave-out) in Manage async tool calls has more detail.

**Cause:** Two results for one call have no response from Claude between them. Two progress updates in a row can cause this. So can a response that you left out because it was empty or because `max_tokens` cut it off.

### `was sent after the call ended`

Drop the result that came after the call’s final result.

Claude doesn’t receive the dropped output. If Claude still needs it, return it from a later tool call, for example, a call to a tool that reports the work’s status.

**Cause:** The call had a running result and then a final result, and this result followed the final one. A call accepts no more results after its final result.

### ``unexpected `tool_use_id` found in `tool_result` blocks``

Search the request’s `messages` for a `tool_use` block whose `id` is the result’s `tool_use_id`:

* **You find one:** The call’s first result was final, so the call was never async, and this is a second result for it. A result with no `status` is final even if its `content` says that the work has only started. Drop the late result. To send more than one result for a call, answer the call with a running result first.
* **You find none because the `tool_use_id` is wrong:** Correct it.
* **You find none because a message thread contains the call:** In the continue request’s first message, put the late result before any text.
* **You find none because the messages that contained the call are gone:** Put them back from your own copy. They have to include the call and its results. With no copy, drop every result of that call. Messages go missing, for example, when you trim the history or drop the messages before a `compaction` block. [Send a late result](https://platform.claude.com/docs/en/agents-and-tools/tool-use/make-tool-calls-async#send-a-late-result) says what to keep.

[`was sent after the call ended`](https://platform.claude.com/docs/en/agents-and-tools/tool-use/async-tool-errors#was-sent-after-the-call-ended) says how Claude can still get the output of a result that you drop.

**Cause:** The result isn’t a call’s first result, and no async call in `messages` has its `tool_use_id`.

### `` `tool_result` blocks must come before other content ``

The fix depends on where the other content is:

* **In the same `user` message as the late result:** Move that message’s `tool_result` blocks ahead of it.
* **In its own `user` message right before the late result:** Move it after the results or drop it.

**Cause:** Other content, such as text or an image, comes before a late result. The API merges consecutive `user` messages, so content in the message before counts too.

## Next steps

<CardGroup cols={2}>
  <Card title="Claude API errors" icon="info" href="https://platform.claude.com/docs/en/api/errors">
    Look up an error that isn’t on this page and see which errors to retry.
  </Card>
</CardGroup>