---
title: Async tools
url: https://platform.claude.com/docs/en/agents-and-tools/tool-use/async-tools
description: Answer a slow tool call on the Messages API right away, let Claude keep working, and send the tool's result when it's ready.
featureMetadata:
  status: stable
  zdr:
    eligibility: eligible
    note: Restrictions apply to [Covered Models](https://platform.claude.com/docs/en/manage-claude/api-and-data-retention#model-specific-data-retention-requirements). Without a message thread, async tools add no storage of their own. On a message thread, which isn't ZDR eligible, the thread's own retention applies to the whole conversation, running calls included.
  supportedModels:
    - claude-fable-5-2
    - claude-mythos-5-2
    - claude-fable-5-1
    - claude-mythos-5-1
    - claude-fable-5
    - claude-mythos-5
    - claude-opus-5-6
    - claude-opus-5-5
    - claude-opus-5
    - claude-sonnet-5-6
    - claude-sonnet-5-5
    - claude-sonnet-5
    - claude-haiku-5-5
    - claude-opus-4-8
  supportedPlatforms:
    Claude API: stable
    Amazon Bedrock: stable
    Amazon Bedrock (bedrock-runtime):
      availability: stable
      note: Through InvokeModel only (not Converse). Not available in AWS GovCloud.
    Claude Platform on AWS: stable
    Claude Models on Google Cloud (Anthropic managed): stable
    Claude Models on Google Cloud (Google managed): stable
    Microsoft Foundry: stable
---

Your coding agent starts a long test run, and a moment later the user asks a quick question. Claude can’t answer or do other work until the tests finish, so the user stares at a spinner for minutes.

With async tools on the Messages API, your application answers the slow call right away, and Claude keeps working. You send the tool’s result when it’s ready. While the tool runs, Claude can call your other tools, tell the user what’s happening, and answer the user’s next message. See [Show Claude’s text to the user](https://platform.claude.com/docs/en/agents-and-tools/tool-use/manage-async-tool-calls#show-claudes-text-to-the-user).

Async tools are for [custom tools](https://platform.claude.com/docs/en/agents-and-tools/tool-use/define-tools) that take minutes, such as a test run, a build, or a job on another system. Without async tools, Claude gets no results until the slow tool returns, not even from quicker tools that it called at the same time. For a tool that returns in seconds, an ordinary result is simpler because sending the result later usually costs another request and a response.

To have Anthropic run the tool loop for you, see [Async tools in Claude Managed Agents](https://platform.claude.com/docs/en/managed-agents/async-tools).

Read [Handle async tool output safely](https://platform.claude.com/docs/en/agents-and-tools/tool-use/handle-async-tool-output-safely) before you build. That matters most if a tool takes a risky step, such as a deploy or a payment.

## How async tools work

An ordinary tool call gets one result, and the conversation stops until that result arrives. An async call gets more than one result, so the conversation goes on while the tool runs.

![Claude calls a slow tool, your app reports that it's running, and the conversation goes on until the outcome arrives.](https://platform.claude.com/docs/images/async-tool-call.svg)

A sequence between a slow tool, your app, and Claude, in this order. Claude calls the slow tool with a tool\_use block. Your app starts the work, which runs for minutes, and sends Claude a tool\_result block that says the call is still running. The conversation goes on: Claude can make other calls and reply to the user, and then it waits or ends its turn. When the tool returns its output, your app sends the outcome in another tool\_result block, and Claude answers.

When Claude has nothing else to do or say until a result arrives, it calls the [wait tool](https://platform.claude.com/docs/en/agents-and-tools/tool-use/make-tool-calls-async#declare-the-wait-tool), which your application declares and answers. Claude can also end its turn, for example, to answer the user. Either way, the slow tool’s call keeps running until its outcome arrives in a later message.

The API keeps no connection open during a wait, measures no timeout, and doesn’t report which calls are running. It reads a call’s state only from the conversation. Your application runs the work, keeps track of the running calls, does the waiting, and sends each result when it’s ready.

### Terms

Results differ in two ways: when you send them and whether they end the call. The pages about async tools use these terms:

* The **first result** of a call is the one in the `user` message right after the call. A **late result** is any later result for the same call.
* A **running result** is a `tool_result` block with `status: "running"`, and it leaves the call open. A **final result** is any other `tool_result` block, and it ends the call.
* An **async call** is a call whose first result is a running result. It’s **running** until its final result is in `messages`.
* A **progress update** is a late result that is a running result.

## Choose your path

* [Make tool calls async](https://platform.claude.com/docs/en/agents-and-tools/tool-use/make-tool-calls-async): You have a tool loop and want a slow tool’s calls to run async.
* [Build an async tool loop](https://platform.claude.com/docs/en/agents-and-tools/tool-use/async-tool-loop): You want to learn by building one complete program.
* [Handle async tool output safely](https://platform.claude.com/docs/en/agents-and-tools/tool-use/handle-async-tool-output-safely): Your tools return text from outside your control, or take a risky step.
* [Manage async tool calls](https://platform.claude.com/docs/en/agents-and-tools/tool-use/manage-async-tool-calls): Your loop works, and you want to send progress updates, show Claude’s text to the user, or end a call early.
* [Async tools with other features](https://platform.claude.com/docs/en/agents-and-tools/tool-use/async-tools-with-other-features): You use another feature, such as prompt caching, compaction, or message threads, and want to check how it works with async tools.
* [Async tool errors](https://platform.claude.com/docs/en/agents-and-tools/tool-use/async-tool-errors): A request that uses async tools returned a 400 error.

## Availability

Async tools are available on select models and eligible for zero data retention.

### API support

* **[Messages API](https://platform.claude.com/docs/en/build-with-claude/working-with-messages)**: Answer a tool call with a `tool_result` block whose `status` is `"running"` and declare the wait tool in `tools`.

#### Claude API, [Claude Models on Google Cloud (Anthropic managed)](https://platform.claude.com/docs/en/build-with-claude/claude-models-on-google-cloud/anthropic-managed), [Claude Models on Google Cloud (Google managed)](https://platform.claude.com/docs/en/build-with-claude/claude-models-on-google-cloud/google-managed), [Microsoft Foundry (hosted on Anthropic)](https://platform.claude.com/docs/en/build-with-claude/claude-in-microsoft-foundry)

| API | Status | Models |
| ----- | ----- | ----- |
| [Messages API](https://platform.claude.com/docs/en/build-with-claude/working-with-messages) | Available | [Claude Fable 5.2](https://platform.claude.com/docs/en/models/fable-5-2/overview), [Claude Mythos 5.2](https://platform.claude.com/docs/en/models/mythos-5-2/overview), [Claude Fable 5.1](https://platform.claude.com/docs/en/models/fable-5-1/overview), [Claude Mythos 5.1](https://platform.claude.com/docs/en/models/mythos-5-1/overview), [Claude Fable 5](https://platform.claude.com/docs/en/models/fable-5/overview), [Claude Mythos 5](https://platform.claude.com/docs/en/models/mythos-5/overview), [Claude Opus 5.6](https://platform.claude.com/docs/en/models/opus-5-6/overview), [Claude Opus 5.5](https://platform.claude.com/docs/en/models/opus-5-5/overview), [Claude Opus 5](https://platform.claude.com/docs/en/models/opus-5/overview), [Claude Opus 4.8](https://platform.claude.com/docs/en/models/opus-4-8/overview), [Claude Sonnet 5.6](https://platform.claude.com/docs/en/models/sonnet-5-6/overview), [Claude Sonnet 5.5](https://platform.claude.com/docs/en/models/sonnet-5-5/overview), [Claude Sonnet 5](https://platform.claude.com/docs/en/models/sonnet-5/overview), [Claude Haiku 5.5](https://platform.claude.com/docs/en/models/haiku-5-5/overview) |

#### [Amazon Bedrock](https://platform.claude.com/docs/en/build-with-claude/claude-in-amazon-bedrock)

| API | Status | Models |
| ----- | ----- | ----- |
| [Messages API](https://platform.claude.com/docs/en/build-with-claude/working-with-messages) | Available | Claude Fable 5.1, Claude Mythos 5.1, Claude Fable 5, Claude Mythos 5, Claude Opus 5.5, Claude Opus 5, Claude Opus 4.8, Claude Sonnet 5.5, Claude Sonnet 5, Claude Haiku 5.5 |

#### [Amazon Bedrock (bedrock-runtime)](https://platform.claude.com/docs/en/build-with-claude/claude-on-amazon-bedrock-legacy)

| API | Status | Models |
| ----- | ----- | ----- |
| [Messages API](https://platform.claude.com/docs/en/build-with-claude/working-with-messages) | Available<sup>1</sup> | Claude Fable 5.2, Claude Mythos 5.2, Claude Fable 5.1, Claude Mythos 5.1, Claude Fable 5, Claude Opus 5.6, Claude Opus 5.5, Claude Opus 5, Claude Opus 4.8, Claude Sonnet 5.6, Claude Sonnet 5.5, Claude Sonnet 5, Claude Haiku 5.5 |

1. Through InvokeModel only (not Converse). Not available in AWS GovCloud.

#### [Claude Platform on AWS](https://platform.claude.com/docs/en/build-with-claude/claude-platform-on-aws)

| API | Status | Models |
| ----- | ----- | ----- |
| [Messages API](https://platform.claude.com/docs/en/build-with-claude/working-with-messages) | Available | Claude Fable 5.2, Claude Fable 5.1, Claude Fable 5, Claude Opus 5.6, Claude Opus 5.5, Claude Opus 5, Claude Opus 4.8, Claude Sonnet 5.6, Claude Sonnet 5.5, Claude Sonnet 5, Claude Haiku 5.5 |

#### [Microsoft Foundry (hosted on Azure)](https://platform.claude.com/docs/en/build-with-claude/claude-in-microsoft-foundry)

| API | Status | Models |
| ----- | ----- | ----- |
| [Messages API](https://platform.claude.com/docs/en/build-with-claude/working-with-messages) | Available | Claude Opus 5.5, Claude Opus 5, Claude Opus 4.8, Claude Sonnet 5.6, Claude Sonnet 5.5, Claude Sonnet 5, Claude Haiku 5.5 |

On the Claude API, to check a model in code before you send a request, read its `capabilities.async_tools.supported` value from the Models API. [Using the Models API](https://platform.claude.com/docs/en/models/overview#using-the-models-api) describes the field.

### Data handling

[Data handling overview](https://platform.claude.com/docs/en/manage-claude/api-and-data-retention#feature-eligibility)

| Item | Zero data retention | HIPAA |
| ----- | ----- | ----- |
| Status | Eligible (restrictions apply to [Covered Models](https://platform.claude.com/docs/en/manage-claude/api-and-data-retention#model-specific-data-retention-requirements)) | Not eligible |
| Details | Without a message thread, async tools add no storage of their own. On a message thread, which isn’t ZDR eligible, the thread’s own retention applies to the whole conversation, running calls included. | — |

Applicable endpoints:

* `/v1/messages` with the wait tool or `status: "running"` tool results