---
title: Async tools with other features
url: https://platform.claude.com/docs/en/agents-and-tools/tool-use/async-tools-with-other-features
description: Check whether a Messages API feature works with async tools, and which rules apply when it does.
---

This page lists how other Messages API features work with [async tools](https://platform.claude.com/docs/en/agents-and-tools/tool-use/async-tools).

## Feature support

For the words that this page uses, see [Terms](https://platform.claude.com/docs/en/agents-and-tools/tool-use/async-tools#terms) in Async tools.

This table shows which other features work with async tools and how:

| Feature | With async tools |
| ----- | ----- |
| [Prompt caching](https://platform.claude.com/docs/en/build-with-claude/prompt-caching) | Supported: see [what affects the cache](https://platform.claude.com/docs/en/agents-and-tools/tool-use/async-tools-with-other-features#prompt-caching). |
| [Preserved thinking](https://platform.claude.com/docs/en/build-with-claude/preserved-thinking) | Supported: see [which edits fail the prefix check](https://platform.claude.com/docs/en/agents-and-tools/tool-use/async-tools-with-other-features#preserved-thinking). |
| [Forcing tool use](https://platform.claude.com/docs/en/agents-and-tools/tool-use/define-tools#forcing-tool-use) | Supported where the model and the thinking setting allow forced tool use. A forced choice [can pick the wait tool](https://platform.claude.com/docs/en/agents-and-tools/tool-use/make-tool-calls-async#declare-the-wait-tool). |
| [Structured outputs](https://platform.claude.com/docs/en/build-with-claude/structured-outputs) | Supported: see [how to tell when the work has finished](https://platform.claude.com/docs/en/agents-and-tools/tool-use/async-tools-with-other-features#structured-outputs). |
| [Token counting](https://platform.claude.com/docs/en/build-with-claude/token-counting) | Supported, by the same rules as a Messages request. A count includes the wait tool, the text that the API adds to results, and any call that Claude still receives after a compaction summary. |
| [Context editing](https://platform.claude.com/docs/en/build-with-claude/context-editing) | Supported. `clear_tool_uses_20250919` leaves every async call and all its results in place even after the call has ended. That [affects the cache](https://platform.claude.com/docs/en/agents-and-tools/tool-use/async-tools-with-other-features#prompt-caching). |
| [Compaction on demand](https://platform.claude.com/docs/en/build-with-claude/compaction-on-demand) | Not available. With a running result or a late result in `messages`, a request that sets `compaction` returns a 400 error, even after every call has ended. |
| [Compaction at a token threshold](https://platform.claude.com/docs/en/build-with-claude/compaction-threshold) | Supported. The `compact_20260112` edit isn’t the `compaction` parameter. See [which messages to keep](https://platform.claude.com/docs/en/agents-and-tools/tool-use/async-tools-with-other-features#compaction-at-a-token-threshold). |
| [Message threads](https://platform.claude.com/docs/en/build-with-claude/message-threads) | Supported with limits: see [Async tools on a message thread](https://platform.claude.com/docs/en/agents-and-tools/tool-use/async-tools-with-other-features#async-tools-on-a-message-thread). |
| [Mid-conversation tool changes](https://platform.claude.com/docs/en/build-with-claude/mid-conversation-system-messages#mid-conversation-tool-changes) | Supported: see [what applies to a tool that you add or withdraw](https://platform.claude.com/docs/en/agents-and-tools/tool-use/async-tools-with-other-features#mid-conversation-tool-changes). |
| [Server-side fallback](https://platform.claude.com/docs/en/build-with-claude/refusals-and-fallback/server-side-fallback) | Supported with limits: see [Fallback models](https://platform.claude.com/docs/en/agents-and-tools/tool-use/async-tools-with-other-features#fallback-models). |
| [Server tools](https://platform.claude.com/docs/en/agents-and-tools/tool-use/server-tools), the [MCP connector](https://platform.claude.com/docs/en/agents-and-tools/mcp-connector), and [programmatic tool calling](https://platform.claude.com/docs/en/agents-and-tools/tool-use/programmatic-tool-calling) | Supported with limits. Their calls [can’t be async](https://platform.claude.com/docs/en/agents-and-tools/tool-use/make-tool-calls-async#which-calls-can-be-async). For what to send beside them, see [With server tools in the request](https://platform.claude.com/docs/en/agents-and-tools/tool-use/async-tools-with-other-features#with-server-tools-in-the-request). |
| [Advisor tool](https://platform.claude.com/docs/en/agents-and-tools/tool-use/advisor-tool) | Supported. The advisor’s `model` must [support async tools](https://platform.claude.com/docs/en/agents-and-tools/tool-use/async-tools#availability-feature-support) if the request has the wait tool, a running result, or a late result. Otherwise, the request returns a 400 error. |
| [Inference hooks](https://platform.claude.com/docs/en/manage-claude/inference-hooks) | Available only to Claude Enterprise organizations: see [Current limitations](https://platform.claude.com/docs/en/manage-claude/inference-hooks#current-limitations). For what an AI security server receives, see [What the transcript contains](https://platform.claude.com/docs/en/manage-claude/inference-hooks-endpoint#what-the-transcript-contains). |
| [Batch processing](https://platform.claude.com/docs/en/build-with-claude/batch-processing) | Not available. In a batch, a request with the wait tool or `status` ends with an `errored` result. |
| [Tool runner (SDK)](https://platform.claude.com/docs/en/agents-and-tools/tool-use/tool-runner) | Not available. Call the Messages API directly as in [Build an async tool loop](https://platform.claude.com/docs/en/agents-and-tools/tool-use/async-tool-loop). |

## Prompt caching

A late result goes at the end of `messages`, so it usually changes nothing that is already cached. These things affect the cache:

* **An empty or missing response.** After an empty response or [a response that you leave out](https://platform.claude.com/docs/en/agents-and-tools/tool-use/manage-async-tool-calls#after-a-response-that-you-leave-out), a late result can invalidate the cache from the previous result on.
* **A response that ends at a `compaction` block.** A late result right after such a response can invalidate the cache from the call’s latest result before the block on.
* **Adding the wait tool.** It changes `tools`, which invalidates the cache. Declare it on the first request.
* **Tool result clearing.** An async call’s results can keep the prompt over an `input_tokens` trigger (the default). Each new ordinary result can then make `clear_tool_uses_20250919` clear an older one, which invalidates the cache each time. Set `clear_at_least` to clear in larger batches.
* **A long wait.** A wait that outlasts the cache’s lifetime loses the cache.

To keep the cache during a long wait, send the previous request again with `max_tokens: 0` before the cache expires. The previous request is the one that Claude answered with the wait call. [Pre-warming the cache](https://platform.claude.com/docs/en/build-with-claude/prompt-caching#pre-warming-the-cache) lists the requests that can’t use `max_tokens: 0`.

## Preserved thinking

Running results and late results are new content at the end of the conversation, so they pass the [prefix check](https://platform.claude.com/docs/en/build-with-claude/preserved-thinking/prefix-checks). Some edits can fail it, such as these:

* Adding the wait tool entry or editing it
* Editing a result that comes before a response with a thinking block
* After a [compaction summary](https://platform.claude.com/docs/en/build-with-claude/compaction-threshold), dropping or editing a call that was still running at that point or the call’s latest result before it

The [outcome of a failed prefix check](https://platform.claude.com/docs/en/build-with-claude/preserved-thinking/prefix-checks#outcomes) depends on the model.

## Structured outputs

With [structured outputs](https://platform.claude.com/docs/en/build-with-claude/structured-outputs), Claude can end its turn while a call is running, so a JSON response isn’t always the final answer. Give your schema a field that says whether the work has finished, or check your own running calls before you treat the response as final.

## Compaction at a token threshold

Normally, you can drop the messages that come before a `compaction` block. With async tools, if a call was still running at the block, keep them so that the call can still accept results. Keep them even after the call ends. [When an async tool call is still running](https://platform.claude.com/docs/en/build-with-claude/compaction-threshold#when-an-async-tool-call-is-still-running) in Compaction at a token threshold has the rules, including when you can drop the messages again.

## Async tools on a message thread

A message thread is short-lived (see [How long a thread lasts](https://platform.claude.com/docs/en/build-with-claude/message-threads#lifetime)), so a call that runs for minutes can outlive the thread, and the request with its late result then returns a 404 error. If that would happen to most of your late results, send the conversation without `thread`.

A thread starts with a create request, and each later request is a continue request. Follow these rules:

* **Declare the wait tool on the create request.** A continue request can’t send `tools`. If you didn’t declare it, replay the conversation in a new create request that does. That changes `tools`, so on some models you [leave out `thinking` blocks](https://platform.claude.com/docs/en/build-with-claude/message-threads#what-to-send).
* **Put a late result first.** Send a running result or a late result on a continue request like any other new message. A late result goes in the request’s first message. In that message, it goes before any text. Elsewhere in `messages`, it can cause a 404 error or the [`unexpected tool_use_id` error](https://platform.claude.com/docs/en/agents-and-tools/tool-use/async-tool-errors#unexpected-tool-use-id-found-in-tool-result-blocks).
* **Plan for a 404 error.** A continue request that sends a result can return a 404 error with the code `thread_not_found`. Plan for it each time you send a late result. It can happen even on a thread that you have just used. Some threads don’t accept late results at all, and only this error tells you so.
* **Replay to recover.** [Replay the conversation](https://platform.claude.com/docs/en/build-with-claude/message-threads#recover) from your own copy in a new create request that includes the result. A create request accepts every result that a request without `thread` accepts. The new thread can expire too, and on some threads each request with a later result returns the error again.

Expect the error for these results:

* A running result or a late result for a tool that a `tool_addition` block defined
* A late result on a thread that starts at a `compaction` block
* A running result or a late result after a response with an [unfinished server tool call](https://platform.claude.com/docs/en/agents-and-tools/tool-use/async-tools-with-other-features#with-server-tools-in-the-request), MCP connector call, or run of Claude’s code
* A late result after a response that ended the turn on a thread whose `tools` has a server tool

If a call is still running at a `compaction` block, send the conversation without `thread`: see [On a message thread](https://platform.claude.com/docs/en/build-with-claude/compaction-threshold#on-a-message-thread) in Compaction at a token threshold.

## Mid-conversation tool changes

With [mid-conversation tool changes](https://platform.claude.com/docs/en/build-with-claude/mid-conversation-system-messages#mid-conversation-tool-changes), a custom tool that a `tool_addition` block defines can have async calls. A call still accepts late results after a `tool_removal` block withdraws its tool.

In a request with a running result or a late result, the wait tool must be available after the last message. Otherwise, the request returns a [400 error](https://platform.claude.com/docs/en/agents-and-tools/tool-use/async-tool-errors#must-leave-the-wait-tool-available-after-its-last-message).

To stop Claude from calling a custom tool, keep its definition and withdraw the tool with a `tool_removal` block. [Mid-conversation tool changes](https://platform.claude.com/docs/en/build-with-claude/mid-conversation-system-messages#mid-conversation-tool-changes) are in beta. On a model without them, answer further calls to the tool with a `failed` result that says the tool is no longer available.

## Fallback models

These rules apply to a request with the wait tool, a running result, or a late result:

* Each model that you list in `fallbacks` must [support async tools](https://platform.claude.com/docs/en/agents-and-tools/tool-use/async-tools#availability-feature-support), or the request returns a 400 error.
* With `fallbacks: "default"`, the API skips fallback models that don’t support them. If that leaves no fallback model for the refusal’s category, the refusal stands.
* A model that you [fall back to on the client side](https://platform.claude.com/docs/en/build-with-claude/refusals-and-fallback/client-side-fallback) must support them too.

## With server tools in the request

A response can have a `server_tool_use` or `mcp_tool_use` block with no result: no later block in the response has its `id` as `tool_use_id`. The API runs that call when you send the next request. What you send depends on the response’s `stop_reason`:

* **`pause_turn`:** Send the response back with no `user` message after it (see [`pause_turn`](https://platform.claude.com/docs/en/build-with-claude/handling-stop-reasons#pause-turn) in Stop reasons and fallback). Send a late result after the next response that isn’t paused. The API accepts one with the paused response, but Claude might treat it as text in the other tool’s output, tell the user, and wait.
* **`tool_use`:** As usual, answer the response’s `tool_use` blocks in one `user` message. A first result can be a running result, and late results of earlier calls can go in the same message. Don’t [hold a wait call](https://platform.claude.com/docs/en/agents-and-tools/tool-use/make-tool-calls-async#answer-a-wait-call).
* **Another value, such as `max_tokens`:** Leave the response out of `messages`. See [After a response that you leave out](https://platform.claude.com/docs/en/agents-and-tools/tool-use/manage-async-tool-calls#after-a-response-that-you-leave-out).

With programmatic tool calling, a `tool_use` block whose [`caller` field](https://platform.claude.com/docs/en/agents-and-tools/tool-use/programmatic-tool-calling#the-caller-field-in-responses) names code execution is a call that Claude’s code made. It can’t be async, so answer it with a final result. A late result of another call can go in the same message.

While a server tool call, an MCP connector call, or a run of Claude’s code is unfinished, the `user` message can contain only `tool_result` blocks. Keep the user’s text until a response leaves none of them unfinished. See [When a server tool is still waiting](https://platform.claude.com/docs/en/build-with-claude/handling-stop-reasons#when-a-server-tool-is-still-waiting) in Stop reasons and fallback.