---
title: Build an async tool loop
url: https://platform.claude.com/docs/en/agents-and-tools/tool-use/async-tool-loop
description: Write a complete Messages API loop that runs a slow tool in the background, answers wait calls, and ends each call that it stops.
---

In this tutorial, you’ll build a complete loop for [async tools](https://platform.claude.com/docs/en/agents-and-tools/tool-use/async-tools) that calls the Messages API directly. You’ll learn how to run a slow tool in the background, answer wait calls, send late results, and end the calls that you stop. It takes about 15 minutes.

Read the async tools page first. Start at [How async tools work](https://platform.claude.com/docs/en/agents-and-tools/tool-use/async-tools#how-async-tools-work). The page explains running results, wait calls, and late results, and it lists the [models that support async tools](https://platform.claude.com/docs/en/agents-and-tools/tool-use/async-tools#availability-feature-support). The SDK’s [tool runner](https://platform.claude.com/docs/en/agents-and-tools/tool-use/tool-runner) doesn’t support async tools, so the loop calls the API itself.

The program has a slow tool, `run_tests`, which it runs in the background. It also has a quick tool, `list_packages`, which it answers right away. Both are stand-ins: the slow one sleeps for 10 seconds and returns a fixed summary. The program sends no [progress updates](https://platform.claude.com/docs/en/agents-and-tools/tool-use/manage-async-tool-calls#send-progress-updates).

The five sections from “Declare the tools” to “Start the loop and end the calls” each add one part of a single program. Put the parts for your language in order in one file. Nothing runs until you add the last part, so the earlier parts have no output to check.

## Before you begin

You need the following:

* The [latest version of the SDK](https://platform.claude.com/docs/en/cli-sdks-libraries/overview#latest-versions)
* A credential that the SDK can find
* For the C# program, .NET 9 or later

On your own computer, [sign in with the CLI](https://platform.claude.com/docs/en/manage-claude/authentication#sign-in-with-the-cli) to get a credential. [Authentication](https://platform.claude.com/docs/en/manage-claude/authentication) lists other credentials.

## Declare the tools

Start by creating the client and declaring the tools. The client [retries a failed request](https://platform.claude.com/docs/en/api/errors#retries) up to 10 times, where the SDK’s default is 2. That way, a short API overload doesn’t end the loop while a call is running.

The wait tool is the last entry:

<CodeGroup exclude="shell">
  <CodeGroupItem language="cURL">
    This loop needs more logic than a single shell command. Use the [Anthropic SDK](https://platform.claude.com/docs/en/cli-sdks-libraries/overview) to run it.
  </CodeGroupItem>

  <CodeGroupItem language="CLI">
    This loop needs more logic than a single shell command. Use the [Anthropic SDK](https://platform.claude.com/docs/en/cli-sdks-libraries/overview) to run it.
  </CodeGroupItem>

  ```python Python
  import threading
  import time
  from concurrent import futures

  import anthropic
  from anthropic.types import (
      ContentBlock,
      MessageParam,
      ToolResultBlockParam,
      ToolUnionParam,
  )

  client = anthropic.Anthropic(max_retries=10)

  MAX_WAIT_SECONDS = 600

  tools: list[ToolUnionParam] = [
      {
          "name": "run_tests",
          "description": "Run the test suite of one package. A run takes minutes.",
          "input_schema": {
              "type": "object",
              "properties": {
                  "package": {"type": "string", "description": "The name of the package"}
              },
              "required": ["package"],
          },
      },
      {
          "name": "list_packages",
          "description": "List the packages in the repository.",
          "input_schema": {"type": "object", "properties": {}},
      },
      {"type": "wait_20261101", "name": "wait", "max_wait_seconds": MAX_WAIT_SECONDS},
  ]
  ```

  ```typescript TypeScript
  import Anthropic from "@anthropic-ai/sdk";

  type ToolResult = Anthropic.ToolResultBlockParam;

  const client = new Anthropic({ maxRetries: 10 });

  const MAX_WAIT_SECONDS = 600;

  const tools: Anthropic.ToolUnion[] = [
    {
      name: "run_tests",
      description: "Run the test suite of one package. A run takes minutes.",
      input_schema: {
        type: "object",
        properties: { package: { type: "string", description: "The name of the package" } },
        required: ["package"]
      }
    },
    {
      name: "list_packages",
      description: "List the packages in the repository.",
      input_schema: { type: "object", properties: {} }
    },
    { type: "wait_20261101", name: "wait", max_wait_seconds: MAX_WAIT_SECONDS }
  ];
  ```

  ```csharp C#
  using System.Text.Json;
  using Anthropic;
  using Anthropic.Models.Messages;

  AnthropicClient client = new() { MaxRetries = 10 };

  const int MaxWaitSeconds = 600;

  List<ToolUnion> tools =
  [
      new Tool
      {
          Name = "run_tests",
          Description = "Run the test suite of one package. A run takes minutes.",
          InputSchema = new()
          {
              Properties = new Dictionary<string, JsonElement>
              {
                  ["package"] = JsonSerializer.SerializeToElement(
                      new { type = "string", description = "The name of the package" }
                  ),
              },
              Required = ["package"],
          },
      },
      new Tool
      {
          Name = "list_packages",
          Description = "List the packages in the repository.",
          InputSchema = new() { Properties = new Dictionary<string, JsonElement>() },
      },
      new WaitTool20261101 { MaxWaitSeconds = MaxWaitSeconds },
  ];
  ```

  ```go Go
  package main

  import (
  	"context"
  	"encoding/json"
  	"fmt"
  	"log"
  	"slices"
  	"sync"
  	"time"

  	"github.com/anthropics/anthropic-sdk-go/v2"
  	"github.com/anthropics/anthropic-sdk-go/v2/option"
  )

  type toolResult = anthropic.ToolResultBlockParam

  func textContent(text string) []anthropic.ToolResultBlockParamContentUnion {
  	return []anthropic.ToolResultBlockParamContentUnion{
  		{OfText: &anthropic.TextBlockParam{Text: text}},
  	}
  }

  var client = anthropic.NewClient(option.WithMaxRetries(10))

  const maxWaitSeconds = 600

  var tools = []anthropic.ToolUnionParam{
  	{OfTool: &anthropic.ToolParam{
  		Name:        "run_tests",
  		Description: anthropic.String("Run the test suite of one package. A run takes minutes."),
  		InputSchema: anthropic.ToolInputSchemaParam{
  			Properties: map[string]any{
  				"package": map[string]any{"type": "string", "description": "The name of the package"},
  			},
  			Required: []string{"package"},
  		},
  	}},
  	{OfTool: &anthropic.ToolParam{
  		Name:        "list_packages",
  		Description: anthropic.String("List the packages in the repository."),
  		InputSchema: anthropic.ToolInputSchemaParam{Properties: map[string]any{}},
  	}},
  	{OfWaitTool20261101: &anthropic.WaitTool20261101Param{
  		MaxWaitSeconds: anthropic.Int(maxWaitSeconds),
  	}},
  }
  ```

  ```java Java
  import com.anthropic.client.AnthropicClient;
  import com.anthropic.client.okhttp.AnthropicOkHttpClient;
  import com.anthropic.core.JsonNumber;
  import com.anthropic.core.JsonObject;
  import com.anthropic.core.JsonString;
  import com.anthropic.core.JsonValue;
  import com.anthropic.models.messages.ContentBlockParam;
  import com.anthropic.models.messages.Message;
  import com.anthropic.models.messages.MessageCreateParams;
  import com.anthropic.models.messages.MessageParam;
  import com.anthropic.models.messages.Model;
  import com.anthropic.models.messages.StopReason;
  import com.anthropic.models.messages.Tool;
  import com.anthropic.models.messages.ToolResultBlockParam;
  import com.anthropic.models.messages.ToolUnion;
  import com.anthropic.models.messages.ToolUseBlock;
  import com.anthropic.models.messages.WaitTool20261101;
  import java.time.Duration;
  import java.util.ArrayList;
  import java.util.LinkedHashMap;
  import java.util.List;
  import java.util.Map;
  import java.util.concurrent.CompletableFuture;
  import java.util.concurrent.ExecutorService;
  import java.util.concurrent.Executors;
  import java.util.concurrent.TimeUnit;
  import java.util.stream.Stream;

  AnthropicClient client = AnthropicOkHttpClient.builder().fromEnv().maxRetries(10).build();

  static final long MAX_WAIT_SECONDS = 600;

  List<ToolUnion> tools = List.of(
      ToolUnion.ofTool(Tool.builder()
          .name("run_tests")
          .description("Run the test suite of one package. A run takes minutes.")
          .inputSchema(Tool.InputSchema.builder()
              .properties(Tool.InputSchema.Properties.builder()
                  .putAdditionalProperty("package", JsonValue.from(Map.of(
                      "type", "string",
                      "description", "The name of the package")))
                  .build())
              .addRequired("package")
              .build())
          .build()),
      ToolUnion.ofTool(Tool.builder()
          .name("list_packages")
          .description("List the packages in the repository.")
          .inputSchema(Tool.InputSchema.builder()
              .properties(Tool.InputSchema.Properties.builder()
                  .build())
              .build())
          .build()),
      ToolUnion.ofWaitTool20261101(WaitTool20261101.builder()
          .maxWaitSeconds(MAX_WAIT_SECONDS)
          .build()));
  ```

  ```php PHP
  // Start the file with `<?php` and `require 'vendor/autoload.php';`.
  use Anthropic\Client;
  use Anthropic\Messages\AssistantMessageParam;
  use Anthropic\Messages\Message;
  use Anthropic\Messages\Model;
  use Anthropic\Messages\Tool;
  use Anthropic\Messages\ToolResultBlockParam;
  use Anthropic\Messages\ToolResultBlockParam\Status;
  use Anthropic\Messages\UserMessageParam;
  use Anthropic\Messages\WaitTool20261101;

  $client = new Client(requestOptions: ['maxRetries' => 10]);

  const MAX_WAIT_SECONDS = 600;

  $tools = [
      Tool::with(
          name: 'run_tests',
          description: 'Run the test suite of one package. A run takes minutes.',
          inputSchema: [
              'type' => 'object',
              'properties' => ['package' => ['type' => 'string', 'description' => 'The name of the package']],
              'required' => ['package'],
          ],
      ),
      Tool::with(
          name: 'list_packages',
          description: 'List the packages in the repository.',
          inputSchema: ['type' => 'object', 'properties' => []],
      ),
      WaitTool20261101::with(maxWaitSeconds: MAX_WAIT_SECONDS),
  ];
  ```

  ```ruby Ruby
  require "anthropic"

  CLIENT = Anthropic::Client.new(max_retries: 10)

  MAX_WAIT_SECONDS = 600

  TOOLS = [
    {
      name: "run_tests",
      description: "Run the test suite of one package. A run takes minutes.",
      input_schema: {
        type: "object",
        properties: {package: {type: "string", description: "The name of the package"}},
        required: ["package"]
      }
    },
    {
      name: "list_packages",
      description: "List the packages in the repository.",
      input_schema: {type: "object", properties: {}}
    },
    {type: "wait_20261101", name: "wait", max_wait_seconds: MAX_WAIT_SECONDS}
  ]
  ```

  ```rust Rust
  // cargo add anthropic schemars serde --features anthropic/schemars,serde/derive
  use std::{
      collections::HashMap,
      time::{Duration, Instant},
  };

  use anthropic::{
      Client, ClientBuilder,
      types::messages::{
          ContentBlock, Message, MessageCreateParams, MessageParam, Model, StopReason, Tool,
          ToolResultBlockParam, ToolResultBlockParamStatus as Status, ToolUnion, ToolUseBlock,
          WaitTool20261101,
      },
  };
  use schemars::JsonSchema;
  use serde::Deserialize;
  use tokio::task::{self, JoinSet};

  const MAX_WAIT_SECONDS: u64 = 600;

  #[derive(Deserialize, JsonSchema)]
  struct RunTests {
      /// The name of the package
      package: String,
  }

  #[derive(JsonSchema)]
  struct ListPackages {}

  #[derive(Deserialize)]
  struct Wait {
      timeout_seconds: Option<u64>,
  }

  fn tools() -> [ToolUnion; 3] {
      let run_tests = Tool::for_type::<RunTests>("run_tests")
          .description("Run the test suite of one package. A run takes minutes.");
      let list_packages = Tool::for_type::<ListPackages>("list_packages")
          .description("List the packages in the repository.");
      let wait = WaitTool20261101::new().max_wait_seconds(MAX_WAIT_SECONDS as i64);
      [run_tests.into(), list_packages.into(), wait.into()]
  }

  #[tokio::main]
  async fn main() -> anyhow::Result<()> {
      let client = ClientBuilder::from_env().max_retries(10).build()?;
      start_loop(&client).await
  }
  ```
</CodeGroup>

## Track the running calls

Next, add the code that starts the work, keeps track of the running calls, waits until one of them finishes, and collects the final results. It keeps each running call with the package’s name, which goes in the result if the call fails or you stop it:

<CodeGroup exclude="shell">
  <CodeGroupItem language="cURL">
    This loop needs more logic than a single shell command. Use the [Anthropic SDK](https://platform.claude.com/docs/en/cli-sdks-libraries/overview) to run it.
  </CodeGroupItem>

  <CodeGroupItem language="CLI">
    This loop needs more logic than a single shell command. Use the [Anthropic SDK](https://platform.claude.com/docs/en/cli-sdks-libraries/overview) to run it.
  </CodeGroupItem>

  ```python Python
  executor = futures.ThreadPoolExecutor()
  running: dict[str, futures.Future[str]] = {}
  packages: dict[str, str] = {}
  stop = threading.Event()


  def run_tests(package: str) -> str:
      if stop.wait(timeout=10):
          raise RuntimeError("The test run was stopped.")
      # Real output is untrusted: escape its angle brackets.
      return f"{package}: 227 passed, 1 failed (test_login)"


  def start_tests(
      tool_use_id: str, tool_input: dict[str, object]
  ) -> ToolResultBlockParam:
      package = tool_input.get("package")
      if not isinstance(package, str):
          return {
              "type": "tool_result",
              "tool_use_id": tool_use_id,
              "content": "Missing input: package",
              "status": "failed",
          }
      packages[tool_use_id] = package
      running[tool_use_id] = executor.submit(run_tests, package)
      return {
          "type": "tool_result",
          "tool_use_id": tool_use_id,
          "content": f"Started the tests of {package}. They are still running.",
          "status": "running",
      }


  def take_finished(seconds: float) -> list[ToolResultBlockParam]:
      futures.wait(running.values(), timeout=seconds, return_when=futures.FIRST_COMPLETED)
      results: list[ToolResultBlockParam] = []
      for tool_use_id, future in list(running.items()):
          if not future.done():
              continue
          del running[tool_use_id]
          package = packages.pop(tool_use_id)
          error = future.exception()
          if error is None:
              results.append(
                  {
                      "type": "tool_result",
                      "tool_use_id": tool_use_id,
                      "content": future.result(),
                  }
              )
          else:
              results.append(
                  {
                      "type": "tool_result",
                      "tool_use_id": tool_use_id,
                      "content": f"{package}: {type(error).__name__}: {error}",
                      "status": "failed",
                  }
              )
      return results
  ```

  ```typescript TypeScript
  const running = new Map<string, Promise<void>>();
  const packages = new Map<string, string>();
  const finished: ToolResult[] = [];
  const stop = new AbortController();

  async function runTests(packageName: string): Promise<string> {
    await new Promise<void>((resolve, reject) => {
      const timer = setTimeout(resolve, 10_000);
      stop.signal.addEventListener("abort", () => {
        clearTimeout(timer);
        reject(new Error("The test run was stopped."));
      });
    });
    // Real output is untrusted: escape its angle brackets.
    return `${packageName}: 227 passed, 1 failed (test_login)`;
  }

  function startTests(toolUseId: string, input: unknown): ToolResult {
    const packageName = (input as { package?: unknown }).package;
    if (typeof packageName !== "string") {
      return {
        type: "tool_result",
        tool_use_id: toolUseId,
        content: "Missing input: package",
        status: "failed"
      };
    }
    const settled = runTests(packageName)
      .then(
        (output): ToolResult => ({
          type: "tool_result",
          tool_use_id: toolUseId,
          content: output
        }),
        (error: unknown): ToolResult => ({
          type: "tool_result",
          tool_use_id: toolUseId,
          content: `${packageName}: ${String(error)}`,
          status: "failed"
        })
      )
      .then((result) => {
        if (running.delete(toolUseId)) {
          packages.delete(toolUseId);
          finished.push(result);
        }
      });
    packages.set(toolUseId, packageName);
    running.set(toolUseId, settled);
    return {
      type: "tool_result",
      tool_use_id: toolUseId,
      content: `Started the tests of ${packageName}. They are still running.`,
      status: "running"
    };
  }

  async function waitForResult(seconds: number) {
    if (finished.length > 0 || running.size === 0) {
      return;
    }
    let timer: ReturnType<typeof setTimeout> | undefined;
    const timeout = new Promise<void>((resolve) => {
      timer = setTimeout(resolve, seconds * 1000);
    });
    await Promise.race([...running.values(), timeout]);
    clearTimeout(timer);
  }
  ```

  ```csharp C#
  Dictionary<string, Task<string>> running = [];

  Dictionary<string, string> packages = [];

  CancellationTokenSource stop = new();

  async Task<string> RunTests(string package)
  {
      await Task.Delay(TimeSpan.FromSeconds(10), stop.Token);
      // Real output is untrusted: escape its angle brackets.
      return $"{package}: 227 passed, 1 failed (test_login)";
  }

  ToolResultBlockParam StartTests(string toolUseId, IReadOnlyDictionary<string, JsonElement> input)
  {
      var value = input.GetValueOrDefault("package");
      if (value.ValueKind != JsonValueKind.String)
      {
          return new ToolResultBlockParam(toolUseId)
          {
              Content = "Missing input: package",
              Status = ToolResultBlockParamStatus.Failed,
          };
      }
      var package = value.GetString()!;
      packages[toolUseId] = package;
      running[toolUseId] = Task.Run(() => RunTests(package));
      return new ToolResultBlockParam(toolUseId)
      {
          Content = $"Started the tests of {package}. They are still running.",
          Status = ToolResultBlockParamStatus.Running,
      };
  }

  async Task<List<ToolResultBlockParam>> TakeFinished(double seconds)
  {
      if (running.Count > 0)
      {
          using CancellationTokenSource timer = new();
          var timeout = Task.Delay(TimeSpan.FromSeconds(seconds), timer.Token);
          await Task.WhenAny([.. running.Values, timeout]);
          timer.Cancel();
      }
      List<ToolResultBlockParam> results = [];
      foreach (var (toolUseId, task) in running.Where(call => call.Value.IsCompleted).ToList())
      {
          running.Remove(toolUseId);
          packages.Remove(toolUseId, out var package);
          try
          {
              results.Add(new ToolResultBlockParam(toolUseId) { Content = await task });
          }
          catch (Exception error)
          {
              results.Add(
                  new ToolResultBlockParam(toolUseId)
                  {
                      Content = $"{package}: {error.GetType().Name}: {error.Message}",
                      Status = ToolResultBlockParamStatus.Failed,
                  }
              );
          }
      }
      return results;
  }
  ```

  ```go Go
  var running = map[string]string{}

  var finished = make(chan toolResult)

  var workCtx, stop = context.WithCancel(context.Background())

  var work sync.WaitGroup

  func runTests(ctx context.Context, packageName string) (string, error) {
  	select {
  	case <-time.After(10 * time.Second):
  		// Real output is untrusted: escape its angle brackets.
  		return packageName + ": 227 passed, 1 failed (test_login)", nil
  	case <-ctx.Done():
  		return "", ctx.Err()
  	}
  }

  func startTests(toolUseID string, rawInput json.RawMessage) toolResult {
  	var input struct {
  		Package *string `json:"package"`
  	}
  	if err := json.Unmarshal(rawInput, &input); err != nil || input.Package == nil {
  		return toolResult{
  			ToolUseID: toolUseID,
  			Content:   textContent("Missing input: package"),
  			Status:    anthropic.ToolResultBlockParamStatusFailed,
  		}
  	}
  	packageName := *input.Package
  	running[toolUseID] = packageName
  	work.Go(func() {
  		output, err := runTests(workCtx, packageName)
  		result := toolResult{ToolUseID: toolUseID, Content: textContent(output)}
  		if err != nil {
  			result.Content = textContent(packageName + ": " + err.Error())
  			result.Status = anthropic.ToolResultBlockParamStatusFailed
  		}
  		select {
  		case finished <- result:
  		case <-workCtx.Done():
  		}
  	})
  	return toolResult{
  		ToolUseID: toolUseID,
  		Content:   textContent(fmt.Sprintf("Started the tests of %s. They are still running.", packageName)),
  		Status:    anthropic.ToolResultBlockParamStatusRunning,
  	}
  }

  func takeFinished(ctx context.Context, seconds int) []toolResult {
  	var results []toolResult
  	if len(running) > 0 {
  		select {
  		case result := <-finished:
  			results = append(results, result)
  		case <-time.After(time.Duration(seconds) * time.Second):
  		case <-ctx.Done():
  		}
  	}
  	for {
  		select {
  		case result := <-finished:
  			results = append(results, result)
  		default:
  			for _, result := range results {
  				delete(running, result.ToolUseID)
  			}
  			return results
  		}
  	}
  }
  ```

  ```java Java
  ExecutorService executor = Executors.newVirtualThreadPerTaskExecutor();
  Map<String, CompletableFuture<String>> running = new LinkedHashMap<>();
  Map<String, String> packages = new LinkedHashMap<>();

  String runTests(String packageName) {
      try {
          Thread.sleep(Duration.ofSeconds(10));
      } catch (InterruptedException e) {
          throw new IllegalStateException("The test run was stopped.", e);
      }
      // Real output is untrusted: escape its angle brackets.
      return packageName + ": 227 passed, 1 failed (test_login)";
  }

  ToolResultBlockParam startTests(ToolUseBlock call) {
      if (!(call._input() instanceof JsonObject input
              && input.values().get("package") instanceof JsonString packageInput)) {
          return ToolResultBlockParam.builder()
              .toolUseId(call.id())
              .content("Missing input: package")
              .status(ToolResultBlockParam.Status.FAILED)
              .build();
      }
      String packageName = packageInput.value();
      packages.put(call.id(), packageName);
      running.put(call.id(), CompletableFuture.supplyAsync(() -> runTests(packageName), executor));
      return ToolResultBlockParam.builder()
          .toolUseId(call.id())
          .content("Started the tests of " + packageName + ". They are still running.")
          .status(ToolResultBlockParam.Status.RUNNING)
          .build();
  }

  List<ToolResultBlockParam> takeFinished(long seconds) {
      if (!running.isEmpty()) {
          CompletableFuture.anyOf(running.values().toArray(CompletableFuture<?>[]::new))
              .completeOnTimeout(null, seconds, TimeUnit.SECONDS)
              .exceptionally(_ -> null)
              .join();
      }
      List<ToolResultBlockParam> results = new ArrayList<>();
      for (String toolUseId : List.copyOf(running.keySet())) {
          CompletableFuture<String> future = running.get(toolUseId);
          if (!future.isDone()) {
              continue;
          }
          running.remove(toolUseId);
          String packageName = packages.remove(toolUseId);
          ToolResultBlockParam.Builder result = ToolResultBlockParam.builder()
              .toolUseId(toolUseId);
          if (future.isCompletedExceptionally()) {
              result.content(packageName + ": " + future.exceptionNow())
                  .status(ToolResultBlockParam.Status.FAILED);
          } else {
              result.content(future.resultNow());
          }
          results.add(result.build());
      }
      return results;
  }
  ```

  ```php PHP
  /** @return list<string> */
  function testCommand(string $package): array
  {
      $code = 'sleep(10); echo $argv[1], ": 227 passed, 1 failed (test_login)";';

      // List form runs without a shell, and "--" ends the options,
      // so the input can't add commands or options.
      return [PHP_BINARY, '-r', $code, '--', $package];
  }

  final class BackgroundTests
  {
      /** @var array<string, array{resource, resource, string}> */
      public array $running = [];

      /** @param array<string, mixed> $input */
      public function start(string $toolUseId, array $input): ToolResultBlockParam
      {
          $package = $input['package'] ?? null;
          if (!is_string($package)) {
              return ToolResultBlockParam::with(
                  toolUseID: $toolUseId,
                  content: 'Missing input: package',
                  status: Status::FAILED,
              );
          }
          $output = tmpfile();
          try {
              $process = $output ? proc_open(testCommand($package), [1 => $output, 2 => $output], $pipes) : false;
          } catch (\ValueError) {
              $process = false; // For example, the input contains a null byte
          }
          if (!$output || !$process) {
              return ToolResultBlockParam::with(
                  toolUseID: $toolUseId,
                  content: "The tests of {$package} didn't start.",
                  status: Status::FAILED,
              );
          }
          $this->running[$toolUseId] = [$process, $output, $package];

          return ToolResultBlockParam::with(
              toolUseID: $toolUseId,
              content: "Started the tests of {$package}. They are still running.",
              status: Status::RUNNING,
          );
      }

      /** @return list<ToolResultBlockParam> */
      public function takeFinished(float $seconds): array
      {
          $results = [];
          $deadline = hrtime(true) + $seconds * 1e9; // A monotonic clock in nanoseconds
          while ($this->running !== []) {
              foreach ($this->running as $toolUseId => [$process, $output, $package]) {
                  $status = proc_get_status($process);
                  if ($status['running']) {
                      continue;
                  }
                  unset($this->running[$toolUseId]);
                  rewind($output);
                  // A request can't carry bytes that aren't valid UTF-8, so replace them.
                  // mb_scrub needs the mbstring extension.
                  $text = mb_scrub(trim((string) stream_get_contents($output)), 'UTF-8');
                  // Real output is untrusted: escape its angle brackets.
                  $results[] = $status['exitcode'] === 0
                      ? ToolResultBlockParam::with(toolUseID: $toolUseId, content: $text)
                      : ToolResultBlockParam::with(
                          toolUseID: $toolUseId,
                          content: "{$package}: exit code {$status['exitcode']}: {$text}",
                          status: Status::FAILED,
                      );
              }
              if ($results !== [] || hrtime(true) >= $deadline) {
                  break;
              }
              usleep(100_000);
          }

          return $results;
      }
  }

  $tests = new BackgroundTests();
  ```

  ```ruby Ruby
  @running = {}
  @finished = Queue.new

  def run_tests(package)
    sleep 10
    # Real output is untrusted: escape its angle brackets.
    "#{package}: 227 passed, 1 failed (test_login)"
  end

  def start_tests(tool_use_id, input)
    package = input[:package]
    unless package.is_a?(String)
      return {
        type: "tool_result",
        tool_use_id:,
        content: "Missing input: package",
        status: "failed"
      }
    end
    thread = Thread.new do
      @finished << {type: "tool_result", tool_use_id:, content: run_tests(package)}
    rescue StandardError, ScriptError => error
      @finished << {
        type: "tool_result",
        tool_use_id:,
        content: "#{package}: #{error.class}: #{error.message}",
        status: "failed"
      }
    end
    @running[tool_use_id] = [thread, package]
    {
      type: "tool_result",
      tool_use_id:,
      content: "Started the tests of #{package}. They are still running.",
      status: "running"
    }
  end

  def take_finished(seconds)
    results = []
    results << @finished.pop(timeout: seconds) unless @running.empty?
    results << @finished.pop until @finished.empty?
    results.compact.select { |result| @running.delete(result[:tool_use_id]) }
  end
  ```

  ```rust Rust
  #[derive(Default)]
  struct RunningCalls {
      tasks: JoinSet<anyhow::Result<String>>,
      // The tool use ID and the package of each task
      calls: HashMap<task::Id, (String, String)>,
  }

  async fn run_tests(package: String) -> anyhow::Result<String> {
      tokio::time::sleep(Duration::from_secs(10)).await;
      // Real output is untrusted: escape its angle brackets.
      Ok(format!("{package}: 227 passed, 1 failed (test_login)"))
  }

  impl RunningCalls {
      fn start_tests(&mut self, call: &ToolUseBlock) -> ToolResultBlockParam {
          let Ok(RunTests { package }) = call.parse_input() else {
              return call.result("Missing input: package").status(Status::Failed);
          };
          let started = format!("Started the tests of {package}. They are still running.");
          let task = self.tasks.spawn(run_tests(package.clone()));
          self.calls.insert(task.id(), (call.id.clone(), package));
          call.result(started).status(Status::Running)
      }

      async fn take_finished(&mut self, seconds: u64) -> Vec<ToolResultBlockParam> {
          let mut results = Vec::new();
          let limit = Duration::from_secs(seconds);
          let first = self.tasks.join_next_with_id();
          let mut next = tokio::time::timeout(limit, first).await.unwrap_or(None);
          while let Some(finished) = next {
              let (task, output) = match finished {
                  Ok((task, output)) => (task, output),
                  Err(error) => (error.id(), Err(error.into())),
              };
              if let Some((tool_use_id, package)) = self.calls.remove(&task) {
                  let result = ToolResultBlockParam::new(tool_use_id);
                  results.push(match output {
                      Ok(text) => result.content(text),
                      Err(error) => result
                          .content(format!("{package}: {error}"))
                          .status(Status::Failed),
                  });
              }
              next = self.tasks.try_join_next_with_id();
          }
          results
      }
  }
  ```
</CodeGroup>

## Store the conversation history

Next, add two helpers that store the conversation history. One adds a response, and the other adds results. Both follow the rules in [Send a late result](https://platform.claude.com/docs/en/agents-and-tools/tool-use/make-tool-calls-async#send-a-late-result). Where the results go depends on the last message:

* If a response from Claude follows the last results, the results helper adds a new `user` message.
* If no response follows them, the results helper puts the new results in that same message. A newer result of a call replaces the older one there.

The second case comes up when [the response was empty](https://platform.claude.com/docs/en/agents-and-tools/tool-use/make-tool-calls-async#if-the-response-is-empty). The response helper leaves that response out, so no response follows the results. The loop continues. The second case also comes up when the loop stops before it stores a response: after an error or after a response that stopped early. The last part then ends the running calls.

<CodeGroup exclude="shell">
  <CodeGroupItem language="cURL">
    This loop needs more logic than a single shell command. Use the [Anthropic SDK](https://platform.claude.com/docs/en/cli-sdks-libraries/overview) to run it.
  </CodeGroupItem>

  <CodeGroupItem language="CLI">
    This loop needs more logic than a single shell command. Use the [Anthropic SDK](https://platform.claude.com/docs/en/cli-sdks-libraries/overview) to run it.
  </CodeGroupItem>

  ```python Python
  messages: list[MessageParam] = [
      {
          "role": "user",
          "content": "Run the tests of the api package and tell me what failed.",
      }
  ]
  last_results: dict[str, ToolResultBlockParam] = {}


  def add_response(content: list[ContentBlock]) -> None:
      if content:
          messages.append({"role": "assistant", "content": content})
          last_results.clear()


  def add_results(results: list[ToolResultBlockParam]) -> None:
      if last_results:
          messages.pop()
      for result in results:
          last_results[result["tool_use_id"]] = result
      messages.append({"role": "user", "content": list(last_results.values())})
  ```

  ```typescript TypeScript
  const messages: Anthropic.MessageParam[] = [
    { role: "user", content: "Run the tests of the api package and tell me what failed." }
  ];
  const lastResults = new Map<string, ToolResult>();

  function addResponse(content: Anthropic.ContentBlock[]) {
    if (content.length > 0) {
      messages.push({ role: "assistant", content });
      lastResults.clear();
    }
  }

  function addResults(results: ToolResult[]) {
    if (lastResults.size > 0) {
      messages.pop();
    }
    for (const result of results) {
      lastResults.set(result.tool_use_id, result);
    }
    messages.push({ role: "user", content: [...lastResults.values()] });
  }
  ```

  ```csharp C#
  List<MessageParam> messages =
  [
      new UserMessageParam { Content = "Run the tests of the api package and tell me what failed." },
  ];

  OrderedDictionary<string, ToolResultBlockParam> lastResults = [];

  void AddResponse(IReadOnlyList<ContentBlock> content)
  {
      if (content.Count > 0)
      {
          messages.Add(
              new AssistantMessageParam
              {
                  Content = content.Select(block => new ContentBlockParam(block.Json)).ToList(),
              }
          );
          lastResults.Clear();
      }
  }

  void AddResults(List<ToolResultBlockParam> results)
  {
      if (lastResults.Count > 0)
      {
          messages.RemoveAt(messages.Count - 1);
      }
      foreach (var result in results)
      {
          lastResults[result.ToolUseID] = result;
      }
      List<ContentBlockParam> content = [.. lastResults.Values];
      messages.Add(new UserMessageParam { Content = content });
  }
  ```

  ```go Go
  var messages = []anthropic.MessageParam{
  	anthropic.NewUserMessage(
  		anthropic.NewTextBlock("Run the tests of the api package and tell me what failed."),
  	),
  }

  var lastResults []toolResult

  func addResponse(response *anthropic.Message) {
  	if len(response.Content) > 0 {
  		messages = append(messages, response.ToParam())
  		lastResults = nil
  	}
  }

  func addResults(results []toolResult) {
  	if lastResults != nil {
  		messages = messages[:len(messages)-1]
  	}
  	for _, result := range results {
  		index := slices.IndexFunc(lastResults, func(earlier toolResult) bool {
  			return earlier.ToolUseID == result.ToolUseID
  		})
  		if index < 0 {
  			lastResults = append(lastResults, result)
  		} else {
  			lastResults[index] = result
  		}
  	}
  	var blocks []anthropic.ContentBlockParamUnion
  	for _, result := range lastResults {
  		blocks = append(blocks, anthropic.ContentBlockParamUnion{OfToolResult: &result})
  	}
  	messages = append(messages, anthropic.NewUserMessage(blocks...))
  }
  ```

  ```java Java
  List<MessageParam> messages = new ArrayList<>(List.of(
      MessageParam.ofUser("Run the tests of the api package and tell me what failed.")));
  Map<String, ToolResultBlockParam> lastResults = new LinkedHashMap<>();

  void addResponse(Message response) {
      if (!response.content().isEmpty()) {
          messages.add(response.toParam());
          lastResults.clear();
      }
  }

  void addResults(List<ToolResultBlockParam> results) {
      if (!lastResults.isEmpty()) {
          messages.removeLast();
      }
      for (ToolResultBlockParam result : results) {
          lastResults.put(result.toolUseId(), result);
      }
      messages.add(MessageParam.ofUserOfContentBlockParams(lastResults.values().stream()
          .map(ContentBlockParam::ofToolResult)
          .toList()));
  }
  ```

  ```php PHP
  final class Conversation
  {
      /** @var list<UserMessageParam|AssistantMessageParam> */
      public array $messages = [];

      /** @var array<string, ToolResultBlockParam> */
      private array $lastResults = [];

      public function __construct(string $task)
      {
          $this->messages[] = UserMessageParam::with(content: $task);
      }

      public function addResponse(Message $response): void
      {
          if ($response->content !== []) {
              $this->messages[] = AssistantMessageParam::fromArray(['content' => $response->content]);
              $this->lastResults = [];
          }
      }

      /** @param list<ToolResultBlockParam> $results */
      public function addResults(array $results): void
      {
          if ($this->lastResults !== []) {
              array_pop($this->messages);
          }
          foreach ($results as $result) {
              $this->lastResults[$result->toolUseID] = $result;
          }
          $this->messages[] = UserMessageParam::with(content: array_values($this->lastResults));
      }
  }

  $conversation = new Conversation('Run the tests of the api package and tell me what failed.');
  ```

  ```ruby Ruby
  @messages = [
    {role: "user", content: "Run the tests of the api package and tell me what failed."}
  ]
  @last_results = {}

  def add_response(content)
    return if content.empty?

    @messages << {role: "assistant", content:}
    @last_results.clear
  end

  def add_results(results)
    @messages.pop unless @last_results.empty?
    results.each { |result| @last_results[result[:tool_use_id]] = result }
    @messages << {role: "user", content: @last_results.values}
  end
  ```

  ```rust Rust
  struct Conversation {
      messages: Vec<MessageParam>,
      last_results: Vec<ToolResultBlockParam>,
  }

  impl Conversation {
      fn add_response(&mut self, response: Message) {
          if !response.content.is_empty() {
              self.messages.push(response.into());
              self.last_results.clear();
          }
      }

      fn add_results(&mut self, results: Vec<ToolResultBlockParam>) {
          let last_results = &mut self.last_results;
          if !last_results.is_empty() {
              self.messages.pop();
          }
          for result in results {
              last_results.retain(|last| last.tool_use_id != result.tool_use_id);
              last_results.push(result);
          }
          self.messages.push(MessageParam::user(last_results.clone()));
      }
  }
  ```
</CodeGroup>

## Write the loop

Now, write the loop. What it does after each response depends on the response:

| Claude’s response | What the loop does |
| ----- | ----- |
| Calls `run_tests` | Starts the tests and answers right away with a running result. |
| Calls `list_packages` | Answers right away with a final result even while the tests are running. |
| Calls only `wait` with no call running | Answers right away. |
| Calls only `wait` while a call is running | Leaves the wait call unanswered (holds it) until a running call finishes or the time limit passes. Then, it answers the wait call and sends the late results in the same message. |
| Calls `wait` and another tool | Answers every call right away. Holding the wait call would delay the other tool’s first result. |
| Ends its turn while a call is running | Waits up to 30 minutes for a running call to finish and then sends the late results. If none finishes in that time, it ends. |
| Ends its turn with no call running | Ends. |
| Stops for another reason, such as `max_tokens` | Ends and leaves the response out of `messages`. |

These rules also apply:

* When the loop answers calls, late results that are ready go in the same message.
* The time limit of a hold and the wording of the answers to wait calls come from [Answer a wait call](https://platform.claude.com/docs/en/agents-and-tools/tool-use/make-tool-calls-async#answer-a-wait-call).
* The loop stores a response only once each of its calls has a result, so an error during a hold can’t leave a call unanswered.

<CodeGroup exclude="shell">
  <CodeGroupItem language="cURL">
    This loop needs more logic than a single shell command. Use the [Anthropic SDK](https://platform.claude.com/docs/en/cli-sdks-libraries/overview) to run it.
  </CodeGroupItem>

  <CodeGroupItem language="CLI">
    This loop needs more logic than a single shell command. Use the [Anthropic SDK](https://platform.claude.com/docs/en/cli-sdks-libraries/overview) to run it.
  </CodeGroupItem>

  ```python Python
  MAX_IDLE_SECONDS = 1800


  def run_loop() -> None:
      while True:
          response = client.messages.create(
              model="claude-opus-5-6",
              max_tokens=1024,
              tools=tools,
              messages=messages,
          )
          for block in response.content:
              if block.type == "text":
                  print(block.text)
          if response.stop_reason not in ("tool_use", "end_turn"):
              print(f"Claude stopped early: {response.stop_reason}")
              return
          calls = [block for block in response.content if block.type == "tool_use"]

          if not calls:
              add_response(response.content)
              late_results = take_finished(MAX_IDLE_SECONDS)
              if not late_results:
                  return
              add_results(late_results)
              continue

          limit = 0
          if all(call.name == "wait" for call in calls):
              limit = MAX_WAIT_SECONDS
              for call in calls:
                  timeout = call.input.get("timeout_seconds")
                  if isinstance(timeout, int):
                      limit = min(limit, timeout)

          hold_start = time.monotonic()
          late_results = take_finished(limit)
          held_seconds = int(time.monotonic() - hold_start)
          first_results: list[ToolResultBlockParam] = []
          for call in calls:
              match call.name:
                  case "run_tests":
                      first_results.append(start_tests(call.id, call.input))
                  case "list_packages":
                      first_results.append(
                          {
                              "type": "tool_result",
                              "tool_use_id": call.id,
                              "content": "api, web",
                          }
                      )
                  case "wait":
                      pass  # Answered after every new call has started
                  case _:
                      first_results.append(
                          {
                              "type": "tool_result",
                              "tool_use_id": call.id,
                              "content": f"Unknown tool: {call.name}",
                              "status": "failed",
                          }
                      )

          if late_results:
              wait_answer = "A result arrived."
          elif running:
              wait_answer = f"No news. The wait ended after {held_seconds} seconds."
          else:
              wait_answer = "No call is running."
          for call in calls:
              if call.name == "wait":
                  first_results.append(
                      {
                          "type": "tool_result",
                          "tool_use_id": call.id,
                          "content": wait_answer,
                      }
                  )

          add_response(response.content)
          add_results([*first_results, *late_results])
  ```

  ```typescript TypeScript
  const MAX_IDLE_SECONDS = 1800;

  async function runLoop() {
    while (true) {
      const response = await client.messages.create({
        model: "claude-opus-5-6",
        max_tokens: 1024,
        tools,
        messages
      });
      for (const block of response.content) {
        if (block.type === "text") {
          console.log(block.text);
        }
      }
      if (response.stop_reason !== "tool_use" && response.stop_reason !== "end_turn") {
        console.log(`Claude stopped early: ${response.stop_reason}`);
        return;
      }
      const calls = response.content.filter((block) => block.type === "tool_use");

      if (calls.length === 0) {
        addResponse(response.content);
        await waitForResult(MAX_IDLE_SECONDS);
        const lateResults = finished.splice(0);
        if (lateResults.length === 0) {
          return;
        }
        addResults(lateResults);
        continue;
      }

      const holdStart = Date.now();
      if (calls.every((call) => call.name === "wait")) {
        let limit = MAX_WAIT_SECONDS;
        for (const call of calls) {
          const { timeout_seconds: timeout } = call.input as { timeout_seconds?: number };
          if (typeof timeout === "number") {
            limit = Math.min(limit, timeout);
          }
        }
        await waitForResult(limit);
      }
      const heldSeconds = Math.floor((Date.now() - holdStart) / 1000);

      const lateResults = finished.splice(0);
      const firstResults: ToolResult[] = [];
      for (const call of calls) {
        switch (call.name) {
          case "run_tests":
            firstResults.push(startTests(call.id, call.input));
            break;
          case "list_packages":
            firstResults.push({
              type: "tool_result",
              tool_use_id: call.id,
              content: "api, web"
            });
            break;
          case "wait":
            break; // Answered after every new call has started
          default:
            firstResults.push({
              type: "tool_result",
              tool_use_id: call.id,
              content: `Unknown tool: ${call.name}`,
              status: "failed"
            });
        }
      }

      let waitAnswer = "No call is running.";
      if (lateResults.length > 0) {
        waitAnswer = "A result arrived.";
      } else if (running.size > 0) {
        waitAnswer = `No news. The wait ended after ${heldSeconds} seconds.`;
      }
      for (const call of calls) {
        if (call.name === "wait") {
          firstResults.push({ type: "tool_result", tool_use_id: call.id, content: waitAnswer });
        }
      }

      addResponse(response.content);
      addResults([...firstResults, ...lateResults]);
    }
  }
  ```

  ```csharp C#
  const int MaxIdleSeconds = 1800;

  async Task RunLoop()
  {
      while (true)
      {
          var response = await client.Messages.Create(
              new MessageCreateParams
              {
                  Model = Model.ClaudeOpus5_6,
                  MaxTokens = 1024,
                  Tools = tools,
                  Messages = messages,
              }
          );
          foreach (var block in response.Content)
          {
              if (block.TryPickText(out var textBlock))
              {
                  Console.WriteLine(textBlock.Text);
              }
          }
          if (response.StopReason != StopReason.ToolUse && response.StopReason != StopReason.EndTurn)
          {
              Console.WriteLine($"Claude stopped early: {response.StopReason?.Raw()}");
              return;
          }
          var calls = response.Content.Select(block => block.Value).OfType<ToolUseBlock>().ToList();

          if (calls.Count == 0)
          {
              AddResponse(response.Content);
              var finished = await TakeFinished(MaxIdleSeconds);
              if (finished.Count == 0)
              {
                  return;
              }
              AddResults(finished);
              continue;
          }

          double limit = 0;
          if (calls.All(call => call.Name == "wait"))
          {
              limit = MaxWaitSeconds;
              foreach (var call in calls)
              {
                  var timeout = call.Input.GetValueOrDefault("timeout_seconds");
                  if (timeout.ValueKind == JsonValueKind.Number)
                  {
                      limit = Math.Clamp(timeout.GetDouble(), 0, limit);
                  }
              }
          }

          var holdStart = Environment.TickCount64;
          var lateResults = await TakeFinished(limit);
          var heldSeconds = (Environment.TickCount64 - holdStart) / 1000;
          List<ToolResultBlockParam> firstResults = [];
          foreach (var call in calls)
          {
              switch (call.Name)
              {
                  case "run_tests":
                      firstResults.Add(StartTests(call.ID, call.Input));
                      break;
                  case "list_packages":
                      firstResults.Add(new ToolResultBlockParam(call.ID) { Content = "api, web" });
                      break;
                  case "wait":
                      break; // Answered after every new call has started
                  default:
                      firstResults.Add(
                          new ToolResultBlockParam(call.ID)
                          {
                              Content = $"Unknown tool: {call.Name}",
                              Status = ToolResultBlockParamStatus.Failed,
                          }
                      );
                      break;
              }
          }

          var waitAnswer = "No call is running.";
          if (lateResults.Count > 0)
          {
              waitAnswer = "A result arrived.";
          }
          else if (running.Count > 0)
          {
              waitAnswer = $"No news. The wait ended after {heldSeconds} seconds.";
          }
          foreach (var call in calls)
          {
              if (call.Name == "wait")
              {
                  firstResults.Add(new ToolResultBlockParam(call.ID) { Content = waitAnswer });
              }
          }

          AddResponse(response.Content);
          AddResults([.. firstResults, .. lateResults]);
      }
  }
  ```

  ```go Go
  const maxIdleSeconds = 1800

  func runLoop(ctx context.Context) error {
  	for {
  		response, err := client.Messages.New(ctx, anthropic.MessageNewParams{
  			Model:     anthropic.ModelClaudeOpus5_6,
  			MaxTokens: 1024,
  			Tools:     tools,
  			Messages:  messages,
  		})
  		if err != nil {
  			return err
  		}
  		var calls []anthropic.ToolUseBlock
  		for _, block := range response.Content {
  			switch variant := block.AsAny().(type) {
  			case anthropic.TextBlock:
  				fmt.Println(variant.Text)
  			case anthropic.ToolUseBlock:
  				calls = append(calls, variant)
  			}
  		}
  		if response.StopReason != anthropic.StopReasonToolUse &&
  			response.StopReason != anthropic.StopReasonEndTurn {
  			fmt.Println("Claude stopped early:", response.StopReason)
  			return nil
  		}

  		if len(calls) == 0 {
  			addResponse(response)
  			lateResults := takeFinished(ctx, maxIdleSeconds)
  			if len(lateResults) == 0 {
  				return nil
  			}
  			addResults(lateResults)
  			continue
  		}

  		limit := 0
  		otherTool := func(call anthropic.ToolUseBlock) bool { return call.Name != "wait" }
  		if !slices.ContainsFunc(calls, otherTool) {
  			limit = maxWaitSeconds
  			for _, call := range calls {
  				var input struct {
  					TimeoutSeconds *int `json:"timeout_seconds"`
  				}
  				if err := json.Unmarshal(call.Input, &input); err == nil && input.TimeoutSeconds != nil {
  					limit = min(limit, *input.TimeoutSeconds)
  				}
  			}
  		}

  		holdStart := time.Now()
  		lateResults := takeFinished(ctx, limit)
  		heldSeconds := int(time.Since(holdStart).Seconds())
  		var firstResults []toolResult
  		for _, call := range calls {
  			switch call.Name {
  			case "run_tests":
  				firstResults = append(firstResults, startTests(call.ID, call.Input))
  			case "list_packages":
  				firstResults = append(firstResults, toolResult{
  					ToolUseID: call.ID,
  					Content:   textContent("api, web"),
  				})
  			case "wait":
  				// Answered after every new call has started
  			default:
  				firstResults = append(firstResults, toolResult{
  					ToolUseID: call.ID,
  					Content:   textContent("Unknown tool: " + call.Name),
  					Status:    anthropic.ToolResultBlockParamStatusFailed,
  				})
  			}
  		}

  		var waitAnswer string
  		switch {
  		case len(lateResults) > 0:
  			waitAnswer = "A result arrived."
  		case len(running) > 0:
  			waitAnswer = fmt.Sprintf("No news. The wait ended after %d seconds.", heldSeconds)
  		default:
  			waitAnswer = "No call is running."
  		}
  		for _, call := range calls {
  			if call.Name == "wait" {
  				firstResults = append(firstResults, toolResult{
  					ToolUseID: call.ID,
  					Content:   textContent(waitAnswer),
  				})
  			}
  		}

  		addResponse(response)
  		addResults(append(firstResults, lateResults...))
  	}
  }
  ```

  ```java Java
  static final long MAX_IDLE_SECONDS = 1800;

  void runLoop() {
      while (true) {
          Message response = client.messages().create(MessageCreateParams.builder()
              .model(Model.CLAUDE_OPUS_5_6)
              .maxTokens(1024)
              .tools(tools)
              .messages(messages)
              .build());
          response.content().stream()
              .flatMap(block -> block.text().stream())
              .forEach(textBlock -> IO.println(textBlock.text()));
          StopReason stopReason = response.stopReason().orElseThrow();
          if (!List.of(StopReason.TOOL_USE, StopReason.END_TURN).contains(stopReason)) {
              IO.println("Claude stopped early: " + stopReason.asString());
              return;
          }
          List<ToolUseBlock> calls = response.content().stream()
              .flatMap(block -> block.toolUse().stream())
              .toList();

          if (calls.isEmpty()) {
              addResponse(response);
              List<ToolResultBlockParam> lateResults = takeFinished(MAX_IDLE_SECONDS);
              if (lateResults.isEmpty()) {
                  return;
              }
              addResults(lateResults);
              continue;
          }

          long limit = 0;
          if (calls.stream().allMatch(call -> call.name().equals("wait"))) {
              limit = MAX_WAIT_SECONDS;
              for (ToolUseBlock call : calls) {
                  if (call._input() instanceof JsonObject input
                          && input.values().get("timeout_seconds") instanceof JsonNumber timeout) {
                      limit = Math.min(limit, timeout.value().longValue());
                  }
              }
          }

          long holdStart = System.nanoTime();
          List<ToolResultBlockParam> lateResults = takeFinished(limit);
          long heldSeconds = Duration.ofNanos(System.nanoTime() - holdStart).toSeconds();
          List<ToolResultBlockParam> firstResults = new ArrayList<>();
          for (ToolUseBlock call : calls) {
              switch (call.name()) {
                  case "run_tests" -> firstResults.add(startTests(call));
                  case "list_packages" -> firstResults.add(ToolResultBlockParam.builder()
                      .toolUseId(call.id())
                      .content("api, web")
                      .build());
                  case "wait" -> {} // Answered after every new call has started
                  default -> firstResults.add(ToolResultBlockParam.builder()
                      .toolUseId(call.id())
                      .content("Unknown tool: " + call.name())
                      .status(ToolResultBlockParam.Status.FAILED)
                      .build());
              }
          }

          String waitAnswer = "No call is running.";
          if (!lateResults.isEmpty()) {
              waitAnswer = "A result arrived.";
          } else if (!running.isEmpty()) {
              waitAnswer = "No news. The wait ended after " + heldSeconds + " seconds.";
          }
          for (ToolUseBlock call : calls) {
              if (call.name().equals("wait")) {
                  firstResults.add(ToolResultBlockParam.builder()
                      .toolUseId(call.id())
                      .content(waitAnswer)
                      .build());
              }
          }

          addResponse(response);
          addResults(Stream.concat(firstResults.stream(), lateResults.stream()).toList());
      }
  }
  ```

  ```php PHP
  const MAX_IDLE_SECONDS = 1800;

  /** @param list<Tool|WaitTool20261101> $tools */
  function runLoop(Client $client, array $tools, BackgroundTests $tests, Conversation $conversation): void
  {
      while (true) {
          $response = $client->messages->create(
              model: Model::CLAUDE_OPUS_5_6,
              maxTokens: 1024,
              tools: $tools,
              messages: $conversation->messages,
          );
          foreach ($response->content as $block) {
              if ($block instanceof \Anthropic\Messages\TextBlock) {
                  echo $block->text, PHP_EOL;
              }
          }
          if ($response->stopReason !== 'tool_use' && $response->stopReason !== 'end_turn') {
              echo "Claude stopped early: {$response->stopReason}", PHP_EOL;

              return;
          }
          $calls = array_filter(
              $response->content,
              fn ($block) => $block instanceof \Anthropic\Messages\ToolUseBlock,
          );

          if ($calls === []) {
              $conversation->addResponse($response);
              $lateResults = $tests->takeFinished(MAX_IDLE_SECONDS);
              if ($lateResults === []) {
                  return;
              }
              $conversation->addResults($lateResults);
              continue;
          }

          $limit = 0;
          if (array_filter($calls, fn ($call) => $call->name !== 'wait') === []) {
              $limit = MAX_WAIT_SECONDS;
              foreach ($calls as $call) {
                  $timeout = $call->input['timeout_seconds'] ?? null;
                  if (is_int($timeout)) {
                      $limit = min($limit, $timeout);
                  }
              }
          }

          $holdStart = hrtime(true);
          $lateResults = $tests->takeFinished($limit);
          $heldSeconds = (int) ((hrtime(true) - $holdStart) / 1e9);
          $firstResults = [];
          foreach ($calls as $call) {
              switch ($call->name) {
                  case 'run_tests':
                      $firstResults[] = $tests->start($call->id, $call->input);
                      break;
                  case 'list_packages':
                      $firstResults[] = ToolResultBlockParam::with(toolUseID: $call->id, content: 'api, web');
                      break;
                  case 'wait':
                      break; // Answered after every new call has started
                  default:
                      $firstResults[] = ToolResultBlockParam::with(
                          toolUseID: $call->id,
                          content: "Unknown tool: {$call->name}",
                          status: Status::FAILED,
                      );
              }
          }

          $waitAnswer = match (true) {
              $lateResults !== [] => 'A result arrived.',
              $tests->running !== [] => "No news. The wait ended after {$heldSeconds} seconds.",
              default => 'No call is running.',
          };
          foreach ($calls as $call) {
              if ($call->name === 'wait') {
                  $firstResults[] = ToolResultBlockParam::with(toolUseID: $call->id, content: $waitAnswer);
              }
          }

          $conversation->addResponse($response);
          $conversation->addResults([...$firstResults, ...$lateResults]);
      }
  }
  ```

  ```ruby Ruby
  MAX_IDLE_SECONDS = 1800

  def run_loop
    loop do
      response = CLIENT.messages.create(
        model: Anthropic::Model::CLAUDE_OPUS_5_6,
        max_tokens: 1024,
        tools: TOOLS,
        messages: @messages
      )
      response.content.each do |block|
        puts block.text if block.is_a?(Anthropic::Models::TextBlock)
      end
      unless [:tool_use, :end_turn].include?(response.stop_reason)
        puts "Claude stopped early: #{response.stop_reason}"
        return
      end
      calls = response.content.grep(Anthropic::Models::ToolUseBlock)

      if calls.empty?
        add_response(response.content)
        late_results = take_finished(MAX_IDLE_SECONDS)
        return if late_results.empty?

        add_results(late_results)
        next
      end

      limit = 0
      if calls.all? { |call| call.name == "wait" }
        timeouts = calls.map { |call| call.input[:timeout_seconds] }.grep(Integer)
        limit = [MAX_WAIT_SECONDS, *timeouts].min
      end

      hold_start = Process.clock_gettime(Process::CLOCK_MONOTONIC)
      late_results = take_finished(limit)
      held_seconds = (Process.clock_gettime(Process::CLOCK_MONOTONIC) - hold_start).floor
      first_results = []
      calls.each do |call|
        case call.name
        when "run_tests"
          first_results << start_tests(call.id, call.input)
        when "list_packages"
          first_results << {type: "tool_result", tool_use_id: call.id, content: "api, web"}
        when "wait"
          # Answered after every new call has started
        else
          first_results << {
            type: "tool_result",
            tool_use_id: call.id,
            content: "Unknown tool: #{call.name}",
            status: "failed"
          }
        end
      end

      wait_answer =
        if late_results.any?
          "A result arrived."
        elsif @running.any?
          "No news. The wait ended after #{held_seconds} seconds."
        else
          "No call is running."
        end
      calls.each do |call|
        next unless call.name == "wait"

        first_results << {type: "tool_result", tool_use_id: call.id, content: wait_answer}
      end

      add_response(response.content)
      add_results(first_results + late_results)
    end
  end
  ```

  ```rust Rust
  const MAX_IDLE_SECONDS: u64 = 1800;

  async fn run_loop(
      client: &Client,
      conversation: &mut Conversation,
      running: &mut RunningCalls,
  ) -> anyhow::Result<()> {
      loop {
          let messages = conversation.messages.clone();
          let params = MessageCreateParams::builder()
              .model(Model::ClaudeOpus5_6)
              .max_tokens(1024)
              .messages(messages)
              .tools(tools())
              .build();
          let response = client.messages().create(params).await?;
          for block in &response.content {
              if let ContentBlock::Text(block) = block {
                  println!("{}", block.text);
              }
          }
          if let Some(reason) = &response.stop_reason
              && !matches!(reason, StopReason::ToolUse | StopReason::EndTurn)
          {
              println!("Claude stopped early: {reason}");
              return Ok(());
          }

          let calls: Vec<_> = response.tool_uses().collect();
          if calls.is_empty() {
              conversation.add_response(response);
              let late_results = running.take_finished(MAX_IDLE_SECONDS).await;
              if late_results.is_empty() {
                  return Ok(());
              }
              conversation.add_results(late_results);
              continue;
          }

          let limit = if calls.iter().all(|call| call.name == "wait") {
              calls
                  .iter()
                  .filter_map(|call| call.parse_input::<Wait>().ok()?.timeout_seconds)
                  .fold(MAX_WAIT_SECONDS, u64::min)
          } else {
              0
          };

          let hold_start = Instant::now();
          let late_results = running.take_finished(limit).await;
          let held_seconds = hold_start.elapsed().as_secs();
          let mut results = Vec::new();
          for call in &calls {
              match call.name.as_str() {
                  "run_tests" => results.push(running.start_tests(call)),
                  "list_packages" => results.push(call.result("api, web")),
                  "wait" => {} // Answered after every new call has started
                  name => {
                      let text = format!("Unknown tool: {name}");
                      results.push(call.result(text).status(Status::Failed));
                  }
              }
          }

          let wait_answer = if !late_results.is_empty() {
              "A result arrived.".to_owned()
          } else if !running.calls.is_empty() {
              format!("No news. The wait ended after {held_seconds} seconds.")
          } else {
              "No call is running.".to_owned()
          };
          results.extend(
              calls
                  .iter()
                  .filter(|call| call.name == "wait")
                  .map(|call| call.result(wait_answer.as_str())),
          );

          results.extend(late_results);
          conversation.add_response(response);
          conversation.add_results(results);
      }
  }
  ```
</CodeGroup>

## Start the loop and end the calls

Finally, start the loop. When the loop stops, even after a failed request or an error during a wait, this code does two things:

* It adds to `messages` the final results that the loop didn’t send.
* It stops the work of each running call and [ends the call](https://platform.claude.com/docs/en/agents-and-tools/tool-use/manage-async-tool-calls#end-a-call-early) with a `failed` result in `messages`.

It sends no request. This program then exits and discards `messages`. The results matter once you save `messages` and send the conversation again later. Your own application might do that.

<CodeGroup exclude="shell">
  <CodeGroupItem language="cURL">
    This loop needs more logic than a single shell command. Use the [Anthropic SDK](https://platform.claude.com/docs/en/cli-sdks-libraries/overview) to run it.
  </CodeGroupItem>

  <CodeGroupItem language="CLI">
    This loop needs more logic than a single shell command. Use the [Anthropic SDK](https://platform.claude.com/docs/en/cli-sdks-libraries/overview) to run it.
  </CodeGroupItem>

  ```python Python
  def end_running_calls() -> None:
      unsent = take_finished(0)
      stopped_text = (
          "This tool call was stopped before it finished. Its outcome is unknown."
      )
      for tool_use_id in running:
          unsent.append(
              {
                  "type": "tool_result",
                  "tool_use_id": tool_use_id,
                  "content": f"{packages[tool_use_id]}: {stopped_text}",
                  "status": "failed",
              }
          )
      running.clear()
      packages.clear()
      stop.set()
      executor.shutdown(wait=False, cancel_futures=True)
      if unsent:
          add_results(unsent)


  try:
      run_loop()
  finally:
      end_running_calls()
  ```

  ```typescript TypeScript
  function endRunningCalls() {
    const unsent = finished.splice(0);
    const stoppedText = "This tool call was stopped before it finished. Its outcome is unknown.";
    for (const toolUseId of running.keys()) {
      unsent.push({
        type: "tool_result",
        tool_use_id: toolUseId,
        content: `${packages.get(toolUseId)}: ${stoppedText}`,
        status: "failed"
      });
    }
    running.clear();
    packages.clear();
    stop.abort();
    if (unsent.length > 0) {
      addResults(unsent);
    }
  }

  try {
    await runLoop();
  } finally {
    endRunningCalls();
  }
  ```

  ```csharp C#
  async Task EndRunningCalls()
  {
      var unsent = await TakeFinished(0);
      List<Task> stopped = [.. running.Values];
      var stoppedText = "This tool call was stopped before it finished. Its outcome is unknown.";
      foreach (var toolUseId in running.Keys)
      {
          unsent.Add(
              new ToolResultBlockParam(toolUseId)
              {
                  Content = $"{packages[toolUseId]}: {stoppedText}",
                  Status = ToolResultBlockParamStatus.Failed,
              }
          );
      }
      running.Clear();
      packages.Clear();
      if (unsent.Count > 0)
      {
          AddResults(unsent);
      }
      stop.Cancel();
      await Task.WhenAll(stopped).ConfigureAwait(ConfigureAwaitOptions.SuppressThrowing);
  }

  try
  {
      await RunLoop();
  }
  finally
  {
      await EndRunningCalls();
  }
  ```

  ```go Go
  func endRunningCalls() {
  	unsent := takeFinished(context.Background(), 0)
  	stoppedText := "This tool call was stopped before it finished. Its outcome is unknown."
  	for toolUseID, packageName := range running {
  		unsent = append(unsent, toolResult{
  			ToolUseID: toolUseID,
  			Content:   textContent(packageName + ": " + stoppedText),
  			Status:    anthropic.ToolResultBlockParamStatusFailed,
  		})
  	}
  	clear(running)
  	stop()
  	work.Wait()
  	if len(unsent) > 0 {
  		addResults(unsent)
  	}
  }

  func main() {
  	err := runLoop(context.Background())
  	endRunningCalls()
  	if err != nil {
  		log.Fatal(err)
  	}
  }
  ```

  ```java Java
  void endRunningCalls() {
      List<ToolResultBlockParam> unsent = takeFinished(0);
      String stoppedText = "This tool call was stopped before it finished. Its outcome is unknown.";
      for (String toolUseId : running.keySet()) {
          unsent.add(ToolResultBlockParam.builder()
              .toolUseId(toolUseId)
              .content(packages.get(toolUseId) + ": " + stoppedText)
              .status(ToolResultBlockParam.Status.FAILED)
              .build());
      }
      running.clear();
      packages.clear();
      executor.shutdownNow();
      executor.close();
      if (!unsent.isEmpty()) {
          addResults(unsent);
      }
  }

  void main() {
      try {
          runLoop();
      } finally {
          endRunningCalls();
      }
  }
  ```

  ```php PHP
  function endRunningCalls(BackgroundTests $tests, Conversation $conversation): void
  {
      $unsent = $tests->takeFinished(0);
      $stoppedText = 'This tool call was stopped before it finished. Its outcome is unknown.';
      foreach ($tests->running as $toolUseId => [$process, , $package]) {
          proc_terminate($process);
          $unsent[] = ToolResultBlockParam::with(
              toolUseID: $toolUseId,
              content: "{$package}: {$stoppedText}",
              status: Status::FAILED,
          );
      }
      $tests->running = [];
      if ($unsent !== []) {
          $conversation->addResults($unsent);
      }
  }

  try {
      runLoop($client, $tools, $tests, $conversation);
  } finally {
      endRunningCalls($tests, $conversation);
  }
  ```

  ```ruby Ruby
  def end_running_calls
    unsent = take_finished(0)
    stopped_text = "This tool call was stopped before it finished. Its outcome is unknown."
    @running.each do |tool_use_id, (thread, package)|
      thread.kill
      unsent << {
        type: "tool_result",
        tool_use_id:,
        content: "#{package}: #{stopped_text}",
        status: "failed"
      }
    end
    @running.clear
    add_results(unsent) unless unsent.empty?
  end

  begin
    run_loop
  ensure
    end_running_calls
  end
  ```

  ```rust Rust
  async fn end_running_calls(conversation: &mut Conversation, running: &mut RunningCalls) {
      let mut unsent = running.take_finished(0).await;
      running.tasks.shutdown().await;
      unsent.extend(running.calls.drain().map(|(_, (tool_use_id, package))| {
          let text = format!(
              "{package}: This tool call was stopped before it finished. Its outcome is unknown."
          );
          ToolResultBlockParam::new(tool_use_id)
              .content(text)
              .status(Status::Failed)
      }));
      if !unsent.is_empty() {
          conversation.add_results(unsent);
      }
  }

  async fn start_loop(client: &Client) -> anyhow::Result<()> {
      let question = "Run the tests of the api package and tell me what failed.";
      let mut conversation = Conversation {
          messages: vec![MessageParam::user(question)],
          last_results: Vec::new(),
      };
      let mut running = RunningCalls::default();
      let outcome = run_loop(client, &mut conversation, &mut running).await;
      end_running_calls(&mut conversation, &mut running).await;
      outcome
  }
  ```
</CodeGroup>

## Run the program

Run the program. It prints Claude’s `text` blocks. In a typical run, Claude calls `run_tests`, waits for the result, and then reports the failed test. To wait, it calls `wait` or ends its turn, and it might first say that the tests are running. The loop handles both. The stand-in sleeps for 10 seconds, so the report comes after a pause.

The report’s wording differs from run to run. For example:

```text Output wrap
The api test run has finished: 227 tests passed and 1 failed. The failing test is `test_login`. The results didn't include an error message or stack trace, so I can't tell yet why it failed.
```

If the program prints `Claude stopped early: max_tokens` instead, raise `max_tokens` in the loop and run the program again. If the program exits with a 400 error, look up its message in [Async tool errors](https://platform.claude.com/docs/en/agents-and-tools/tool-use/async-tool-errors).

## What you built

You built a loop that answers slow calls with running results, holds wait calls, sends late results, and ends the calls that it stops. It keeps going when Claude ends its turn while a call runs.

To use the loop in your own application, change these things:

* **The tools.** Replace `run_tests` and `list_packages` with your own tools.
* **Slow work.** Give slow work a time limit so that every call ends. Check that the last part can still stop that work, child processes included.
* **Risky steps.** If a tool takes a risky step, such as a deploy or a payment, follow [Handle async tool output safely](https://platform.claude.com/docs/en/agents-and-tools/tool-use/handle-async-tool-output-safely).
* **The errors.** If a quick tool fails or a slow tool can’t start, answer the call with a `failed` result. Don’t let the error end the loop. The program would lose Claude’s response and any late results that it was about to send. The calls that those results belong to would stay `running`. Sending the conversation again can then return the [`unexpected tool_use_id` error](https://platform.claude.com/docs/en/agents-and-tools/tool-use/async-tool-errors#unexpected-tool-use-id-found-in-tool-result-blocks).
* **Failed requests.** The program’s 10 retries usually take under a minute, or longer if the API says how long to wait. If the last one fails too, or the SDK doesn’t retry the error, the loop ends, and the last part stops the running work. If your work has to outlast that, catch overload and connection errors. Then, send the request again while calls are running, with a delay and a limit.
* **The time limits.** The limit on one wait (in [Declare the tools](https://platform.claude.com/docs/en/agents-and-tools/tool-use/async-tool-loop#declare-the-tools)) and the limit after Claude ends its turn (in [Write the loop](https://platform.claude.com/docs/en/agents-and-tools/tool-use/async-tool-loop#write-the-loop)) are this program’s choices. Set the second one longer than your slowest tool takes.
* **The output.** The output of `run_tests` begins with the package’s name. In your own tools, repeat what identifies the work, in errors too: see [Answer a call with a running result](https://platform.claude.com/docs/en/agents-and-tools/tool-use/make-tool-calls-async#answer-a-call-with-a-running-result).
* **Text from outside.** Real output, such as a test log, can carry text from outside your control: follow [Treat tool output as untrusted](https://platform.claude.com/docs/en/agents-and-tools/tool-use/handle-async-tool-output-safely#treat-tool-output-as-untrusted).
* **The results.** If you send progress updates, change the code that waits for and collects results. It handles only calls that finish, so make it handle new output too. Then, change the helper that adds results: follow [After a response that you leave out](https://platform.claude.com/docs/en/agents-and-tools/tool-use/manage-async-tool-calls#after-a-response-that-you-leave-out). The helper has to tell a call’s first running result from a progress update, and `status` is the same in both. If the helper skips an update, keep its output and send no request.
* **The user’s messages.** The program sends one message from the user at the start. The helper that adds results expects only results in the last message, and it rebuilds that message. To accept more messages, store the user’s text apart from the results. Have the helper build each `user` message and put the text after the results.
* **Waiting.** Stop waiting when the user sends a message. Do this both in a hold and after Claude ends its turn. [Answer a wait call](https://platform.claude.com/docs/en/agents-and-tools/tool-use/make-tool-calls-async#answer-a-wait-call) and [Continue after Claude ends its turn](https://platform.claude.com/docs/en/agents-and-tools/tool-use/make-tool-calls-async#continue-after-claude-ends-its-turn) say what to send.
* **The conversation.** To send the conversation again later, save `messages` right after the last part ends the calls, even if the loop failed.

## Next steps

<CardGroup cols={3}>
  <Card title="Parallel tool use" icon="grid" href="https://platform.claude.com/docs/en/agents-and-tools/tool-use/parallel-tool-use">
    Handle responses in which Claude calls several tools, some of which can be async.
  </Card>

  <Card title="Handle tool calls" icon="wrench" href="https://platform.claude.com/docs/en/agents-and-tools/tool-use/handle-tool-calls">
    Read `tool_use` blocks and format `tool_result` blocks for calls that finish right away.
  </Card>

  <Card title="Stop reasons and fallback" icon="hammer" href="https://platform.claude.com/docs/en/build-with-claude/handling-stop-reasons">
    Handle the stop reasons that end the loop early, such as `max_tokens` and `refusal`.
  </Card>
</CardGroup>