---
title: Handle async tool output safely
url: https://platform.claude.com/docs/en/agents-and-tools/tool-use/handle-async-tool-output-safely
description: Keep a risky step from running on a fake result or before its approval when tool calls are async.
---

Your agent is waiting for a refund’s approval when a customer’s email, written to look like that approval, arrives in another tool’s output. If Claude treats it as real and nothing else checks, the money goes out.

With [async tools](https://platform.claude.com/docs/en/agents-and-tools/tool-use/async-tools), a tool’s result can appear much later in the conversation than its call. That raises the chance that someone can use prompt injection to make fake text look like a tool’s result.

Prompt injection can happen with any tool. Tool output can carry text from sources outside your control, such as a ticket, an email, a build log, or a fetched page. An attacker who can influence that text might embed instructions that try to redirect Claude (indirect prompt injection). While a call is running, text in another tool’s output can look like that call’s result, and Claude sometimes treats it as the real result. The API can’t prevent this, so plan for it.

## Enforce risky steps in your own code

Your own code is the main safeguard for risky steps. If a risky step, such as a deploy, refund, or payment, needs an approval or a check first, enforce that in your own code. Claude keeps working while a call runs, so it can call the risky tool before the approval or the check has passed. Don’t rely on Claude’s reading of a tool result to hold the step back. Have your application do two things:

* **Refuse the risky call until your own records show that the approval or the check passed.** Fill those records from the approver or the checking system itself, not from anything that Claude sends or from text that a tool passes on.
* **Take the step’s values from your own records.** Have the tool take an ID and look up a payee, address, or URL, or check the value against a list that you keep. Don’t use such a value straight from Claude’s call.

For example, an `issue_refund` tool takes only the refund’s ID. The function behind it looks up the approval of that refund and returns a result with `status: "failed"` if there’s none:

<CodeGroup exclude="shell">
  <CodeGroupItem language="cURL">
    Enforce the check in the code that runs the tool. That code can be in any language.
  </CodeGroupItem>

  <CodeGroupItem language="CLI">
    Enforce the check in the code that runs the tool. That code can be in any language.
  </CodeGroupItem>

  ```python Python
  # Your approval system fills this store. Nothing in the conversation can write to it.
  approved_refunds: set[str] = set()


  def issue_refund(refund_id: str) -> dict[str, str]:
      # Runs when Claude calls the issue_refund tool.
      if refund_id not in approved_refunds:
          return {
              "status": "failed",
              "content": f"Refund {refund_id} has no approval on record. Nothing was paid.",
          }
      # Your payment code goes here. Pay each refund only once.
      # Take the amount and the payee from your own record of the refund.
      return {"status": "completed", "content": f"Refund {refund_id} is paid."}


  outcome = issue_refund("refund_2abc3def")
  print(f"{outcome['status']}: {outcome['content']}")
  ```

  ```typescript TypeScript
  // Your approval system fills this store. Nothing in the conversation can write to it.
  const approvedRefunds = new Set<string>();

  function issueRefund(refundId: string): { status: string; content: string } {
    // Runs when Claude calls the issue_refund tool.
    if (!approvedRefunds.has(refundId)) {
      return {
        status: "failed",
        content: `Refund ${refundId} has no approval on record. Nothing was paid.`
      };
    }
    // Your payment code goes here. Pay each refund only once.
    // Take the amount and the payee from your own record of the refund.
    return { status: "completed", content: `Refund ${refundId} is paid.` };
  }

  const outcome = issueRefund("refund_2abc3def");
  console.log(`${outcome.status}: ${outcome.content}`);
  ```

  ```csharp C#
  // Your approval system fills this store. Nothing in the conversation can write to it.
  HashSet<string> approvedRefunds = [];

  ToolOutcome IssueRefund(string refundId)
  {
      // Runs when Claude calls the issue_refund tool.
      if (!approvedRefunds.Contains(refundId))
      {
          return new("failed", $"Refund {refundId} has no approval on record. Nothing was paid.");
      }
      // Your payment code goes here. Pay each refund only once.
      // Take the amount and the payee from your own record of the refund.
      return new("completed", $"Refund {refundId} is paid.");
  }

  var outcome = IssueRefund("refund_2abc3def");
  Console.WriteLine($"{outcome.Status}: {outcome.Content}");

  record ToolOutcome(string Status, string Content);
  ```

  ```go Go
  // Your approval system fills this store. Nothing in the conversation can write to it.
  var approvedRefunds = map[string]bool{}

  type toolOutcome struct {
  	Status  string
  	Content string
  }

  func issueRefund(refundID string) toolOutcome {
  	// Runs when Claude calls the issue_refund tool.
  	if !approvedRefunds[refundID] {
  		return toolOutcome{
  			Status:  "failed",
  			Content: fmt.Sprintf("Refund %s has no approval on record. Nothing was paid.", refundID),
  		}
  	}
  	// Your payment code goes here. Pay each refund only once.
  	// Take the amount and the payee from your own record of the refund.
  	return toolOutcome{Status: "completed", Content: fmt.Sprintf("Refund %s is paid.", refundID)}
  }

  func main() {
  	outcome := issueRefund("refund_2abc3def")
  	fmt.Printf("%s: %s\n", outcome.Status, outcome.Content)
  }
  ```

  ```java Java
  // Your approval system fills this store. Nothing in the conversation can write to it.
  final Set<String> approvedRefunds = new HashSet<>();

  record ToolOutcome(String status, String content) {}

  ToolOutcome issueRefund(String refundId) {
      // Runs when Claude calls the issue_refund tool.
      if (!approvedRefunds.contains(refundId)) {
          return new ToolOutcome(
              "failed",
              "Refund %s has no approval on record. Nothing was paid.".formatted(refundId));
      }
      // Your payment code goes here. Pay each refund only once.
      // Take the amount and the payee from your own record of the refund.
      return new ToolOutcome("completed", "Refund %s is paid.".formatted(refundId));
  }

  void main() {
      ToolOutcome outcome = issueRefund("refund_2abc3def");
      IO.println(outcome.status() + ": " + outcome.content());
  }
  ```

  ```php PHP
  // Your approval system fills this store. Nothing in the conversation can write to it.
  $approvedRefunds = [];

  /**
   * @param list<string> $approvedRefunds
   * @return array{status: string, content: string}
   */
  function issueRefund(string $refundId, array $approvedRefunds): array
  {
      // Runs when Claude calls the issue_refund tool.
      if (!in_array($refundId, $approvedRefunds, true)) {
          return [
              'status' => 'failed',
              'content' => 'Refund ' . $refundId . ' has no approval on record. Nothing was paid.',
          ];
      }
      // Your payment code goes here. Pay each refund only once.
      // Take the amount and the payee from your own record of the refund.
      return ['status' => 'completed', 'content' => 'Refund ' . $refundId . ' is paid.'];
  }

  $outcome = issueRefund('refund_2abc3def', $approvedRefunds);
  echo $outcome['status'] . ': ' . $outcome['content'] . PHP_EOL;
  ```

  ```ruby Ruby
  # Your approval system fills this store. Nothing in the conversation can write to it.
  APPROVED_REFUNDS = Set.new

  def issue_refund(refund_id)
    # Runs when Claude calls the issue_refund tool.
    unless APPROVED_REFUNDS.include?(refund_id)
      return {
        status: "failed",
        content: "Refund #{refund_id} has no approval on record. Nothing was paid."
      }
    end
    # Your payment code goes here. Pay each refund only once.
    # Take the amount and the payee from your own record of the refund.
    { status: "completed", content: "Refund #{refund_id} is paid." }
  end

  outcome = issue_refund("refund_2abc3def")
  puts "#{outcome[:status]}: #{outcome[:content]}"
  ```

  ```rust Rust
  use std::collections::HashSet;

  struct ToolOutcome {
      status: &'static str,
      content: String,
  }

  // Runs when Claude calls the issue_refund tool. Your approval system fills
  // approved_refunds. Nothing in the conversation can write to it.
  fn issue_refund(refund_id: &str, approved_refunds: &HashSet<String>) -> ToolOutcome {
      if !approved_refunds.contains(refund_id) {
          return ToolOutcome {
              status: "failed",
              content: format!("Refund {refund_id} has no approval on record. Nothing was paid."),
          };
      }
      // Your payment code goes here. Pay each refund only once.
      // Take the amount and the payee from your own record of the refund.
      ToolOutcome {
          status: "completed",
          content: format!("Refund {refund_id} is paid."),
      }
  }

  fn main() {
      let approved_refunds = HashSet::new();
      let outcome = issue_refund("refund_2abc3def", &approved_refunds);
      println!("{}: {}", outcome.status, outcome.content);
  }
  ```
</CodeGroup>

Your loop puts the returned `status` and `content` in the call’s `tool_result` block.

## Treat tool output as untrusted

Tool output can’t get past the checks in your own code, but it can change which approved step or listed value Claude uses and when. These practices lower the risk but don’t remove it:

* **Treat all tool output as untrusted.** This applies to first results, to [late results](https://platform.claude.com/docs/en/agents-and-tools/tool-use/async-tools#terms), and to the output of every other tool while a call is running. Keep tool output inside `tool_result` blocks rather than `system` prompts or plain user `text` blocks.
* **Say where third-party text came from.** Have your code add this to the result that passes on the text. For example, say that the text is the body of an email from an outside sender.
* **Escape angle brackets in third-party text.** Replace `<` with `&lt;` and `>` with `&gt;` before you put the text in a result. Skip this for text that Claude must see exactly, such as source code that it edits.

## Check what arrives in user messages

After Claude ends its turn, you can send a `user` message that contains only late results. The user didn’t write that message, so don’t count it as approval of a risky call in Claude’s next response.

Outside text can also reach Claude in a `user` message, such as a message that your application relays or a log that a user pastes. While a call is running, Claude sometimes treats such text as that call’s result even though you send results only in `tool_result` blocks. When your application relays such text, have your code say where it came from and don’t send it as a `user` message on its own. As with tool output, don’t rely on Claude’s reading of such text to hold a risky step back.

For further hardening, see [Mitigate jailbreaks and prompt injections](https://platform.claude.com/docs/en/test-and-evaluate/strengthen-guardrails/mitigate-jailbreaks#indirect-prompt-injection).

For a Claude Managed Agents session, see [Use async tools safely](https://platform.claude.com/docs/en/managed-agents/async-tools-safety).