---
title: Make tool calls async
url: https://platform.claude.com/docs/en/agents-and-tools/tool-use/make-tool-calls-async
description: Declare the wait tool, answer a slow tool call with a running result, and send the tool's result when it's ready.
---

One of your tools takes 5 minutes, and your agent goes silent each time Claude calls it. With [async tools](https://platform.claude.com/docs/en/agents-and-tools/tool-use/async-tools), your application answers a slow tool call right away and sends the tool’s result when it’s ready. Use them for custom tools that take minutes. This page gives the changes that every tool loop needs. To send progress updates or end a call early, see [Manage async tool calls](https://platform.claude.com/docs/en/agents-and-tools/tool-use/manage-async-tool-calls).

[How async tools work](https://platform.claude.com/docs/en/agents-and-tools/tool-use/async-tools#how-async-tools-work) shows how a call runs and what your application does meanwhile. It also defines [the terms that this page uses](https://platform.claude.com/docs/en/agents-and-tools/tool-use/async-tools#terms). Some features have limits with async tools or aren’t available: see [Async tools with other features](https://platform.claude.com/docs/en/agents-and-tools/tool-use/async-tools-with-other-features).

## Before you begin

You need a model that [supports async tools](https://platform.claude.com/docs/en/agents-and-tools/tool-use/async-tools#availability-feature-support) and a tool loop of your own. To send requests with the SDK or the CLI, use the [latest version](https://platform.claude.com/docs/en/cli-sdks-libraries/overview#latest-versions).

## Declare the wait tool

The wait tool gives Claude a way to wait for a result. Without it, Claude could only check on the work again and again or end its turn with nothing to say.

Add the wait tool to `tools` on the first request of the conversation and keep it on every later request that sends `tools`:

```json
{ "type": "wait_20261101", "name": "wait", "max_wait_seconds": 600 }
```

The API tells Claude the value of `max_wait_seconds` and doesn’t enforce it, so your application applies the limit. [The wait tool’s fields](https://platform.claude.com/docs/en/agents-and-tools/tool-use/make-tool-calls-async#the-wait-tools-fields) describes each field.

A request whose `messages` contain a running result or a late result must have an entry for the wait tool. This applies even after every call has ended. Adding the entry later changes `tools`, which affects [prompt caching](https://platform.claude.com/docs/en/agents-and-tools/tool-use/async-tools-with-other-features#prompt-caching) and [preserved thinking](https://platform.claude.com/docs/en/agents-and-tools/tool-use/async-tools-with-other-features#preserved-thinking).

With the wait tool in `tools`, Claude can call `wait` in any response even when no call is running. Your application has to [answer wait calls](https://platform.claude.com/docs/en/agents-and-tools/tool-use/make-tool-calls-async#answer-a-wait-call). The wait tool counts as one of the request’s tools. So where [forced tool use](https://platform.claude.com/docs/en/agents-and-tools/tool-use/define-tools#forcing-tool-use) is allowed, a `tool_choice` of `any` can pick it, and one of `tool` can name it.

A custom tool named `wait` doesn’t count as the wait tool, and `tools` can’t have both. Give such a tool another name.

## Answer a call with a running result

While a call runs, Claude can call a risky tool, such as a deploy or a payment, before an approval or a check has passed. [Enforce any such approval or check in your own code](https://platform.claude.com/docs/en/agents-and-tools/tool-use/handle-async-tool-output-safely#enforce-risky-steps-in-your-own-code).

To make a call async, send a running result as its first result:

```json
{
  "type": "tool_result",
  "tool_use_id": "toolu_01",
  "content": "Started job 12. The tests are still running.",
  "status": "running"
}
```

As usual, answer the response’s other calls in the same message. Only a call to a custom tool can be async: see [Which calls can be async](https://platform.claude.com/docs/en/agents-and-tools/tool-use/make-tool-calls-async#which-calls-can-be-async). For what else `status` can be, see [The values of `status`](https://platform.claude.com/docs/en/agents-and-tools/tool-use/make-tool-calls-async#the-values-of-status).

In a running result’s `content`, say that the work is still running. Include what identifies the work, such as a job ID. Claude needs that ID if another of your tools accepts one. For example, a tool might use it to cancel the work. With several calls running at once, repeat the ID in each late result. That can help Claude tell which call the output belongs to.

Keep a call’s first running result short because content that reads like a final outcome can lead Claude to treat the call as finished. Send the work’s output in [late results](https://platform.claude.com/docs/en/agents-and-tools/tool-use/make-tool-calls-async#send-a-late-result). Leave [text from sources outside your control](https://platform.claude.com/docs/en/agents-and-tools/tool-use/handle-async-tool-output-safely#treat-tool-output-as-untrusted) out of that first result.

Nothing in a tool’s definition marks it as async, so you choose for each call whether to answer it this way. For example:

* Answer every call of a slow tool with a running result.
* Answer with a running result only if the tool hasn’t finished after a few seconds.
* Let Claude choose through a tool input of your own, such as `run_in_background`.

## Answer a wait call

Claude calls the wait tool like any tool that your application runs. The response has a `stop_reason` of `tool_use` and a `tool_use` block:

```json
{ "type": "tool_use", "id": "toolu_02", "name": "wait", "input": { "timeout_seconds": 120 } }
```

`timeout_seconds` is optional. Claude sets it to limit this one wait, and the API doesn’t act on it.

You can hold a wait call, which means leaving it unanswered for a while. First, decide whether to hold it:

* If no call is running, don’t hold it: no result can arrive.
* If the response also calls another tool, don’t hold it. One message answers every call of a response, so holding would delay that tool’s first result. That includes a server tool call or an MCP connector call with no result: see [With server tools in the request](https://platform.claude.com/docs/en/agents-and-tools/tool-use/async-tools-with-other-features#with-server-tools-in-the-request).
* Otherwise, hold it until a running call has a result to send, the user sends a message, or the time limit passes, whichever comes first.

The time limit is the smaller of `timeout_seconds` and `max_wait_seconds`. With neither set, there’s no limit, so consider one of your own. The limit covers one wait, and Claude can call `wait` again. To give up on a call that never finishes, [end the call](https://platform.claude.com/docs/en/agents-and-tools/tool-use/manage-async-tool-calls#end-a-call-early). A wait that outlasts the cache’s lifetime loses the cache: see [what affects the cache](https://platform.claude.com/docs/en/agents-and-tools/tool-use/async-tools-with-other-features#prompt-caching).

Then, answer the wait call with an ordinary `tool_result` block in the next `user` message and put the late results in the same message. The answer can’t be a running result.

Anthropic recommends this wording for the answer, which tells Claude how the wait ended. The API doesn’t check it.

| The message with the answer | `content` |
| ----- | ----- |
| Has a late result, running or final | `A result arrived.` |
| Has none, and leaves a call running | `No news. The wait ended after {seconds} seconds.` |
| Has none, and leaves no call running | `No call is running.` |

`{seconds}` is the number of whole seconds that you held the wait call. If you didn’t hold it, that’s `0`.

If the user sends a message while you hold a wait call, stop holding it. Answer it and put the user’s own text last in the same message, after any late results. If a call stays running, Anthropic recommends that you add a space and then this text to the end of the answer’s `content`:

```text wrap
If a message from the user follows that you have not answered and it needs a tool call, make that call now. Otherwise write your reply in a response with no call, even if you can only say that the work is still running. Do not call wait in that response.
```

The user’s message can also arrive while Claude is calling other tools. With no wait call to answer, this text has no place to go, and Claude’s reply often doesn’t reach you. If the message can wait, keep it until Claude calls only `wait` or ends its turn.

Claude’s text before a `wait` call doesn’t always reach you as a `text` block: see [Show Claude’s text to the user](https://platform.claude.com/docs/en/agents-and-tools/tool-use/manage-async-tool-calls#show-claudes-text-to-the-user).

## Send a late result

To send a late result, add a `tool_result` block with the `tool_use_id` of the earlier call to your next `user` message. The following message answers the wait call and then sends the late result. A final result doesn’t need a `status`, so this one has none:

```json
{
  "role": "user",
  "content": [
    { "type": "tool_result", "tool_use_id": "toolu_02", "content": "A result arrived." },
    {
      "type": "tool_result",
      "tool_use_id": "toolu_01",
      "content": "227 passed, 1 failed: test_login"
    }
  ]
}
```

Follow these rules when you send a late result:

* **Wait for a response from Claude.** Two results for one call need a response from Claude between them. If a result is ready while a request is in flight, send it in the message after the response to that request. The API merges consecutive `user` messages, so a second `user` message doesn’t separate two results.
* **Send one result for each call in a message.** If a call has several late outputs to send, join them into one block with the `status` of the newest. To join text, put a line break between the outputs. Don’t join a late output to the call’s first running result: see [After a response that you leave out](https://platform.claude.com/docs/en/agents-and-tools/tool-use/manage-async-tool-calls#after-a-response-that-you-leave-out).
* **Use the same `content` as any tool result.** A running result or a late result follows the [rules for any `tool_result` block](https://platform.claude.com/docs/en/agents-and-tools/tool-use/handle-tool-calls#handling-results-from-client-tools). One rule differs: a running result or a late result can’t contain [`tool_reference` blocks](https://platform.claude.com/docs/en/agents-and-tools/tool-use/tool-search-tool#custom-tool-search-implementation). Send those blocks in one final result as the call’s first result, once the tool has finished.
* **Put results before any text.** As in every `user` message, `tool_result` blocks come first. Among themselves, they can be in any order.
* **Send nothing after the final result.** Drop any output that arrives later.
* **Keep the call in `messages`.** Keep the call and all its results while the call is running. After the call has ended, keep the call and its first result for as long as `messages` contain a later result of that call.
* **Keep the tool defined.** Keep the tool’s definition in every later request of the conversation even after the call has ended. Otherwise, the request returns a 400 error. To stop Claude from calling the tool, see [Mid-conversation tool changes](https://platform.claude.com/docs/en/agents-and-tools/tool-use/async-tools-with-other-features#mid-conversation-tool-changes).

What else goes in the message with the late result depends on Claude’s last response:

* After a response with tool calls, the late result goes in the message that answers them.
* After a response that ended the turn, the late result can be the whole message unless [the response was empty](https://platform.claude.com/docs/en/agents-and-tools/tool-use/make-tool-calls-async#if-the-response-is-empty).
* After a response with a server tool call or an MCP connector call that has no result yet, see [With server tools in the request](https://platform.claude.com/docs/en/agents-and-tools/tool-use/async-tools-with-other-features#with-server-tools-in-the-request).

A late result is tool output even when it repeats the job ID, so [handle late results as untrusted](https://platform.claude.com/docs/en/agents-and-tools/tool-use/handle-async-tool-output-safely#treat-tool-output-as-untrusted).

## Continue after Claude ends its turn

Claude can end its turn while a call is running. For example, it can do so to report on one call while another runs or to answer the user. Ending its turn is a normal part of the conversation, not the end of the work. The response has a `stop_reason` of `end_turn` and no tool call. A loop that stops there never sends the call’s result, so keep going until no call is running:

1. Wait until one of the running calls has a result to send. There’s no wait call to answer here.
2. Send a `user` message with the late results. Claude’s response can call tools or end the turn again. [Don’t count that message as the user’s approval](https://platform.claude.com/docs/en/agents-and-tools/tool-use/handle-async-tool-output-safely#check-what-arrives-in-user-messages) of a risky call.

Set your own limit on how long to wait. Make it longer than your slowest tool takes. When it passes, [end the calls](https://platform.claude.com/docs/en/agents-and-tools/tool-use/manage-async-tool-calls#end-a-call-early).

In rare cases, Claude calls the same tool again and doesn’t use the late result. If a second run would cost money or change something, make a repeat call safe. For example, return the job that’s already running or its stored result, and don’t start the work again.

If the user sends a message while you wait, what you send depends on the results:

* If no result is ready, send the user’s message as usual. The call stays running.
* If a result is ready, put it before the user’s text in the same message.

On Claude Haiku 5.5, send a ready result in a request of its own, and send the user’s text after Claude’s response. This model disregards a late result more often when the user’s text is in the same message.

[Build an async tool loop](https://platform.claude.com/docs/en/agents-and-tools/tool-use/async-tool-loop) has a complete program and a table of what the loop does after each kind of response. [Async tool errors](https://platform.claude.com/docs/en/agents-and-tools/tool-use/async-tool-errors) lists the errors.

### If the response is empty

The response that ended the turn can be empty: its `content` has no blocks. A loop that stores every response needs a check for this. Leave an empty response out of `messages`. When a result is ready, follow [After a response that you leave out](https://platform.claude.com/docs/en/agents-and-tools/tool-use/manage-async-tool-calls#after-a-response-that-you-leave-out).

The API accepts an empty response in `messages` with the late result after it, but Claude might then call `wait` and not report the result.

## Text that the API adds

The API adds short text of its own to running results and late results. This text counts toward input tokens. In a late result, the API adds one or two tokens for each line of your output. With the wait tool in `tools`, it might also add a short paragraph to the system prompt. That paragraph doesn’t count toward input tokens, but it uses some of the context window. You don’t write or parse any of this text.

The text that the API adds to results gives each async call a short reference. Only Claude uses the reference: it isn’t the call’s `id`, and you don’t send or parse it. It can still appear in Claude’s responses or thinking. Anyone who can read them, such as your users, can see it. It doesn’t prove that a result is real.

## Technical details and rules

### The wait tool’s fields

The wait tool’s entry has these fields:

| Field | Description |
| ----- | ----- |
| `type` | Always `wait_20261101`. |
| `name` | Always `wait`. |
| `max_wait_seconds` | Optional. The longest that one wait can last, as an integer number of seconds from `1` to `86400`. |
| `cache_control` | Optional, as on any tool. |

### The values of `status`

`status` can have one of three values:

| Value | Meaning |
| ----- | ----- |
| `running` | The call is still running and accepts more results. |
| `completed` | The call has ended. A block with neither `status` nor `is_error` means the same. |
| `failed` | The call has ended with an error. It means the same as `is_error: true`. |

Whatever their values, a block can’t have both `status` and `is_error`. As with `is_error: true`, the `content` of a `failed` result must be text and can’t be empty.

Whatever its `content` says, a first result with no `status` is a final result, so the call accepts no late results. The first result of any tool that your application runs can carry `completed` or `failed`, and such a call doesn’t need the wait tool.

### Which calls can be async

A call can be async only if its tool is a custom tool that the request defines. These calls can’t be async:

* A call to a [server tool](https://platform.claude.com/docs/en/agents-and-tools/tool-use/server-tools) or to a tool of the [MCP connector](https://platform.claude.com/docs/en/agents-and-tools/mcp-connector)
* A call to an [Anthropic-schema client tool](https://platform.claude.com/docs/en/agents-and-tools/tool-use/how-tool-use-works#anthropic-schema-tools-client-executed), such as the bash, text editor, memory, or computer use tool
* A call to the wait tool
* A call that Claude’s code made ([programmatic tool calling](https://platform.claude.com/docs/en/agents-and-tools/tool-use/programmatic-tool-calling))
* A call whose tool the request no longer defines (see “Keep the tool defined” in [Send a late result](https://platform.claude.com/docs/en/agents-and-tools/tool-use/make-tool-calls-async#send-a-late-result))
* A call whose result has [`tool_reference` blocks](https://platform.claude.com/docs/en/agents-and-tools/tool-use/tool-search-tool#custom-tool-search-implementation)

If your agent runs slow commands through an Anthropic-schema client tool, such as the bash tool, give it a custom tool for them.

### The whole conversation in one request

In this example, a coding agent has a `run_tests` tool that takes 4 minutes. The conversation needs three requests:

| Request | What your application adds to `messages` | How Claude responds |
| ----- | ----- | ----- |
| 1 | The user’s task | Calls `run_tests` |
| 2 | Right away, a result for `run_tests` with `status: "running"` | Says that the tests are running and then calls `wait` |
| 3 | When the tests finish 4 minutes later, a result for `wait` and a second result for `run_tests` that has the outcome | Reports which test failed |

Between requests 2 and 3, your application leaves the `wait` call unanswered until the tests finish.

The following request is request 3 and contains the whole conversation. Your loop builds this history one request at a time as in [Build an async tool loop](https://platform.claude.com/docs/en/agents-and-tools/tool-use/async-tool-loop).

<CodeGroup>
  <CodeGroupItem>
    This request sends the access token from your [CLI sign-in](https://platform.claude.com/docs/en/manage-claude/authentication#sign-in-with-the-cli). A workload, such as a CI job, uses a token from [Workload Identity Federation](https://platform.claude.com/docs/en/manage-claude/workload-identity-federation#authenticate-from-your-workload) instead. If you have a Developer API key, [send the key in place of the token](https://platform.claude.com/docs/en/manage-claude/api-keys#run-the-docs-samples-with-a-key). [Authentication](https://platform.claude.com/docs/en/manage-claude/authentication) lists other credentials.

    ```bash cURL
    curl https://api.anthropic.com/v1/messages \
      -H "Authorization: Bearer $(ant auth print-credentials --access-token)" \
      -H "anthropic-version: 2026-10-21" \
      -H "content-type: application/json" \
      -d '{
        "model": "claude-opus-5-6",
        "max_tokens": 1024,
        "tools": [
          {
            "name": "run_tests",
            "description": "Run the test suite of one package. A run takes minutes.",
            "input_schema": {
              "type": "object",
              "properties": {"package": {"type": "string"}},
              "required": ["package"]
            }
          },
          {"type": "wait_20261101", "name": "wait"}
        ],
        "messages": [
          {"role": "user", "content": "Run the tests of the api package and tell me what failed."},
          {"role": "assistant", "content": [
            {"type": "tool_use", "id": "toolu_01", "name": "run_tests", "input": {"package": "api"}}
          ]},
          {"role": "user", "content": [
            {
              "type": "tool_result",
              "tool_use_id": "toolu_01",
              "content": "Started job 12. The tests are still running.",
              "status": "running"
            }
          ]},
          {"role": "assistant", "content": [
            {"type": "text", "text": "The tests are running."},
            {"type": "tool_use", "id": "toolu_02", "name": "wait", "input": {}}
          ]},
          {"role": "user", "content": [
            {"type": "tool_result", "tool_use_id": "toolu_02", "content": "A result arrived."},
            {
              "type": "tool_result",
              "tool_use_id": "toolu_01",
              "content": "227 passed, 1 failed: test_login"
            }
          ]}
        ]
      }'
    ```
  </CodeGroupItem>

  ```bash CLI
  ant messages create <<'YAML'
  model: claude-opus-5-6
  max_tokens: 1024
  tools:
    - name: run_tests
      description: Run the test suite of one package. A run takes minutes.
      input_schema:
        type: object
        properties:
          package:
            type: string
        required:
          - package
    - type: wait_20261101
      name: wait
  messages:
    - role: user
      content: Run the tests of the api package and tell me what failed.
    - role: assistant
      content:
        - type: tool_use
          id: toolu_01
          name: run_tests
          input:
            package: api
    - role: user
      content:
        - type: tool_result
          tool_use_id: toolu_01
          content: Started job 12. The tests are still running.
          status: running
    - role: assistant
      content:
        - type: text
          text: The tests are running.
        - type: tool_use
          id: toolu_02
          name: wait
          input: {}
    - role: user
      content:
        - type: tool_result
          tool_use_id: toolu_02
          content: A result arrived.
        - type: tool_result
          tool_use_id: toolu_01
          content: "227 passed, 1 failed: test_login"
  YAML
  ```

  ```python Python
  client = anthropic.Anthropic()

  response = client.messages.create(
      model="claude-opus-5-6",
      max_tokens=1024,
      tools=[
          {
              "name": "run_tests",
              "description": "Run the test suite of one package. A run takes minutes.",
              "input_schema": {
                  "type": "object",
                  "properties": {"package": {"type": "string"}},
                  "required": ["package"],
              },
          },
          {"type": "wait_20261101", "name": "wait"},
      ],
      messages=[
          {
              "role": "user",
              "content": "Run the tests of the api package and tell me what failed.",
          },
          {
              "role": "assistant",
              "content": [
                  {
                      "type": "tool_use",
                      "id": "toolu_01",
                      "name": "run_tests",
                      "input": {"package": "api"},
                  }
              ],
          },
          # The first result, sent at once: the call is running
          {
              "role": "user",
              "content": [
                  {
                      "type": "tool_result",
                      "tool_use_id": "toolu_01",
                      "content": "Started job 12. The tests are still running.",
                      "status": "running",
                  }
              ],
          },
          {
              "role": "assistant",
              "content": [
                  {"type": "text", "text": "The tests are running."},
                  {"type": "tool_use", "id": "toolu_02", "name": "wait", "input": {}},
              ],
          },
          # Sent when the tests finished: the answer to wait and the late result
          {
              "role": "user",
              "content": [
                  {
                      "type": "tool_result",
                      "tool_use_id": "toolu_02",
                      "content": "A result arrived.",
                  },
                  {
                      "type": "tool_result",
                      "tool_use_id": "toolu_01",
                      "content": "227 passed, 1 failed: test_login",
                  },
              ],
          },
      ],
  )

  for block in response.content:
      if block.type == "text":
          print(block.text)
  ```

  ```typescript TypeScript
  const client = new Anthropic();

  const response = await client.messages.create({
    model: "claude-opus-5-6",
    max_tokens: 1024,
    tools: [
      {
        name: "run_tests",
        description: "Run the test suite of one package. A run takes minutes.",
        input_schema: {
          type: "object",
          properties: { package: { type: "string" } },
          required: ["package"]
        }
      },
      { type: "wait_20261101", name: "wait" }
    ],
    messages: [
      { role: "user", content: "Run the tests of the api package and tell me what failed." },
      {
        role: "assistant",
        content: [
          { type: "tool_use", id: "toolu_01", name: "run_tests", input: { package: "api" } }
        ]
      },
      // The first result, sent at once: the call is running
      {
        role: "user",
        content: [
          {
            type: "tool_result",
            tool_use_id: "toolu_01",
            content: "Started job 12. The tests are still running.",
            status: "running"
          }
        ]
      },
      {
        role: "assistant",
        content: [
          { type: "text", text: "The tests are running." },
          { type: "tool_use", id: "toolu_02", name: "wait", input: {} }
        ]
      },
      // Sent when the tests finished: the answer to wait and the late result
      {
        role: "user",
        content: [
          { type: "tool_result", tool_use_id: "toolu_02", content: "A result arrived." },
          {
            type: "tool_result",
            tool_use_id: "toolu_01",
            content: "227 passed, 1 failed: test_login"
          }
        ]
      }
    ]
  });

  for (const block of response.content) {
    if (block.type === "text") {
      console.log(block.text);
    }
  }
  ```

  ```csharp C#
  AnthropicClient client = new();

  var response = await client.Messages.Create(
      new MessageCreateParams
      {
          Model = Model.ClaudeOpus5_6,
          MaxTokens = 1024,
          Tools =
          [
              new Tool
              {
                  Name = "run_tests",
                  Description = "Run the test suite of one package. A run takes minutes.",
                  InputSchema = new()
                  {
                      Properties = new Dictionary<string, JsonElement>
                      {
                          ["package"] = JsonSerializer.SerializeToElement(new { type = "string" }),
                      },
                      Required = ["package"],
                  },
              },
              new WaitTool20261101(),
          ],
          Messages =
          [
              new UserMessageParam
              {
                  Content = "Run the tests of the api package and tell me what failed.",
              },
              new AssistantMessageParam
              {
                  Content = new List<ContentBlockParam>
                  {
                      new ToolUseBlockParam
                      {
                          ID = "toolu_01",
                          Name = "run_tests",
                          Input = new Dictionary<string, JsonElement>
                          {
                              ["package"] = JsonSerializer.SerializeToElement("api"),
                          },
                      },
                  },
              },
              // The first result, sent at once: the call is running
              new UserMessageParam
              {
                  Content = new List<ContentBlockParam>
                  {
                      new ToolResultBlockParam("toolu_01")
                      {
                          Content = "Started job 12. The tests are still running.",
                          Status = ToolResultBlockParamStatus.Running,
                      },
                  },
              },
              new AssistantMessageParam
              {
                  Content = new List<ContentBlockParam>
                  {
                      new TextBlockParam("The tests are running."),
                      new ToolUseBlockParam
                      {
                          ID = "toolu_02",
                          Name = "wait",
                          Input = new Dictionary<string, JsonElement>(),
                      },
                  },
              },
              // Sent when the tests finished: the answer to wait and the late result
              new UserMessageParam
              {
                  Content = new List<ContentBlockParam>
                  {
                      new ToolResultBlockParam("toolu_02") { Content = "A result arrived." },
                      new ToolResultBlockParam("toolu_01")
                      {
                          Content = "227 passed, 1 failed: test_login",
                      },
                  },
              },
          ],
      }
  );

  foreach (var block in response.Content)
  {
      if (block.TryPickText(out var textBlock))
      {
          Console.WriteLine(textBlock.Text);
      }
  }
  ```

  ```go Go
  client := anthropic.NewClient()

  response, err := client.Messages.New(context.Background(), anthropic.MessageNewParams{
  	Model:     anthropic.ModelClaudeOpus5_6,
  	MaxTokens: 1024,
  	Tools: []anthropic.ToolUnionParam{
  		{OfTool: &anthropic.ToolParam{
  			Name:        "run_tests",
  			Description: anthropic.String("Run the test suite of one package. A run takes minutes."),
  			InputSchema: anthropic.ToolInputSchemaParam{
  				Properties: map[string]any{"package": map[string]any{"type": "string"}},
  				Required:   []string{"package"},
  			},
  		}},
  		{OfWaitTool20261101: &anthropic.WaitTool20261101Param{}},
  	},
  	Messages: []anthropic.MessageParam{
  		anthropic.NewUserMessage(
  			anthropic.NewTextBlock("Run the tests of the api package and tell me what failed."),
  		),
  		anthropic.NewAssistantMessage(
  			anthropic.NewToolUseBlock("toolu_01", map[string]any{"package": "api"}, "run_tests"),
  		),
  		// The first result, sent at once: the call is running
  		anthropic.NewUserMessage(
  			anthropic.ContentBlockParamUnion{OfToolResult: &anthropic.ToolResultBlockParam{
  				ToolUseID: "toolu_01",
  				Content: []anthropic.ToolResultBlockParamContentUnion{
  					{OfText: &anthropic.TextBlockParam{Text: "Started job 12. The tests are still running."}},
  				},
  				Status: anthropic.ToolResultBlockParamStatusRunning,
  			}},
  		),
  		anthropic.NewAssistantMessage(
  			anthropic.NewTextBlock("The tests are running."),
  			anthropic.NewToolUseBlock("toolu_02", map[string]any{}, "wait"),
  		),
  		// Sent when the tests finished: the answer to wait and the late result
  		anthropic.NewUserMessage(
  			anthropic.ContentBlockParamUnion{OfToolResult: &anthropic.ToolResultBlockParam{
  				ToolUseID: "toolu_02",
  				Content: []anthropic.ToolResultBlockParamContentUnion{
  					{OfText: &anthropic.TextBlockParam{Text: "A result arrived."}},
  				},
  			}},
  			anthropic.ContentBlockParamUnion{OfToolResult: &anthropic.ToolResultBlockParam{
  				ToolUseID: "toolu_01",
  				Content: []anthropic.ToolResultBlockParamContentUnion{
  					{OfText: &anthropic.TextBlockParam{Text: "227 passed, 1 failed: test_login"}},
  				},
  			}},
  		),
  	},
  })
  if err != nil {
  	log.Fatal(err)
  }

  for _, block := range response.Content {
  	if textBlock, ok := block.AsAny().(anthropic.TextBlock); ok {
  		fmt.Println(textBlock.Text)
  	}
  }
  ```

  ```java Java
  import com.anthropic.models.messages.ContentBlockParam;
  // ...
  import com.anthropic.models.messages.Tool;
  import com.anthropic.models.messages.ToolResultBlockParam;
  import com.anthropic.models.messages.ToolUseBlockParam;
  import com.anthropic.models.messages.WaitTool20261101;
  // ...

  void main() {
      AnthropicClient client = AnthropicOkHttpClient.fromEnv();

      Message response = client.messages().create(MessageCreateParams.builder()
          .model(Model.CLAUDE_OPUS_5_6)
          .maxTokens(1024)
          .addTool(Tool.builder()
              .name("run_tests")
              .description("Run the test suite of one package. A run takes minutes.")
              .inputSchema(Tool.InputSchema.builder()
                  .properties(Tool.InputSchema.Properties.builder()
                      .putAdditionalProperty("package", JsonValue.from(Map.of("type", "string")))
                      .build())
                  .addRequired("package")
                  .build())
              .build())
          .addTool(WaitTool20261101.builder().build())
          .addUserMessage("Run the tests of the api package and tell me what failed.")
          .addAssistantMessageOfContentBlockParams(List.of(
              ContentBlockParam.ofToolUse(ToolUseBlockParam.builder()
                  .id("toolu_01")
                  .name("run_tests")
                  .input(ToolUseBlockParam.Input.builder()
                      .putAdditionalProperty("package", JsonValue.from("api"))
                      .build())
                  .build())))
          // The first result, sent at once: the call is running
          .addUserMessageOfContentBlockParams(List.of(
              ContentBlockParam.ofToolResult(ToolResultBlockParam.builder()
                  .toolUseId("toolu_01")
                  .content("Started job 12. The tests are still running.")
                  .status(ToolResultBlockParam.Status.RUNNING)
                  .build())))
          .addAssistantMessageOfContentBlockParams(List.of(
              ContentBlockParam.ofText("The tests are running."),
              ContentBlockParam.ofToolUse(ToolUseBlockParam.builder()
                  .id("toolu_02")
                  .name("wait")
                  .input(ToolUseBlockParam.Input.builder().build())
                  .build())))
          // Sent when the tests finished: the answer to wait and the late result
          .addUserMessageOfContentBlockParams(List.of(
              ContentBlockParam.ofToolResult(ToolResultBlockParam.builder()
                  .toolUseId("toolu_02")
                  .content("A result arrived.")
                  .build()),
              ContentBlockParam.ofToolResult(ToolResultBlockParam.builder()
                  .toolUseId("toolu_01")
                  .content("227 passed, 1 failed: test_login")
                  .build())))
          .build());

      response.content().stream()
          .flatMap(block -> block.text().stream())
          .forEach(textBlock -> IO.println(textBlock.text()));
  }
  ```

  ```php PHP
  use Anthropic\Messages\Model;
  use Anthropic\Messages\TextBlock;
  use Anthropic\Messages\TextBlockParam;
  use Anthropic\Messages\Tool;
  use Anthropic\Messages\ToolResultBlockParam;
  use Anthropic\Messages\ToolResultBlockParam\Status;
  use Anthropic\Messages\ToolUseBlockParam;
  use Anthropic\Messages\WaitTool20261101;

  $client = new Client();

  $response = $client->messages->create(
      model: Model::CLAUDE_OPUS_5_6,
      maxTokens: 1024,
      tools: [
          Tool::with(
              name: 'run_tests',
              description: 'Run the test suite of one package. A run takes minutes.',
              inputSchema: [
                  'type' => 'object',
                  'properties' => ['package' => ['type' => 'string']],
                  'required' => ['package'],
              ],
          ),
          WaitTool20261101::with(),
      ],
      messages: [
          ['role' => 'user', 'content' => 'Run the tests of the api package and tell me what failed.'],
          [
              'role' => 'assistant',
              'content' => [
                  ToolUseBlockParam::with(id: 'toolu_01', name: 'run_tests', input: ['package' => 'api']),
              ],
          ],
          // The first result, sent at once: the call is running
          [
              'role' => 'user',
              'content' => [
                  ToolResultBlockParam::with(
                      toolUseID: 'toolu_01',
                      content: 'Started job 12. The tests are still running.',
                      status: Status::RUNNING,
                  ),
              ],
          ],
          [
              'role' => 'assistant',
              'content' => [
                  TextBlockParam::with(text: 'The tests are running.'),
                  ToolUseBlockParam::with(id: 'toolu_02', name: 'wait', input: []),
              ],
          ],
          // Sent when the tests finished: the answer to wait and the late result
          [
              'role' => 'user',
              'content' => [
                  ToolResultBlockParam::with(toolUseID: 'toolu_02', content: 'A result arrived.'),
                  ToolResultBlockParam::with(toolUseID: 'toolu_01', content: '227 passed, 1 failed: test_login'),
              ],
          ],
      ],
  );

  foreach ($response->content as $block) {
      if ($block instanceof TextBlock) {
          echo $block->text, PHP_EOL;
      }
  }
  ```

  ```ruby Ruby
  client = Anthropic::Client.new

  response = client.messages.create(
    model: Anthropic::Model::CLAUDE_OPUS_5_6,
    max_tokens: 1024,
    tools: [
      {
        name: "run_tests",
        description: "Run the test suite of one package. A run takes minutes.",
        input_schema: {
          type: "object",
          properties: {package: {type: "string"}},
          required: ["package"]
        }
      },
      {type: "wait_20261101", name: "wait"}
    ],
    messages: [
      {role: "user", content: "Run the tests of the api package and tell me what failed."},
      {
        role: "assistant",
        content: [
          {type: "tool_use", id: "toolu_01", name: "run_tests", input: {package: "api"}}
        ]
      },
      # The first result, sent at once: the call is running
      {
        role: "user",
        content: [
          {
            type: "tool_result",
            tool_use_id: "toolu_01",
            content: "Started job 12. The tests are still running.",
            status: "running"
          }
        ]
      },
      {
        role: "assistant",
        content: [
          {type: "text", text: "The tests are running."},
          {type: "tool_use", id: "toolu_02", name: "wait", input: {}}
        ]
      },
      # Sent when the tests finished: the answer to wait and the late result
      {
        role: "user",
        content: [
          {type: "tool_result", tool_use_id: "toolu_02", content: "A result arrived."},
          {
            type: "tool_result",
            tool_use_id: "toolu_01",
            content: "227 passed, 1 failed: test_login"
          }
        ]
      }
    ]
  )

  response.content.each do |block|
    puts block.text if block.is_a?(Anthropic::Models::TextBlock)
  end
  ```

  ```rust Rust
  // cargo add anthropic schemars --features anthropic/schemars
  #[derive(JsonSchema)]
  struct RunTests {
      package: String,
  }

  #[tokio::main]
  async fn main() -> anthropic::Result<()> {
      let client = Client::from_env()?;

      let run_tests = Tool::for_type::<RunTests>("run_tests")
          .description("Run the test suite of one package. A run takes minutes.");
      let tools: [ToolUnion; 2] = [run_tests.into(), WaitTool20261101::new().into()];

      let run_tests_call = ToolUseBlockParam::builder()
          .id("toolu_01")
          .name("run_tests")
          .input(json!({ "package": "api" }))
          .build();
      // The first result, sent at once: the call is running
      let first_result = ToolResultBlockParam::new("toolu_01")
          .content("Started job 12. The tests are still running.")
          .status(ToolResultBlockParamStatus::Running);
      let wait_call = ToolUseBlockParam::builder()
          .id("toolu_02")
          .name("wait")
          .input(json!({}))
          .build();
      let wait_turn: [ContentBlockParam; 2] = [
          TextBlockParam::new("The tests are running.").into(),
          wait_call.into(),
      ];
      // Sent when the tests finished: the answer to wait and the late result
      let late_results = [
          ToolResultBlockParam::new("toolu_02").content("A result arrived."),
          ToolResultBlockParam::new("toolu_01").content("227 passed, 1 failed: test_login"),
      ];

      let messages = [
          MessageParam::user("Run the tests of the api package and tell me what failed."),
          MessageParam::assistant([run_tests_call]),
          MessageParam::user([first_result]),
          MessageParam::assistant(wait_turn),
          MessageParam::user(late_results),
      ];
      let params = MessageCreateParams::builder()
          .model(Model::ClaudeOpus5_6)
          .max_tokens(1024)
          .messages(messages)
          .tools(tools)
          .build();
      let response = client.messages().create(params).await?;

      println!("{}", response.text());
      Ok(())
  }
  ```
</CodeGroup>

Claude’s response reports which test failed.

## Next steps

<CardGroup cols={3}>
  <Card title="Troubleshooting tool use" icon="wrench" href="https://platform.claude.com/docs/en/agents-and-tools/tool-use/troubleshooting-tool-use">
    Fix tool-use errors that aren’t specific to async tools.
  </Card>

  <Card title="Parallel tool use" icon="grid" href="https://platform.claude.com/docs/en/agents-and-tools/tool-use/parallel-tool-use">
    Handle responses in which Claude calls several tools, some of which can be async.
  </Card>

  <Card title="Manage tool context" icon="hammer" href="https://platform.claude.com/docs/en/agents-and-tools/tool-use/manage-tool-context">
    Choose how to keep tools from filling the context window in a long conversation.
  </Card>
</CardGroup>