---
title: Manage async tool calls
url: https://platform.claude.com/docs/en/agents-and-tools/tool-use/manage-async-tool-calls
description: Send progress updates, show Claude's text to the user, and end an async tool call early.
---

A build has been running for 10 minutes. The user asks how far it got, and then cancels it.

This page covers the tasks that come up while an [async tool](https://platform.claude.com/docs/en/agents-and-tools/tool-use/async-tools) call is running. For the words that it uses, see [Terms](https://platform.claude.com/docs/en/agents-and-tools/tool-use/async-tools#terms) in Async tools.

## Before you begin

You need a tool loop that makes tool calls async, as [Make tool calls async](https://platform.claude.com/docs/en/agents-and-tools/tool-use/make-tool-calls-async) describes.

## Send progress updates

A [late result](https://platform.claude.com/docs/en/agents-and-tools/tool-use/make-tool-calls-async#send-a-late-result) can be a running result, which lets you send output while the work continues:

```json
{
  "type": "tool_result",
  "tool_use_id": "toolu_01",
  "content": "Job 12: 120 of 228 tests done so far. FAILED test_login",
  "status": "running"
}
```

In `content`, say that the work is still running. Apart from the job ID, send only the output that you haven’t sent. Each update costs a request and a response from Claude, so collect what arrives between requests and send it as one block.

If a running result already carried the last output, end the call with a final result that has short `content`, such as `Job 12 has finished.` The API accepts a `completed` result with no `content`, but Claude might call `wait` for more output.

## Show Claude’s text to the user

Claude’s text doesn’t always reach you as a `text` block. On some models, text that Claude writes before a tool call (including `wait`) can come back as a `thinking` block. At the default `thinking.display` on those models, the block is empty. For the models and the settings, see [Progress updates](https://platform.claude.com/docs/en/build-with-claude/thinking/progress-updates). There, a progress update is Claude’s own note, not a result that you send.

Claude can report on one call and then use `wait` for another, so the report is text before a tool call. If your application has to show such a report, give Claude a tool that sends the user a message:

* In the system prompt, tell Claude to use it for such reports and to reply in ordinary text when no call is running.
* As with the [wait tool](https://platform.claude.com/docs/en/agents-and-tools/tool-use/make-tool-calls-async#declare-the-wait-tool), declare it in `tools` on the first request.

For a sample tool, see [Create a send-to-user tool](https://platform.claude.com/docs/en/build-with-claude/prompt-engineering/prompting-claude-fable-5#create-a-send-to-user-tool) in Prompting Claude Fable 5. The sample tool there isn’t specific to that model. For Claude Opus 5.5 and Claude Sonnet 5.5, see User-facing progress updates in [Prompting Claude Opus 5.5](https://platform.claude.com/docs/en/build-with-claude/prompt-engineering/prompting-claude-opus-5-5#user-facing-progress-updates) or [Prompting Claude Sonnet 5.5](https://platform.claude.com/docs/en/build-with-claude/prompt-engineering/prompting-claude-sonnet-5-5#user-facing-progress-updates).

This tool and the text that [Answer a wait call](https://platform.claude.com/docs/en/agents-and-tools/tool-use/make-tool-calls-async#answer-a-wait-call) recommends make it more likely that your application gets Claude’s reply or report. Claude can still write text and then call `wait`. The recommended text helps less on Claude Fable 5 than on the other models.

## End a call early

Your application can stop work on a conversation while a call is running. For example, it might stop when the user cancels or the process shuts down. The API never requires a call to end. But if you send the conversation again later, the call’s latest result still says `running`, and Claude might wait for a result that never arrives.

Unless you can still send the call’s real outcome, end the call:

1. Write a `failed` result. Start its `content` with what identifies the work, such as the job ID. Then, add any output that you haven’t sent. End with `This tool call was stopped before it finished. Its outcome is unknown.`
2. Add the result to `messages`. If no response from Claude follows the call’s last result in `messages`, [replace the last result](https://platform.claude.com/docs/en/agents-and-tools/tool-use/manage-async-tool-calls#after-a-response-that-you-leave-out) instead of adding a second one. If that result is a progress update, keep its output in the new result, or it’s lost.
3. If the last response in `messages` has a `tool_use` block with no result, such as a held wait call, answer it in the same message. As [Answer a wait call](https://platform.claude.com/docs/en/agents-and-tools/tool-use/make-tool-calls-async#answer-a-wait-call) recommends, answer a wait call with `A result arrived.`

A `failed` result only tells Claude that the call has ended. It doesn’t stop the work itself, so stop that in your own code.

If you’ve stopped work on the conversation, you don’t need to send a request for this. The result takes effect the next time you send the conversation. To end one call while the conversation continues, send the result in your next request. If the last response has a server tool call or an MCP connector call with no result, follow [With server tools in the request](https://platform.claude.com/docs/en/agents-and-tools/tool-use/async-tools-with-other-features#with-server-tools-in-the-request).

## Special cases

### After a response that you leave out

You might leave a response out of `messages`. For example, [the response is empty](https://platform.claude.com/docs/en/agents-and-tools/tool-use/make-tool-calls-async#if-the-response-is-empty), or `max_tokens` cut it off in the middle of a tool call. The `user` message that you sent last is then still the end of `messages`, so a new result goes in that same message. A message can contain only one result for each call. So what you do with a call’s new result depends on what the message contains for that call:

| In the message | New result | What to do |
| ----- | ----- | ----- |
| Nothing for the call | Running or final | Add the new result to the message. |
| The call’s first running result | Final | Replace the block with the new result alone. Keep what identifies the work, such as the job ID, in the new result. |
| The call’s first running result | Running | Leave the block as it is and don’t send the new output yet. |
| A progress update | Running or final | Replace the block with one that has the output of both and the `status` of the new result. Otherwise, the update’s output is lost. |

The two kinds of block differ for these reasons:

* **A first running result:** Output doesn’t belong in a [first running result](https://platform.claude.com/docs/en/agents-and-tools/tool-use/make-tool-calls-async#answer-a-call-with-a-running-result). For a final result, the API accepts one block with the text of both. But in this block, text that says that the work is still running can lead Claude to call `wait` and not report the outcome.
* **A progress update:** Words such as “so far” can stay in the block because the API tells Claude a late result’s `status`.

If the message has the call’s first running result and the new result is also running, keep waiting and send the new output in the call’s final result. To send it sooner, send the request again and send the output as a late result after Claude’s response.

Leave the message’s other blocks as they are. Even beside a new result, a wait call’s answer stays too: it says how that wait ended.

For example, Claude answers the first running result of job 12 with an empty response, and then the job finishes. The last message becomes:

```json
{
  "role": "user",
  "content": [
    {
      "type": "tool_result",
      "tool_use_id": "toolu_01",
      "content": "Job 12: 227 passed, 1 failed: test_login"
    }
  ]
}
```

On a [message thread](https://platform.claude.com/docs/en/agents-and-tools/tool-use/async-tools-with-other-features#async-tools-on-a-message-thread), a later request can’t change an earlier message. Edit your own copy and [replay the conversation](https://platform.claude.com/docs/en/build-with-claude/message-threads#recover) in a new thread.
