---
title: Fine-grained tool streaming
url: https://platform.claude.com/docs/en/agents-and-tools/tool-use/fine-grained-tool-streaming
description: Stream tool inputs without server-side JSON buffering for latency-sensitive applications.
featureMetadata:
  status: stable
  zdr:
    eligibility: eligible
    note: Restrictions apply to [Covered Models](https://platform.claude.com/docs/en/manage-claude/api-and-data-retention#model-specific-data-retention-requirements).
  supportedModels:
    - claude-fable-5-2
    - claude-mythos-5-2
    - claude-fable-5-1
    - claude-mythos-5-1
    - claude-fable-5
    - claude-mythos-5
    - claude-mythos-preview
    - claude-opus-5-6
    - claude-opus-5-5
    - claude-opus-5
    - claude-sonnet-5-6
    - claude-sonnet-5-5
    - claude-sonnet-5
    - claude-haiku-5-5
    - claude-haiku-4-5-20251001
    - claude-opus-4-8
    - claude-opus-4-7
    - claude-opus-4-6
    - claude-sonnet-4-6
    - claude-opus-4-5-20251101
  supportedPlatforms:
    Claude API: stable
    Amazon Bedrock: stable
    Amazon Bedrock (bedrock-runtime): stable
    Claude Platform on AWS: stable
    Claude Models on Google Cloud (Anthropic managed): stable
    Claude Models on Google Cloud (Google managed): stable
    Microsoft Foundry: stable
---

Fine-grained tool streaming delivers a tool’s input to your client as Claude generates it, without server-side buffering or JSON validation. Skipping the buffering step reduces the time to the first fragment of a large parameter, such as a document or a block of code, and the fragments arrive through the same [Streaming messages](https://platform.claude.com/docs/en/build-with-claude/streaming) events as standard tool use.

<Warning>
  Because the API does not buffer or validate a tool’s input before streaming it, you might receive partial or invalid JSON. A response that ends with the [stop reason](https://platform.claude.com/docs/en/build-with-claude/handling-stop-reasons) `max_tokens` can also cut a parameter off midway. Accumulate the fragments, guard the parse, and see [Handling invalid JSON in tool responses](https://platform.claude.com/docs/en/agents-and-tools/tool-use/fine-grained-tool-streaming#handling-invalid-json-in-tool-responses) for how to return unparseable input to Claude.
</Warning>

## How to use fine-grained tool streaming

Set `eager_input_streaming` to `true` on each user-defined tool that needs fine-grained streaming, and [enable streaming](https://platform.claude.com/docs/en/build-with-claude/streaming) on your request.

The `eager_input_streaming` field is optional. Setting it to `true` turns on fine-grained streaming for that tool, and omitting it gives you standard buffered streaming, in which the API buffers and validates each parameter value before streaming it back. The exception is a request that sends the `fine-grained-tool-streaming-2025-05-14` beta header, which turns fine-grained streaming on for tools that leave the field unset. The per-tool field replaces that header, and an explicit `false` keeps buffered streaming for a tool even when a request sends it. The header cannot be combined with a [computer use](https://platform.claude.com/docs/en/agents-and-tools/tool-use/computer-use-tool) or [browser use](https://platform.claude.com/docs/en/agents-and-tools/tool-use/browser-use-tool) toolset entry: the API rejects a request that sends both, so remove the header and set `eager_input_streaming` on the user-defined tools that need it. See [Tool reference](https://platform.claude.com/docs/en/agents-and-tools/tool-use/tool-reference) for the field definition.

The following example turns on fine-grained streaming for a `make_file` tool and asks Claude for a long poem, so the tool input is large enough to watch it stream in:

<CodeGroup>
  ```bash cURL
  curl https://api.anthropic.com/v1/messages \
    -H "content-type: application/json" \
    -H "x-api-key: $ANTHROPIC_API_KEY" \
    -H "anthropic-version: 2026-10-21" \
    -d '{
      "model": "claude-opus-5-6",
      "max_tokens": 65536,
      "tools": [
        {
          "name": "make_file",
          "description": "Write text to a file",
          "eager_input_streaming": true,
          "input_schema": {
            "type": "object",
            "properties": {
              "filename": {
                "type": "string",
                "description": "The filename to write text to"
              },
              "lines_of_text": {
                "type": "array",
                "description": "An array of lines of text to write to the file"
              }
            },
            "required": ["filename", "lines_of_text"]
          }
        }
      ],
      "messages": [
        {
          "role": "user",
          "content": "Can you write a long poem and make a file called poem.txt?"
        }
      ],
      "stream": true
    }'
  ```

  ```bash CLI
  ant messages create --stream <<'YAML'
  model: claude-opus-5-6
  max_tokens: 65536
  tools:
    - name: make_file
      description: Write text to a file
      eager_input_streaming: true
      input_schema:
        type: object
        properties:
          filename:
            type: string
            description: The filename to write text to
          lines_of_text:
            type: array
            description: An array of lines of text to write to the file
        required:
          - filename
          - lines_of_text
  messages:
    - role: user
      content: Can you write a long poem and make a file called poem.txt?
  YAML
  ```

  ```python Python
  client = anthropic.Anthropic()

  with client.messages.stream(
      max_tokens=65536,
      model="claude-opus-5-6",
      tools=[
          {
              "name": "make_file",
              "description": "Write text to a file",
              "eager_input_streaming": True,
              "input_schema": {
                  "type": "object",
                  "properties": {
                      "filename": {
                          "type": "string",
                          "description": "The filename to write text to",
                      },
                      "lines_of_text": {
                          "type": "array",
                          "description": "An array of lines of text to write to the file",
                      },
                  },
                  "required": ["filename", "lines_of_text"],
              },
          }
      ],
      messages=[
          {
              "role": "user",
              "content": "Can you write a long poem and make a file called poem.txt?",
          }
      ],
  ) as stream:
      for event in stream:
          if event.type == "input_json":
              print(event.partial_json, end="", flush=True)
      final_message = stream.get_final_message()

  print()
  for block in final_message.content:
      if block.type == "tool_use":
          print(f"Complete tool input: {block.input}")
  ```

  ```typescript TypeScript
  const client = new Anthropic();

  const stream = client.messages.stream({
    model: "claude-opus-5-6",
    max_tokens: 65536,
    tools: [
      {
        name: "make_file",
        description: "Write text to a file",
        eager_input_streaming: true,
        input_schema: {
          type: "object",
          properties: {
            filename: {
              type: "string",
              description: "The filename to write text to"
            },
            lines_of_text: {
              type: "array",
              description: "An array of lines of text to write to the file"
            }
          },
          required: ["filename", "lines_of_text"]
        }
      }
    ],
    messages: [
      {
        role: "user",
        content: "Can you write a long poem and make a file called poem.txt?"
      }
    ]
  });

  stream.on("inputJson", (partialJson) => {
    process.stdout.write(partialJson);
  });

  const message = await stream.finalMessage();
  console.log();
  for (const block of message.content) {
    if (block.type === "tool_use") {
      console.log("Complete tool input:", block.input);
    }
  }
  ```

  ```csharp C#
  AnthropicClient client = new();

  MessageCreateParams parameters = new()
  {
      Model = Model.ClaudeOpus5_6,
      MaxTokens = 65536,
      Tools =
      [
          new Tool
          {
              Name = "make_file",
              Description = "Write text to a file",
              EagerInputStreaming = true,
              InputSchema = new InputSchema
              {
                  Properties = new Dictionary<string, JsonElement>
                  {
                      ["filename"] = JsonSerializer.SerializeToElement(
                          new { type = "string", description = "The filename to write text to" }
                      ),
                      ["lines_of_text"] = JsonSerializer.SerializeToElement(
                          new { type = "array", description = "An array of lines of text to write to the file" }
                      ),
                  },
                  Required = ["filename", "lines_of_text"],
              },
          },
      ],
      Messages =
      [
          new UserMessageParam
          {
              Content = "Can you write a long poem and make a file called poem.txt?",
          },
      ],
  };

  // The C# example assembles the input itself: content block index -> accumulated JSON
  var toolInputs = new Dictionary<long, StringBuilder>();

  await foreach (var streamEvent in client.Messages.CreateStreaming(parameters))
  {
      if (
          streamEvent.TryPickContentBlockStart(out var start)
          && start.ContentBlock.TryPickToolUse(out _)
      )
      {
          toolInputs[start.Index] = new StringBuilder();
      }
      else if (
          streamEvent.TryPickContentBlockDelta(out var delta)
          && delta.Delta.TryPickInputJson(out var inputJson)
      )
      {
          Console.Write(inputJson.PartialJson);
          toolInputs[delta.Index].Append(inputJson.PartialJson);
      }
  }

  Console.WriteLine();
  foreach (var accumulatedInput in toolInputs.Values)
  {
      Console.WriteLine($"Complete tool input: {accumulatedInput}");
  }
  ```

  ```go Go
  client := anthropic.NewClient()

  makeFileTool := anthropic.ToolParam{
  	Name:                "make_file",
  	Description:         anthropic.String("Write text to a file"),
  	EagerInputStreaming: anthropic.Bool(true),
  	InputSchema: anthropic.ToolInputSchemaParam{
  		Properties: map[string]any{
  			"filename": map[string]any{
  				"type":        "string",
  				"description": "The filename to write text to",
  			},
  			"lines_of_text": map[string]any{
  				"type":        "array",
  				"description": "An array of lines of text to write to the file",
  			},
  		},
  		Required: []string{"filename", "lines_of_text"},
  	},
  }

  stream := client.Messages.NewStreaming(context.Background(), anthropic.MessageNewParams{
  	Model:     anthropic.ModelClaudeOpus5_6,
  	MaxTokens: 65536,
  	Tools:     []anthropic.ToolUnionParam{{OfTool: &makeFileTool}},
  	Messages: []anthropic.MessageParam{
  		anthropic.NewUserMessage(anthropic.NewTextBlock(
  			"Can you write a long poem and make a file called poem.txt?",
  		)),
  	},
  })

  message := anthropic.Message{}
  for stream.Next() {
  	event := stream.Current()
  	if err := message.Accumulate(event); err != nil {
  		panic(err)
  	}
  	if delta, ok := event.AsAny().(anthropic.ContentBlockDeltaEvent); ok {
  		if inputJSON, ok := delta.Delta.AsAny().(anthropic.InputJSONDelta); ok {
  			fmt.Print(inputJSON.PartialJSON)
  		}
  	}
  }
  if err := stream.Err(); err != nil {
  	panic(err)
  }

  fmt.Println()
  for _, block := range message.Content {
  	if toolUse, ok := block.AsAny().(anthropic.ToolUseBlock); ok {
  		fmt.Printf("Complete tool input: %s\n", toolUse.Input)
  	}
  }
  ```

  ```java Java
  AnthropicClient client = AnthropicOkHttpClient.fromEnv();

  Tool makeFileTool = Tool.builder()
      .name("make_file")
      .description("Write text to a file")
      .eagerInputStreaming(true)
      .inputSchema(Tool.InputSchema.builder()
          .properties(Tool.InputSchema.Properties.builder()
              .putAdditionalProperty("filename", JsonValue.from(Map.of(
                  "type", "string",
                  "description", "The filename to write text to")))
              .putAdditionalProperty("lines_of_text", JsonValue.from(Map.of(
                  "type", "array",
                  "description", "An array of lines of text to write to the file")))
              .build())
          .addRequired("filename")
          .addRequired("lines_of_text")
          .build())
      .build();

  MessageCreateParams params = MessageCreateParams.builder()
      .model(Model.CLAUDE_OPUS_5_6)
      .maxTokens(65536L)
      .addTool(makeFileTool)
      .addUserMessage("Can you write a long poem and make a file called poem.txt?")
      .build();

  MessageAccumulator accumulator = MessageAccumulator.create();

  try (StreamResponse<RawMessageStreamEvent> streamResponse =
          client.messages().createStreaming(params)) {
      streamResponse.stream().forEach(event -> {
          accumulator.accumulate(event);
          if (event.isContentBlockDelta()) {
              var delta = event.asContentBlockDelta().delta();
              if (delta.isInputJson()) {
                  IO.print(delta.asInputJson().partialJson());
              }
          }
      });
  }

  IO.println("");
  accumulator.message().content().forEach(block ->
      block.toolUse().ifPresent(toolUse ->
          IO.println("Complete tool input: " + toolUse._input())));
  ```

  ```php PHP
  use Anthropic\Client;
  use Anthropic\Messages\InputJSONDelta;
  use Anthropic\Messages\Model;
  use Anthropic\Messages\RawContentBlockDeltaEvent;
  use Anthropic\Messages\RawContentBlockStartEvent;
  use Anthropic\Messages\ToolUseBlock;

  $client = new Client();

  $stream = $client->messages->createStream(
      maxTokens: 65536,
      model: Model::CLAUDE_OPUS_5_6,
      tools: [
          [
              'name' => 'make_file',
              'description' => 'Write text to a file',
              'eager_input_streaming' => true,
              'input_schema' => [
                  'type' => 'object',
                  'properties' => [
                      'filename' => [
                          'type' => 'string',
                          'description' => 'The filename to write text to',
                      ],
                      'lines_of_text' => [
                          'type' => 'array',
                          'description' => 'An array of lines of text to write to the file',
                      ],
                  ],
                  'required' => ['filename', 'lines_of_text'],
              ],
          ],
      ],
      messages: [
          [
              'role' => 'user',
              'content' => 'Can you write a long poem and make a file called poem.txt?',
          ],
      ],
  );

  // The PHP example assembles the input itself: index => accumulated JSON string
  $toolInputs = [];

  foreach ($stream as $event) {
      switch (true) {
          case $event instanceof RawContentBlockStartEvent:
              if ($event->contentBlock instanceof ToolUseBlock) {
                  $toolInputs[$event->index] = '';
              }
              break;
          case $event instanceof RawContentBlockDeltaEvent:
              if ($event->delta instanceof InputJSONDelta) {
                  echo $event->delta->partialJSON;
                  $toolInputs[$event->index] .= $event->delta->partialJSON;
              }
              break;
      }
  }

  echo "\n";
  foreach ($toolInputs as $toolInput) {
      echo "Complete tool input: {$toolInput}\n";
  }
  ```

  ```ruby Ruby
  client = Anthropic::Client.new

  stream = client.messages.stream(
    model: Anthropic::Models::Model::CLAUDE_OPUS_5_6,
    max_tokens: 65_536,
    tools: [
      {
        name: "make_file",
        description: "Write text to a file",
        eager_input_streaming: true,
        input_schema: {
          type: "object",
          properties: {
            filename: {
              type: "string",
              description: "The filename to write text to"
            },
            lines_of_text: {
              type: "array",
              description: "An array of lines of text to write to the file"
            }
          },
          required: ["filename", "lines_of_text"]
        }
      }
    ],
    messages: [
      {
        role: "user",
        content: "Can you write a long poem and make a file called poem.txt?"
      }
    ]
  )

  stream.each do |event|
    print event.partial_json if event.is_a?(Anthropic::Streaming::InputJsonEvent)
  end

  puts
  stream.accumulated_message.content.each do |block|
    puts "Complete tool input: #{block.input}" if block.type == :tool_use
  end
  ```

  ```rust Rust
  // cargo add anthropic schemars --features anthropic/schemars
  #[derive(JsonSchema)]
  struct MakeFile {
      /// The filename to write text to
      filename: String,
      /// An array of lines of text to write to the file
      lines_of_text: Vec<String>,
  }

  #[tokio::main]
  async fn main() -> anthropic::Result<()> {
      let client = Client::from_env()?;

      let make_file = Tool::for_type::<MakeFile>("make_file")
          .description("Write text to a file")
          .eager_input_streaming(true);

      let question = MessageParam::user("Can you write a long poem and make a file called poem.txt?");
      let params = MessageCreateParams::builder()
          .model(Model::ClaudeOpus5_6)
          .max_tokens(65536)
          .messages([question])
          .add_tool(make_file)
          .build();

      let mut stream = client.messages().create_stream(params).accumulate().await?;
      while let Some(event) = stream.try_next().await? {
          if let MessageStreamEvent::ContentBlockDelta(event) = event
              && let ContentBlockDelta::InputJson(delta) = event.delta
          {
              print!("{}", delta.partial_json);
              std::io::stdout().flush()?;
          }
      }
      let final_message = stream.final_message().await?;

      println!();
      for call in final_message.tool_uses() {
          println!("Complete tool input: {}", call.input);
      }
      Ok(())
  }
  ```
</CodeGroup>

Each input fragment arrives the moment Claude writes it, and the fragments join into the full tool input, so the poem arrives piece by piece:

```text wrap
{"filename": "poem.txt", "lines_of_text": ["The Wanderer's Journey", "", "I.", "", "Beneath the vast and star-strewn sky,", "Where silver moonbeams softly lie,", ...
Complete tool input: {"filename": "poem.txt", "lines_of_text": ["The Wanderer's Journey", ...]}
```

Without `eager_input_streaming`, the API buffers and validates each parameter value before streaming it back, so nothing prints for a large parameter until Claude has finished generating it. With it, fragments arrive from the moment Claude starts the parameter, and they are typically longer, with fewer mid-word breaks.

The input of a [strict tool](https://platform.claude.com/docs/en/agents-and-tools/tool-use/strict-tool-use) can arrive in larger parts or all at once at the end of the call. This happens even with fine-grained streaming on. The call’s block can stay open with its input cut short, so run the tool only when the stop reason is `tool_use`. Don’t send an open block back in your next request. See [Streaming strict tool calls](https://platform.claude.com/docs/en/agents-and-tools/tool-use/strict-tool-use#streaming-strict-tool-calls).

## Accumulating tool input deltas

The accumulation contract is the same as for standard tool-use streaming, so this section applies with and without `eager_input_streaming`. See [Input JSON delta](https://platform.claude.com/docs/en/build-with-claude/streaming#input-json-delta) in Streaming messages for the event format. Fine-grained tool streaming changes what you can assume about the result: the server streams fragments without validating them, so the accumulated string might not be valid JSON.

When a `tool_use` content block streams, the initial `content_block_start` event contains `input: {}` (an empty object). This is a placeholder. The actual input arrives as a series of `input_json_delta` events, each carrying a `partial_json` string fragment. To assemble the full input, concatenate these fragments and parse the result when the block closes.

Where your SDK provides an accumulator helper, it handles this for you. Use the manual pattern when your SDK has no helper or when you want full control over how the input is assembled.

The accumulation contract:

1. On `content_block_start` with `type: "tool_use"`, initialize an empty string: `input_json = ""`.
2. For each `content_block_delta` with `type: "input_json_delta"`, append: `input_json += event.delta.partial_json`.
3. On `content_block_stop`, parse the accumulated string.

Guard the parse, as the following SDK example does. A response can also stop at `max_tokens` midway through a parameter. Check the [stop reason](https://platform.claude.com/docs/en/build-with-claude/handling-stop-reasons) and decide whether to retry the request with a higher `max_tokens` or repair the partial input.

The type mismatch between the initial `input: {}` (object) and `partial_json` (string) is by design. The empty object marks the slot in the content array. The delta strings build the real value.

<CodeGroup exclude="shell">
  <CodeGroupItem language="cURL">
    Accumulating the input fragments of each `tool_use` block needs more logic than a single shell command. Use the [Anthropic SDK](https://platform.claude.com/docs/en/cli-sdks-libraries/overview) for this. To see the raw fragments as they stream, run the request in [How to use fine-grained tool streaming](https://platform.claude.com/docs/en/agents-and-tools/tool-use/fine-grained-tool-streaming#how-to-use-fine-grained-tool-streaming).
  </CodeGroupItem>

  <CodeGroupItem language="CLI">
    Accumulating the input fragments of each `tool_use` block needs more logic than a single shell command. Use the [Anthropic SDK](https://platform.claude.com/docs/en/cli-sdks-libraries/overview) for this. To see the raw fragments as they stream, run the request in [How to use fine-grained tool streaming](https://platform.claude.com/docs/en/agents-and-tools/tool-use/fine-grained-tool-streaming#how-to-use-fine-grained-tool-streaming).
  </CodeGroupItem>

  ```python Python
  client = anthropic.Anthropic()

  tool_inputs: dict[int, str] = {}  # index -> accumulated JSON string

  with client.messages.stream(
      model="claude-opus-5-6",
      max_tokens=1024,
      tools=[
          {
              "name": "get_weather",
              "description": "Get current weather for a city",
              "eager_input_streaming": True,
              "input_schema": {
                  "type": "object",
                  "properties": {"city": {"type": "string"}},
                  "required": ["city"],
              },
          }
      ],
      messages=[{"role": "user", "content": "Weather in Paris?"}],
  ) as stream:
      for event in stream:
          match event.type:
              case "content_block_start" if event.content_block.type == "tool_use":
                  tool_inputs[event.index] = ""
              case "content_block_delta" if event.delta.type == "input_json_delta":
                  tool_inputs[event.index] += event.delta.partial_json
              case "content_block_stop" if event.index in tool_inputs:
                  raw_input = tool_inputs[event.index]
                  try:
                      parsed = json.loads(raw_input)
                  except json.JSONDecodeError:
                      # The accumulated string is not guaranteed to be valid JSON.
                      # See "Handling invalid JSON in tool responses" on this page.
                      print(f"Invalid tool input: {raw_input}")
                  else:
                      print(f"Tool input: {parsed}")
  ```

  ```typescript TypeScript
  const client = new Anthropic();

  const toolInputs = new Map<number, string>();

  const stream = client.messages.stream({
    model: "claude-opus-5-6",
    max_tokens: 1024,
    tools: [
      {
        name: "get_weather",
        description: "Get current weather for a city",
        eager_input_streaming: true,
        input_schema: {
          type: "object",
          properties: { city: { type: "string" } },
          required: ["city"]
        }
      }
    ],
    messages: [{ role: "user", content: "Weather in Paris?" }]
  });

  for await (const event of stream) {
    switch (event.type) {
      case "content_block_start":
        if (event.content_block.type === "tool_use") {
          toolInputs.set(event.index, "");
        }
        break;
      case "content_block_delta":
        if (event.delta.type === "input_json_delta") {
          toolInputs.set(
            event.index,
            (toolInputs.get(event.index) ?? "") + event.delta.partial_json
          );
        }
        break;
      case "content_block_stop":
        if (toolInputs.has(event.index)) {
          const rawInput = toolInputs.get(event.index)!;
          try {
            console.log("Tool input:", JSON.parse(rawInput));
          } catch {
            // The accumulated string is not guaranteed to be valid JSON.
            // See "Handling invalid JSON in tool responses" on this page.
            console.log("Invalid tool input:", rawInput);
          }
        }
        break;
    }
  }
  ```

  ```csharp C#
  AnthropicClient client = new();

  MessageCreateParams parameters = new()
  {
      Model = Model.ClaudeOpus5_6,
      MaxTokens = 1024,
      Tools =
      [
          new Tool
          {
              Name = "get_weather",
              Description = "Get current weather for a city",
              EagerInputStreaming = true,
              InputSchema = new InputSchema
              {
                  Properties = new Dictionary<string, JsonElement>
                  {
                      ["city"] = JsonSerializer.SerializeToElement(new { type = "string" }),
                  },
                  Required = ["city"],
              },
          },
      ],
      Messages = [new UserMessageParam { Content = "Weather in Paris?" }],
  };

  // Block index -> accumulated JSON fragments
  // This example accumulates the deltas manually to show the raw stream;
  // the SDK's MessageContentAggregator can also accumulate tool input automatically.
  var toolInputs = new Dictionary<long, StringBuilder>();

  await foreach (var streamEvent in client.Messages.CreateStreaming(parameters))
  {
      if (
          streamEvent.TryPickContentBlockStart(out var start)
          && start.ContentBlock.TryPickToolUse(out _)
      )
      {
          toolInputs[start.Index] = new StringBuilder();
      }
      else if (
          streamEvent.TryPickContentBlockDelta(out var delta)
          && delta.Delta.TryPickInputJson(out var inputJson)
      )
      {
          toolInputs[delta.Index].Append(inputJson.PartialJson);
      }
      else if (
          streamEvent.TryPickContentBlockStop(out var stop)
          && toolInputs.TryGetValue(stop.Index, out var accumulated)
      )
      {
          try
          {
              using var parsed = JsonDocument.Parse(accumulated.ToString());
              Console.WriteLine($"Tool input: {parsed.RootElement}");
          }
          catch (JsonException)
          {
              // The accumulated string is not guaranteed to be valid JSON.
              // See "Handling invalid JSON in tool responses" on this page.
              Console.WriteLine($"Invalid tool input: {accumulated}");
          }
      }
  }
  ```

  ```go Go
  client := anthropic.NewClient()

  toolInputs := map[int64]string{} // content block index -> accumulated JSON

  stream := client.Messages.NewStreaming(context.Background(), anthropic.MessageNewParams{
  	Model:     anthropic.ModelClaudeOpus5_6,
  	MaxTokens: 1024,
  	Tools: []anthropic.ToolUnionParam{{
  		OfTool: &anthropic.ToolParam{
  			Name:                "get_weather",
  			Description:         anthropic.String("Get current weather for a city"),
  			EagerInputStreaming: anthropic.Bool(true),
  			InputSchema: anthropic.ToolInputSchemaParam{
  				Properties: map[string]any{
  					"city": map[string]any{"type": "string"},
  				},
  				Required: []string{"city"},
  			},
  		},
  	}},
  	Messages: []anthropic.MessageParam{
  		anthropic.NewUserMessage(anthropic.NewTextBlock("Weather in Paris?")),
  	},
  })

  for stream.Next() {
  	switch event := stream.Current().AsAny().(type) {
  	case anthropic.ContentBlockStartEvent:
  		if _, ok := event.ContentBlock.AsAny().(anthropic.ToolUseBlock); ok {
  			toolInputs[event.Index] = ""
  		}
  	case anthropic.ContentBlockDeltaEvent:
  		if delta, ok := event.Delta.AsAny().(anthropic.InputJSONDelta); ok {
  			toolInputs[event.Index] += delta.PartialJSON
  		}
  	case anthropic.ContentBlockStopEvent:
  		if accumulated, ok := toolInputs[event.Index]; ok {
  			var parsed map[string]any
  			if err := json.Unmarshal([]byte(accumulated), &parsed); err != nil {
  				// The accumulated string is not guaranteed to be valid JSON.
  				// See "Handling invalid JSON in tool responses" on this page.
  				fmt.Println("Invalid tool input:", accumulated)
  			} else {
  				fmt.Println("Tool input:", parsed)
  			}
  		}
  	}
  }
  if err := stream.Err(); err != nil {
  	panic(err)
  }
  ```

  ```java Java
  AnthropicClient client = AnthropicOkHttpClient.fromEnv();
  ObjectMapper objectMapper = new ObjectMapper();

  Tool weatherTool = Tool.builder()
      .name("get_weather")
      .description("Get current weather for a city")
      .eagerInputStreaming(true)
      .inputSchema(Tool.InputSchema.builder()
          .properties(Tool.InputSchema.Properties.builder()
              .putAdditionalProperty("city", JsonValue.from(Map.of("type", "string")))
              .build())
          .addRequired("city")
          .build())
      .build();

  MessageCreateParams createParams = MessageCreateParams.builder()
      .model(Model.CLAUDE_OPUS_5_6)
      .maxTokens(1024)
      .addTool(weatherTool)
      .addUserMessage("Weather in Paris?")
      .build();

  // Content block index -> accumulated tool input JSON
  Map<Long, StringBuilder> toolInputs = new HashMap<>();

  try (StreamResponse<RawMessageStreamEvent> streamResponse = client.messages().createStreaming(createParams)) {
      for (RawMessageStreamEvent event : streamResponse) {
          switch (event.type().value()) {
              case CONTENT_BLOCK_START -> {
                  var blockStart = event.asContentBlockStart();
                  if (blockStart.contentBlock().isToolUse()) {
                      toolInputs.put(blockStart.index(), new StringBuilder());
                  }
              }
              case CONTENT_BLOCK_DELTA -> {
                  var blockDelta = event.asContentBlockDelta();
                  if (blockDelta.delta().isInputJson() && toolInputs.containsKey(blockDelta.index())) {
                      toolInputs.get(blockDelta.index()).append(blockDelta.delta().asInputJson().partialJson());
                  }
              }
              case CONTENT_BLOCK_STOP -> {
                  var blockStop = event.asContentBlockStop();
                  if (toolInputs.containsKey(blockStop.index())) {
                      String accumulated = toolInputs.get(blockStop.index()).toString();
                      try {
                          IO.println("Tool input: " + objectMapper.readTree(accumulated));
                      } catch (JsonProcessingException e) {
                          // The accumulated string is not guaranteed to be valid JSON.
                          // See "Handling invalid JSON in tool responses" on this page.
                          IO.println("Invalid tool input: " + accumulated);
                      }
                  }
              }
          }
      }
  }
  ```

  ```php PHP
  use Anthropic\Client;
  use Anthropic\Messages\InputJSONDelta;
  use Anthropic\Messages\Model;
  use Anthropic\Messages\RawContentBlockDeltaEvent;
  use Anthropic\Messages\RawContentBlockStartEvent;
  use Anthropic\Messages\RawContentBlockStopEvent;
  use Anthropic\Messages\ToolUseBlock;

  $client = new Client();

  // The PHP SDK does not provide a stream accumulator for tool input;
  // the manual pattern shown here is the supported approach.
  $toolInputs = []; // index => accumulated JSON string

  $stream = $client->messages->createStream(
      maxTokens: 1024,
      model: Model::CLAUDE_OPUS_5_6,
      tools: [
          [
              'name' => 'get_weather',
              'description' => 'Get current weather for a city',
              'eager_input_streaming' => true,
              'input_schema' => [
                  'type' => 'object',
                  'properties' => ['city' => ['type' => 'string']],
                  'required' => ['city'],
              ],
          ],
      ],
      messages: [['role' => 'user', 'content' => 'Weather in Paris?']],
  );

  foreach ($stream as $event) {
      switch (true) {
          case $event instanceof RawContentBlockStartEvent:
              if ($event->contentBlock instanceof ToolUseBlock) {
                  $toolInputs[$event->index] = '';
              }
              break;
          case $event instanceof RawContentBlockDeltaEvent:
              if ($event->delta instanceof InputJSONDelta) {
                  $toolInputs[$event->index] .= $event->delta->partialJSON;
              }
              break;
          case $event instanceof RawContentBlockStopEvent:
              if (isset($toolInputs[$event->index])) {
                  $accumulated = $toolInputs[$event->index];
                  try {
                      $parsed = json_decode($accumulated, associative: true, flags: JSON_THROW_ON_ERROR);
                      echo 'Tool input: ' . json_encode($parsed) . "\n";
                  } catch (\JsonException $e) {
                      // The accumulated string is not guaranteed to be valid JSON.
                      // See "Handling invalid JSON in tool responses" on this page.
                      echo "Invalid tool input: {$accumulated}\n";
                  }
              }
              break;
      }
  }
  ```

  ```ruby Ruby
  client = Anthropic::Client.new

  tool_inputs = {} # index -> accumulated JSON string

  stream = client.messages.stream_raw(
    model: Anthropic::Models::Model::CLAUDE_OPUS_5_6,
    max_tokens: 1024,
    tools: [
      {
        name: "get_weather",
        description: "Get current weather for a city",
        eager_input_streaming: true,
        input_schema: {
          type: "object",
          properties: {city: {type: "string"}},
          required: ["city"]
        }
      }
    ],
    messages: [{role: "user", content: "Weather in Paris?"}]
  )

  stream.each do |event|
    case event
    when Anthropic::Models::RawContentBlockStartEvent
      tool_inputs[event.index] = +"" if event.content_block.type == :tool_use
    when Anthropic::Models::RawContentBlockDeltaEvent
      if event.delta.is_a?(Anthropic::Models::InputJSONDelta)
        tool_inputs[event.index] << event.delta.partial_json
      end
    when Anthropic::Models::RawContentBlockStopEvent
      if tool_inputs.key?(event.index)
        accumulated = tool_inputs[event.index]
        begin
          parsed = JSON.parse(accumulated)
          puts "Tool input: #{parsed}"
        rescue JSON::ParserError
          # The accumulated string is not guaranteed to be valid JSON.
          # See "Handling invalid JSON in tool responses" on this page.
          puts "Invalid tool input: #{accumulated}"
        end
      end
    end
  end
  ```

  ```rust Rust
  // cargo add anthropic schemars --features anthropic/schemars
  #[derive(JsonSchema)]
  struct GetWeather {
      city: String,
  }

  #[tokio::main]
  async fn main() -> anthropic::Result<()> {
      let client = Client::from_env()?;

      let get_weather = Tool::for_type::<GetWeather>("get_weather")
          .description("Get current weather for a city")
          .eager_input_streaming(true);

      let question = MessageParam::user("Weather in Paris?");
      let params = MessageCreateParams::builder()
          .model(Model::ClaudeOpus5_6)
          .max_tokens(1024)
          .messages([question])
          .add_tool(get_weather)
          .build();

      let mut tool_inputs = HashMap::new(); // index -> accumulated JSON string

      let mut stream = client.messages().create_stream(params).await?;
      while let Some(event) = stream.try_next().await? {
          match &event {
              MessageStreamEvent::ContentBlockStart(event)
                  if let ContentBlockStartEventContentBlock::ToolUse(_) = &event.content_block =>
              {
                  tool_inputs.insert(event.index, String::new());
              }
              MessageStreamEvent::ContentBlockDelta(event)
                  if let ContentBlockDelta::InputJson(delta) = &event.delta
                      && let Some(raw_input) = tool_inputs.get_mut(&event.index) =>
              {
                  raw_input.push_str(&delta.partial_json);
              }
              MessageStreamEvent::ContentBlockStop(event)
                  if let Some(raw_input) = tool_inputs.get(&event.index) =>
              {
                  match serde_json::from_str::<Value>(raw_input) {
                      Ok(parsed) => println!("Tool input: {parsed}"),
                      // The accumulated string is not guaranteed to be valid JSON.
                      // See "Handling invalid JSON in tool responses" on this page.
                      Err(_) => println!("Invalid tool input: {raw_input}"),
                  }
              }
              _ => {}
          }
      }
      Ok(())
  }
  ```
</CodeGroup>

<Tip>
  Reacting to fragments and assembling them are separate concerns. The first example reacts to each fragment as it arrives and, where it uses an accumulator helper, leaves assembly to the SDK.
</Tip>

## Handling invalid JSON in tool responses

With fine-grained tool streaming, the accumulated input for a tool call might be invalid or incomplete JSON. When it is, you cannot run the tool, so report the failure back to Claude instead. The `content` of a tool result does not have to be JSON, but wrapping the raw string in a JSON object under a single key makes it unambiguous to Claude that you received invalid JSON, and preserves the original input for debugging:

```json
{
  "INVALID_JSON": "<the unparseable input you received>"
}
```

Return the wrapper, serialized to a string, as the `content` of a [tool result](https://platform.claude.com/docs/en/agents-and-tools/tool-use/handle-tool-calls#handling-errors-with-is-error) content block with `is_error` set to `true`:

```json
{
  "type": "tool_result",
  "tool_use_id": "toolu_01A09q90qw90lq917835lq9",
  "is_error": true,
  "content": "{\"INVALID_JSON\": \"<the unparseable input you received>\"}"
}
```

<Note>
  Build the wrapper with your JSON library rather than by concatenating strings, so quotes and other special characters in the invalid input are escaped correctly.
</Note>

This section doesn’t apply to a [strict tool call whose block stays open](https://platform.claude.com/docs/en/agents-and-tools/tool-use/strict-tool-use#streaming-strict-tool-calls). Leave that call out of your next request.

## Next steps

<CardGroup cols={2}>
  <Card title="Context windows" icon="stack" href="https://platform.claude.com/docs/en/build-with-claude/context-windows">
    Understand how the context window works, how extended thinking and tool use count toward it, and how to manage context as conversations grow.
  </Card>

  <Card title="Streaming messages" icon="lightning" href="https://platform.claude.com/docs/en/build-with-claude/streaming">
    Stream Messages API responses incrementally with server-sent events, including text, tool use, and extended thinking deltas.
  </Card>

  <Card title="Handle tool calls" icon="arrows-left-right" href="https://platform.claude.com/docs/en/agents-and-tools/tool-use/handle-tool-calls">
    Parse `tool_use` blocks, format `tool_result` responses, and handle errors with `is_error`.
  </Card>

  <Card title="Tool reference" icon="book" href="https://platform.claude.com/docs/en/agents-and-tools/tool-use/tool-reference">
    Directory of Anthropic-provided tools and reference for optional tool definition properties.
  </Card>
</CardGroup>

## Availability

Fine-grained tool streaming is available on every model and eligible for zero data retention and HIPAA readiness.

### API support

#### Claude API, [Amazon Bedrock](https://platform.claude.com/docs/en/build-with-claude/claude-in-amazon-bedrock), [Amazon Bedrock (bedrock-runtime)](https://platform.claude.com/docs/en/build-with-claude/claude-on-amazon-bedrock-legacy), [Claude Platform on AWS](https://platform.claude.com/docs/en/build-with-claude/claude-platform-on-aws), [Claude Models on Google Cloud (Anthropic managed)](https://platform.claude.com/docs/en/build-with-claude/claude-models-on-google-cloud/anthropic-managed), [Claude Models on Google Cloud (Google managed)](https://platform.claude.com/docs/en/build-with-claude/claude-models-on-google-cloud/google-managed), [Microsoft Foundry](https://platform.claude.com/docs/en/build-with-claude/claude-in-microsoft-foundry)

| API | Status | Models |
| ----- | ----- | ----- |
| [Messages API](https://platform.claude.com/docs/en/build-with-claude/working-with-messages) | Available | [All models](https://platform.claude.com/docs/en/models/overview) |

### Data handling

[Data handling overview](https://platform.claude.com/docs/en/manage-claude/api-and-data-retention#feature-eligibility)

| Item | Zero data retention | HIPAA |
| ----- | ----- | ----- |
| Status | Eligible (restrictions apply to [Covered Models](https://platform.claude.com/docs/en/manage-claude/api-and-data-retention#model-specific-data-retention-requirements)) | Eligible |

Applicable endpoints:

* `/v1/messages`