---
title: Manage tool context
url: https://platform.claude.com/docs/en/agents-and-tools/tool-use/manage-tool-context
description: Choose among tool search, programmatic tool calling, prompt caching, and context editing to manage context bloat.
---

Tool definitions and accumulated `tool_result` blocks consume your context window. Long-running agents with many tools or many turns can exhaust available context before the task is complete. Four approaches address this at different points in the pipeline.

## The four approaches

Each approach targets a different source of context pressure. Pick the one that matches where your tokens are going.

| Approach | What it reduces | When it fits | Learn more |
| ----- | ----- | ----- | ----- |
| Tool search | Tool definitions loaded upfront | Many tools (10+), most of which aren’t needed every turn | [Tool search tool](https://platform.claude.com/docs/en/agents-and-tools/tool-use/tool-search-tool) |
| Programmatic tool calling | `tool_result` roundtrips | Chains of tool calls that can run as a single script | [Programmatic tool calling](https://platform.claude.com/docs/en/agents-and-tools/tool-use/programmatic-tool-calling) |
| Prompt caching | Token cost of repeated tool definitions | Stable tool definitions across many requests | [Tool use with prompt caching](https://platform.claude.com/docs/en/agents-and-tools/tool-use/tool-use-with-prompt-caching) |
| Context editing | Old `tool_result` blocks in history | Long conversations where early results are no longer relevant | [Context editing](https://platform.claude.com/docs/en/build-with-claude/context-editing) |

### Tool search

Tool search keeps tool definitions out of the context window until Claude asks for them. Instead of loading 50 tool schemas into context upfront, you mark them with `defer_loading: true`, add a tool search tool, and let Claude discover them on demand. This trades a small amount of latency (one extra turn to look up a tool) for a large reduction in baseline context usage.

### Programmatic tool calling

Programmatic tool calling collapses a sequence of tool calls into a single code block that Claude writes and Anthropic’s code execution sandbox runs. Rather than five roundtrips of `tool_use` and `tool_result`, Claude emits one script that calls all five functions from within the sandbox. The intermediate results never enter the conversation history.

### Prompt caching

Prompt caching doesn’t reduce the number of tokens in context, but it reduces what you pay for them on subsequent requests. If your tool definitions are stable, cache them once and reuse the cached prefix across thousands of requests. This is the right choice when your list of tools is large but fixed.

### Context editing

Context editing removes old `tool_result` blocks from the conversation history once they’ve served their purpose. A long agent loop might produce hundreds of intermediate results that were useful at the time but are no longer needed. Context editing lets you trim them without restarting the conversation.

## Combining approaches

You can use these approaches together, because each solves a different part of the problem. A long-running agent might use tool search to load fewer tool definitions, prompt caching to amortize the cost of the remaining definitions, and context editing to trim stale results as the conversation grows.

A reasonable starting point for a high-volume agent:

1. Enable prompt caching on your tool definitions from the start. Cache writes carry a 25 percent markup over base input pricing, which pays back on the second request that hits the cache.
2. Add tool search once you have 10 or more tools or your baseline context usage becomes noticeable.
3. Add context editing once individual conversations start running long enough that early results become irrelevant.
4. Consider programmatic tool calling if you notice repetitive chains of small tool calls that could run as a single batch.

## Next steps

<CardGroup cols={2}>
  <Card title="Tool search tool" icon="magnifying-glass" href="https://platform.claude.com/docs/en/agents-and-tools/tool-use/tool-search-tool">
    Load tool definitions on demand instead of upfront.
  </Card>

  <Card title="Programmatic tool calling" icon="code" href="https://platform.claude.com/docs/en/agents-and-tools/tool-use/programmatic-tool-calling">
    Collapse tool-call chains into a single executable script.
  </Card>

  <Card title="Tool use with prompt caching" icon="database" href="https://platform.claude.com/docs/en/agents-and-tools/tool-use/tool-use-with-prompt-caching">
    Cache tool definitions across requests to cut token costs.
  </Card>

  <Card title="Context editing" icon="scissors" href="https://platform.claude.com/docs/en/build-with-claude/context-editing">
    Trim stale tool results from long-running conversations.
  </Card>
</CardGroup>