---
title: Programmatic tool calling
url: https://platform.claude.com/docs/en/agents-and-tools/tool-use/programmatic-tool-calling
description: Let Claude call your tools from code in the code execution container, cutting model round trips and token use in multi-tool workflows.
featureMetadata:
  status: stable
  zdr:
    eligibility: not-eligible
    note: Built on code execution containers; data retained up to 30 days.
  supportedModels:
    - claude-fable-5-2
    - claude-mythos-5-2
    - claude-fable-5-1
    - claude-mythos-5-1
    - claude-fable-5
    - claude-mythos-5
    - claude-mythos-preview
    - claude-opus-5-6
    - claude-opus-5-5
    - claude-opus-5
    - claude-sonnet-5-6
    - claude-sonnet-5-5
    - claude-sonnet-5
    - claude-haiku-5-5
    - claude-opus-4-8
    - claude-opus-4-7
    - claude-opus-4-6
    - claude-sonnet-4-6
    - claude-opus-4-5-20251101
  supportedPlatforms:
    Claude API: stable
    Claude Platform on AWS: stable
    Claude Models on Google Cloud (Anthropic managed): stable
    Microsoft Foundry (hosted on Anthropic): stable
  details:
    - Programmatic tool calling requires the code execution tool with the `code_execution_20260120` or later [tool version](https://platform.claude.com/docs/en/agents-and-tools/tool-use/code-execution-tool#tool-versions).
---

Programmatic tool calling allows Claude to write code that calls your tools programmatically within a [code execution](https://platform.claude.com/docs/en/agents-and-tools/tool-use/code-execution-tool) container, rather than requiring round trips through the model for each tool call. This reduces latency for multi-tool workflows and decreases token consumption by allowing Claude to filter or process data before it reaches the model’s context window. On agentic search benchmarks such as [BrowseComp](https://arxiv.org/abs/2504.12516) and [DeepSearchQA](https://github.com/google-deepmind/deepsearchqa), which test multistep web research and complex information retrieval, adding programmatic tool calling on top of basic search tools improved performance by an average of 11 percent while using 24 percent fewer input tokens (see [Improved web search with dynamic filtering](https://claude.com/blog/improved-web-search-with-dynamic-filtering)).

Consider checking budget compliance across 20 employees: the traditional approach requires 20 separate model round-trips, pulling thousands of expense line items into the context along the way. With programmatic tool calling, a single script runs all 20 lookups, filters the results, and returns only the employees who exceeded their limits, shrinking what Claude needs to reason over from hundreds of kilobytes down to a few lines.

<Tip>
  For a deeper look at the inference and context costs that programmatic tool calling addresses, see [Advanced tool use](https://www.anthropic.com/engineering/advanced-tool-use).
</Tip>

Programmatic tool calling requires the [code execution tool](https://platform.claude.com/docs/en/agents-and-tools/tool-use/code-execution-tool) with tool version `code_execution_20260120` or later. Claude Haiku 4.5 accepts the `code_execution_20260120` and later tool versions but doesn’t support programmatic tool calling. To check whether a model supports programmatic tool calling before you send a request, read its `capabilities.code_execution.supported` value from the Models API. [Using the Models API](https://platform.claude.com/docs/en/models/overview#using-the-models-api) describes the field.

## Quick start

Here’s an example where Claude programmatically queries a database multiple times and aggregates results. Adding `allowed_callers: ["code_execution_20260120"]` to a tool definition is what makes that tool callable from within code execution (see [The `allowed_callers` field](https://platform.claude.com/docs/en/agents-and-tools/tool-use/programmatic-tool-calling#the-allowed-callers-field)):

<CodeGroup>
  ```bash cURL
  curl https://api.anthropic.com/v1/messages \
    -H "x-api-key: $ANTHROPIC_API_KEY" \
    -H "anthropic-version: 2026-10-21" \
    -H "content-type: application/json" \
    -d '{
      "model": "claude-opus-5-6",
      "max_tokens": 4096,
      "messages": [
        {
          "role": "user",
          "content": "Query sales data for the West, East, and Central regions, then tell me which region had the highest revenue"
        }
      ],
      "tools": [
        {
          "type": "code_execution_20260120",
          "name": "code_execution"
        },
        {
          "name": "query_database",
          "description": "Execute a SQL query against the sales database. Returns a list of rows as JSON objects.",
          "input_schema": {
            "type": "object",
            "properties": {
              "sql": {
                "type": "string",
                "description": "SQL query to execute"
              }
            },
            "required": ["sql"]
          },
          "allowed_callers": ["code_execution_20260120"]
        }
      ]
    }'
  ```

  ```bash CLI
  ant messages create <<'YAML'
  model: claude-opus-5-6
  max_tokens: 4096
  messages:
    - role: user
      content: >-
        Query sales data for the West, East, and Central regions, then
        tell me which region had the highest revenue
  tools:
    - type: code_execution_20260120
      name: code_execution
    - name: query_database
      description: >-
        Execute a SQL query against the sales database. Returns a list
        of rows as JSON objects.
      input_schema:
        type: object
        properties:
          sql:
            type: string
            description: SQL query to execute
        required:
          - sql
      allowed_callers:
        - code_execution_20260120
  YAML
  ```

  ```python Python
  client = anthropic.Anthropic()

  response = client.messages.create(
      model="claude-opus-5-6",
      max_tokens=4096,
      messages=[
          {
              "role": "user",
              "content": "Query sales data for the West, East, and Central regions, then tell me which region had the highest revenue",
          }
      ],
      tools=[
          {"type": "code_execution_20260120", "name": "code_execution"},
          {
              "name": "query_database",
              "description": "Execute a SQL query against the sales database. Returns a list of rows as JSON objects.",
              "input_schema": {
                  "type": "object",
                  "properties": {
                      "sql": {"type": "string", "description": "SQL query to execute"}
                  },
                  "required": ["sql"],
              },
              "allowed_callers": ["code_execution_20260120"],
          },
      ],
  )

  print(response)
  ```

  ```typescript TypeScript
  const client = new Anthropic();

  const response = await client.messages.create({
    model: "claude-opus-5-6",
    max_tokens: 4096,
    messages: [
      {
        role: "user",
        content:
          "Query sales data for the West, East, and Central regions, then tell me which region had the highest revenue"
      }
    ],
    tools: [
      {
        type: "code_execution_20260120",
        name: "code_execution"
      },
      {
        name: "query_database",
        description:
          "Execute a SQL query against the sales database. Returns a list of rows as JSON objects.",
        input_schema: {
          type: "object" as const,
          properties: {
            sql: {
              type: "string",
              description: "SQL query to execute"
            }
          },
          required: ["sql"]
        },
        allowed_callers: ["code_execution_20260120"]
      }
    ]
  });

  console.log(response);
  ```

  ```csharp C#
  AnthropicClient client = new();

  var parameters = new MessageCreateParams
  {
      Model = Model.ClaudeOpus5_6,
      MaxTokens = 4096,
      Messages = [
          new UserMessageParam
          {
              Content = "Query sales data for the West, East, and Central regions, then tell me which region had the highest revenue"
          }
      ],
      Tools = [
          new CodeExecutionTool20260120(),
          new ToolUnion(new Tool()
          {
              Name = "query_database",
              Description = "Execute a SQL query against the sales database. Returns a list of rows as JSON objects.",
              InputSchema = new InputSchema()
              {
                  Properties = new Dictionary<string, JsonElement>
                  {
                      ["sql"] = JsonSerializer.SerializeToElement(new { type = "string", description = "SQL query to execute" }),
                  },
                  Required = ["sql"],
              },
              AllowedCallers = ["code_execution_20260120"]
          }),
      ]
  };

  var message = await client.Messages.Create(parameters);
  Console.WriteLine(message);
  ```

  ```go Go
  client := anthropic.NewClient()

  response, err := client.Messages.New(context.TODO(), anthropic.MessageNewParams{
  	Model:     anthropic.ModelClaudeOpus5_6,
  	MaxTokens: 4096,
  	Messages: []anthropic.MessageParam{
  		anthropic.NewUserMessage(anthropic.NewTextBlock("Query sales data for the West, East, and Central regions, then tell me which region had the highest revenue")),
  	},
  	Tools: []anthropic.ToolUnionParam{
  		{OfCodeExecutionTool20260120: &anthropic.CodeExecutionTool20260120Param{}},
  		{OfTool: &anthropic.ToolParam{
  			Name:        "query_database",
  			Description: anthropic.String("Execute a SQL query against the sales database. Returns a list of rows as JSON objects."),
  			InputSchema: anthropic.ToolInputSchemaParam{
  				Properties: map[string]any{
  					"sql": map[string]any{
  						"type":        "string",
  						"description": "SQL query to execute",
  					},
  				},
  				Required: []string{"sql"},
  			},
  			AllowedCallers: []string{"code_execution_20260120"},
  		}},
  	},
  })
  if err != nil {
  	log.Fatal(err)
  }
  fmt.Println(response.RawJSON())
  ```

  ```java Java
  import com.anthropic.models.messages.CodeExecutionTool20260120;
  // ...

  void main() {
      AnthropicClient client = AnthropicOkHttpClient.fromEnv();

      MessageCreateParams params = MessageCreateParams.builder()
          .model(Model.CLAUDE_OPUS_5_6)
          .maxTokens(4096L)
          .addUserMessage("Query sales data for the West, East, and Central regions, then tell me which region had the highest revenue")
          .addTool(CodeExecutionTool20260120.builder().build())
          .addTool(Tool.builder()
              .name("query_database")
              .description("Execute a SQL query against the sales database. Returns a list of rows as JSON objects.")
              .inputSchema(InputSchema.builder()
                  .properties(JsonValue.from(Map.of(
                      "sql", Map.of(
                          "type", "string",
                          "description", "SQL query to execute"
                      )
                  )))
                  .putAdditionalProperty("required", JsonValue.from(List.of("sql")))
                  .build())
              .allowedCallers(List.of(Tool.AllowedCaller.of("code_execution_20260120")))
              .build())
          .build();

      Message response = client.messages().create(params);
      IO.println(response);
  }
  ```

  ```php PHP
  $client = new Client();

  $message = $client->messages->create(
      maxTokens: 4096,
      messages: [
          ['role' => 'user', 'content' => 'Query sales data for the West, East, and Central regions, then tell me which region had the highest revenue'],
      ],
      model: Model::CLAUDE_OPUS_5_6,
      tools: [
          [
              'type' => 'code_execution_20260120',
              'name' => 'code_execution',
          ],
          [
              'name' => 'query_database',
              'description' => 'Execute a SQL query against the sales database. Returns a list of rows as JSON objects.',
              'input_schema' => [
                  'type' => 'object',
                  'properties' => [
                      'sql' => [
                          'type' => 'string',
                          'description' => 'SQL query to execute',
                      ],
                  ],
                  'required' => ['sql'],
              ],
              'allowed_callers' => ['code_execution_20260120'],
          ],
      ],
  );

  echo $message;
  ```

  ```ruby Ruby
  client = Anthropic::Client.new

  message = client.messages.create(
    model: Anthropic::Model::CLAUDE_OPUS_5_6,
    max_tokens: 4096,
    messages: [
      {
        role: "user",
        content: "Query sales data for the West, East, and Central regions, then tell me which region had the highest revenue"
      }
    ],
    tools: [
      {
        type: "code_execution_20260120",
        name: "code_execution"
      },
      {
        name: "query_database",
        description: "Execute a SQL query against the sales database. Returns a list of rows as JSON objects.",
        input_schema: {
          type: "object",
          properties: {
            sql: {
              type: "string",
              description: "SQL query to execute"
            }
          },
          required: ["sql"]
        },
        allowed_callers: ["code_execution_20260120"]
      }
    ]
  )

  puts message
  ```

  ```rust Rust
  // cargo add anthropic schemars --features anthropic/schemars
  #[derive(JsonSchema)]
  struct QueryDatabase {
      /// SQL query to execute
      sql: String,
  }

  #[tokio::main]
  async fn main() -> anthropic::Result<()> {
      let client = Client::from_env()?;

      let description =
          "Execute a SQL query against the sales database. Returns a list of rows as JSON objects.";
      let query_database = Tool::for_type::<QueryDatabase>("query_database")
          .description(description)
          .allowed_callers([AllowedCaller::CodeExecution20260120]);

      let prompt = "Query sales data for the West, East, and Central regions, then tell me which \
          region had the highest revenue";
      let params = MessageCreateParams::builder()
          .model(Model::ClaudeOpus5_6)
          .max_tokens(4096)
          .messages([MessageParam::user(prompt)])
          .add_tool(CodeExecutionTool20260120::new())
          .add_tool(query_database)
          .build();
      let response = client.messages().create(params).await?;
      println!("{response:#?}");
      Ok(())
  }
  ```
</CodeGroup>

The response stops with `stop_reason: "tool_use"`, a `container` ID, and a `tool_use` block for `query_database` whose `caller` field identifies the code execution run that called it. Return the result as shown in [Step 3 of the example workflow](https://platform.claude.com/docs/en/agents-and-tools/tool-use/programmatic-tool-calling#step-3-provide-tool-result) so the code can complete.

## How programmatic tool calling works

When you configure a tool to be callable from code execution and Claude determines that tool is needed:

1. Claude writes Python code that calls the tool as a function. The code can include multiple tool calls, plus preprocessing and post-processing logic.
2. Claude runs this code in a sandboxed container through code execution.
3. When a tool function is called, code execution pauses and the API returns a `tool_use` block.
4. You provide the tool result, and code execution continues (intermediate results are not loaded into Claude’s context window).
5. Once all code execution completes, Claude receives the final output and continues working on the task.

This approach is particularly useful for:

* **Large data processing:** Filter or aggregate tool results before they reach Claude’s context.
* **Multistep workflows:** Save tokens and latency by calling tools serially or in a loop without sampling Claude between tool calls.
* **Conditional logic:** Make decisions based on intermediate tool results.

<Note>
  Tools that allow a code execution caller are exposed to Claude’s code as async Python functions, so Claude can run them in parallel with `asyncio.gather`. Each function takes a single dict of arguments and returns a string: the text of the `tool_result` you send back. Claude’s code awaits these functions with top-level `await` and parses results that it needs as structured data, for example `rows = json.loads(await query_database({"sql": "<sql>"}))`.
</Note>

## Core concepts

### The `allowed_callers` field

The `allowed_callers` field specifies which contexts can call a tool:

```json
{
  "name": "query_database",
  "description": "Execute a SQL query against the database",
  "input_schema": {
    // ...
  },
  "allowed_callers": ["code_execution_20260120"]
}
```

**Possible values:**

* `["direct"]` - Claude is guided to call this tool directly (default if omitted).
* `["code_execution_20260120"]` - Claude is guided to call this tool only from within code execution.
* `["direct", "code_execution_20260120"]` - Claude may call this tool directly or from within code execution.

Both `"code_execution_20260120"` and `"code_execution_20260521"` are accepted in `allowed_callers` and are interchangeable: a request using either code-execution tool version satisfies tools that list either caller. Response blocks always tag the caller as `code_execution_20260120` regardless of which version the request declared.

<Tip>
  Choose either `["direct"]` or `["code_execution_20260120"]` for each tool rather than enabling both, as this provides clearer guidance to Claude for how best to use the tool.
</Tip>

<Note>
  `allowed_callers` controls how the tool is presented to Claude and is validated against `tool_choice`, but it is not a hard API-level block on direct calls. Claude is strongly guided to respect it, but your client should still be prepared to handle a direct `tool_use` for any tool it defines. Do not rely on `allowed_callers` as a security boundary.
</Note>

### The `caller` field in responses

Every tool use block includes a `caller` field indicating how it was called:

**Direct call (traditional tool use):**

```json
{
  "type": "tool_use",
  "id": "toolu_abc123",
  "name": "query_database",
  "input": { "sql": "<sql>" },
  "caller": { "type": "direct" }
}
```

**Programmatic call:**

```json
{
  "type": "tool_use",
  "id": "toolu_xyz789",
  "name": "query_database",
  "input": { "sql": "<sql>" },
  "caller": {
    "type": "code_execution_20260120",
    "tool_id": "srvtoolu_abc123"
  }
}
```

The `tool_id` is the `id` of the code execution `server_tool_use` block that made the call, so you can match each programmatic `tool_use` to the code execution run that produced it.

### Container lifecycle

Programmatic tool calling uses the same containers as code execution:

* **Container creation:** A new container is created for each request unless you reuse an existing one.
* **Container ID:** Returned in responses in the `container` field, along with an `expires_at` timestamp.
* **Reuse:** Pass the container ID back on the next request to keep state. While a programmatic tool call is waiting for your result, the container ID is required on that request, not optional: the API rejects the request without it.
* **Expiration:** Containers expire 30 days after creation. After about 5 minutes of inactivity a container is checkpointed, and sending a request with its ID inside the 30-day window restores it. The `expires_at` timestamp is a shorter rolling value and doesn’t report the 30-day limit.

<Warning>
  While Claude’s code is waiting for a programmatic tool result, the pending call times out after about 4 minutes and raises a `TimeoutError` inside the code. That time starts when Claude’s code makes the call, before the paused response reaches you. The `expires_at` timestamp on the paused response falls after the call times out, so it isn’t your deadline. See [Container expiration during tool call](https://platform.claude.com/docs/en/agents-and-tools/tool-use/programmatic-tool-calling#container-expiration-during-tool-call).
</Warning>

## Example workflow

Here’s how a complete programmatic tool calling flow works:

### Step 1: Initial request

Send a request with code execution and a tool that allows programmatic calling. To enable programmatic calling, add the `allowed_callers` field to your tool definition.

<Note>
  Provide detailed descriptions of your tool’s output format in the tool description. If you specify that the tool returns JSON, Claude attempts to deserialize and process the result in code. The more detail you provide about the output schema, the better Claude can handle the response programmatically.
</Note>

The request shape is identical to the [Quick start](https://platform.claude.com/docs/en/agents-and-tools/tool-use/programmatic-tool-calling#quick-start) example: include `code_execution` in your tools list, add `allowed_callers: ["code_execution_20260120"]` to any tool you want Claude to call from code, and send your user message. The remaining steps in this workflow use the user message `"Query customer purchase history from the last quarter and identify our top 5 customers by revenue"`.

### Step 2: API response with tool call

Claude writes code that calls your tool. The API pauses and returns:

```json Output
{
  "role": "assistant",
  "content": [
    {
      "type": "text",
      "text": "I'll query the purchase history and analyze the results."
    },
    {
      "type": "server_tool_use",
      "id": "srvtoolu_abc123",
      "name": "code_execution",
      "input": {
        "code": "import json\n\nrows = json.loads(await query_database({'sql': '<sql>'}))\ntop_customers = sorted(rows, key=lambda x: x['revenue'], reverse=True)[:5]\nprint(f'Top 5 customers: {top_customers}')"
      }
    },
    {
      "type": "tool_use",
      "id": "toolu_def456",
      "name": "query_database",
      "input": { "sql": "<sql>" },
      "caller": {
        "type": "code_execution_20260120",
        "tool_id": "srvtoolu_abc123"
      }
    }
  ],
  "container": {
    "id": "container_xyz789",
    "expires_at": "2026-01-20T14:30:00Z"
  },
  "stop_reason": "tool_use"
}
```

### Step 3: Provide tool result

Send the full conversation history plus your tool result. Three details matter on this request:

* The user message that carries your result can contain only `tool_result` blocks. See [Message formatting restrictions](https://platform.claude.com/docs/en/agents-and-tools/tool-use/programmatic-tool-calling#message-formatting-restrictions).
* Pass the `container` ID from the paused response. The API rejects a continuation that has pending programmatic tool calls but no container ID.
* Send the same `tools` array as the original request. The code execution tool must still be present for the paused code to resume, and the tools you send on this request are the definitions Claude and the running code can use for the rest of the turn.

<CodeGroup>
  ```bash cURL
  curl https://api.anthropic.com/v1/messages \
    -H "x-api-key: $ANTHROPIC_API_KEY" \
    -H "anthropic-version: 2026-10-21" \
    -H "content-type: application/json" \
    -d '{
      "model": "claude-opus-5-6",
      "max_tokens": 4096,
      "container": "container_xyz789",
      "messages": [
        {
          "role": "user",
          "content": "Query customer purchase history from the last quarter and identify our top 5 customers by revenue"
        },
        {
          "role": "assistant",
          "content": [
            {
              "type": "text",
              "text": "I will query the purchase history and analyze the results."
            },
            {
              "type": "server_tool_use",
              "id": "srvtoolu_abc123",
              "name": "code_execution",
              "input": {"code": "..."}
            },
            {
              "type": "tool_use",
              "id": "toolu_def456",
              "name": "query_database",
              "input": {"sql": "<sql>"},
              "caller": {
                "type": "code_execution_20260120",
                "tool_id": "srvtoolu_abc123"
              }
            }
          ]
        },
        {
          "role": "user",
          "content": [
            {
              "type": "tool_result",
              "tool_use_id": "toolu_def456",
              "content": "[{\"customer_id\": \"C1\", \"revenue\": 45000}, {\"customer_id\": \"C2\", \"revenue\": 38000}]"
            }
          ]
        }
      ],
      "tools": [
        {
          "type": "code_execution_20260120",
          "name": "code_execution"
        },
        {
          "name": "query_database",
          "description": "Execute a SQL query against the sales database. Returns a list of rows as JSON objects.",
          "input_schema": {
            "type": "object",
            "properties": {
              "sql": {
                "type": "string",
                "description": "SQL query to execute"
              }
            },
            "required": ["sql"]
          },
          "allowed_callers": ["code_execution_20260120"]
        }
      ]
    }'
  ```

  ```bash CLI
  ant messages create <<'YAML'
  model: claude-opus-5-6
  max_tokens: 4096
  container: container_xyz789
  messages:
    - role: user
      content: >-
        Query customer purchase history from the last quarter and identify our
        top 5 customers by revenue
    - role: assistant
      content:
        - type: text
          text: I'll query the purchase history and analyze the results.
        - type: server_tool_use
          id: srvtoolu_abc123
          name: code_execution
          input:
            code: "..."
        - type: tool_use
          id: toolu_def456
          name: query_database
          input:
            sql: "<sql>"
          caller:
            type: code_execution_20260120
            tool_id: srvtoolu_abc123
    - role: user
      content:
        - type: tool_result
          tool_use_id: toolu_def456
          content: >-
            [{"customer_id": "C1", "revenue": 45000}, {"customer_id": "C2",
            "revenue": 38000}, ...]
  # Same tools array as the original request
  tools:
    - type: code_execution_20260120
      name: code_execution
    - name: query_database
      description: >-
        Execute a SQL query against the sales database. Returns a list
        of rows as JSON objects.
      input_schema:
        type: object
        properties:
          sql:
            type: string
            description: SQL query to execute
        required:
          - sql
      allowed_callers:
        - code_execution_20260120
  YAML
  ```

  ```python Python
  client = anthropic.Anthropic()

  response = client.messages.create(
      model="claude-opus-5-6",
      max_tokens=4096,
      container="container_xyz789",  # Reuse the container
      messages=[
          {
              "role": "user",
              "content": "Query customer purchase history from the last quarter and identify our top 5 customers by revenue",
          },
          {
              "role": "assistant",
              "content": [
                  {
                      "type": "text",
                      "text": "I'll query the purchase history and analyze the results.",
                  },
                  {
                      "type": "server_tool_use",
                      "id": "srvtoolu_abc123",
                      "name": "code_execution",
                      "input": {"code": "..."},
                  },
                  {
                      "type": "tool_use",
                      "id": "toolu_def456",
                      "name": "query_database",
                      "input": {"sql": "<sql>"},
                      "caller": {
                          "type": "code_execution_20260120",
                          "tool_id": "srvtoolu_abc123",
                      },
                  },
              ],
          },
          {
              "role": "user",
              "content": [
                  {
                      "type": "tool_result",
                      "tool_use_id": "toolu_def456",
                      "content": '[{"customer_id": "C1", "revenue": 45000}, {"customer_id": "C2", "revenue": 38000}, ...]',
                  }
              ],
          },
      ],
      # Same tools array as the original request
      tools=[
          {"type": "code_execution_20260120", "name": "code_execution"},
          {
              "name": "query_database",
              "description": "Execute a SQL query against the sales database. Returns a list of rows as JSON objects.",
              "input_schema": {
                  "type": "object",
                  "properties": {
                      "sql": {"type": "string", "description": "SQL query to execute"}
                  },
                  "required": ["sql"],
              },
              "allowed_callers": ["code_execution_20260120"],
          },
      ],
  )

  print(response)
  ```

  ```typescript TypeScript
  const client = new Anthropic();

  const response = await client.messages.create({
    model: "claude-opus-5-6",
    max_tokens: 4096,
    container: "container_xyz789", // Reuse the container
    messages: [
      {
        role: "user",
        content:
          "Query customer purchase history from the last quarter and identify our top 5 customers by revenue"
      },
      {
        role: "assistant",
        content: [
          { type: "text", text: "I'll query the purchase history and analyze the results." },
          {
            type: "server_tool_use",
            id: "srvtoolu_abc123",
            name: "code_execution",
            input: { code: "..." }
          },
          {
            type: "tool_use",
            id: "toolu_def456",
            name: "query_database",
            input: { sql: "<sql>" },
            caller: {
              type: "code_execution_20260120",
              tool_id: "srvtoolu_abc123"
            }
          }
        ]
      },
      {
        role: "user",
        content: [
          {
            type: "tool_result",
            tool_use_id: "toolu_def456",
            content:
              '[{"customer_id": "C1", "revenue": 45000}, {"customer_id": "C2", "revenue": 38000}, ...]'
          }
        ]
      }
    ],
    // Same tools array as the original request
    tools: [
      {
        type: "code_execution_20260120",
        name: "code_execution"
      },
      {
        name: "query_database",
        description:
          "Execute a SQL query against the sales database. Returns a list of rows as JSON objects.",
        input_schema: {
          type: "object" as const,
          properties: {
            sql: {
              type: "string",
              description: "SQL query to execute"
            }
          },
          required: ["sql"]
        },
        allowed_callers: ["code_execution_20260120"]
      }
    ]
  });

  console.log(response);
  ```

  ```csharp C#
  AnthropicClient client = new();

  var parameters = new MessageCreateParams
  {
      Model = Model.ClaudeOpus5_6,
      MaxTokens = 4096,
      Container = "container_xyz789",
      Messages =
      [
          new UserMessageParam
          {
              Content = "Query customer purchase history from the last quarter and identify our top 5 customers by revenue"
          },
          new AssistantMessageParam
          {
              Content = new List<ContentBlockParam>
              {
                  new TextBlockParam { Text = "I'll query the purchase history and analyze the results." },
                  new ServerToolUseBlockParam
                  {
                      ID = "srvtoolu_abc123",
                      Name = ServerToolUseBlockParamName.CodeExecution,
                      Input = new Dictionary<string, JsonElement>
                      {
                          ["code"] = JsonSerializer.SerializeToElement("..."),
                      }
                  },
                  new ToolUseBlockParam
                  {
                      ID = "toolu_def456",
                      Name = "query_database",
                      Input = new Dictionary<string, JsonElement>
                      {
                          ["sql"] = JsonSerializer.SerializeToElement("<sql>"),
                      },
                      Caller = new ServerToolCaller20260120 { ToolID = "srvtoolu_abc123" }
                  }
              }
          },
          new UserMessageParam
          {
              Content = new List<ContentBlockParam>
              {
                  new ToolResultBlockParam
                  {
                      ToolUseID = "toolu_def456",
                      Content = "[{\"customer_id\": \"C1\", \"revenue\": 45000}, {\"customer_id\": \"C2\", \"revenue\": 38000}, ...]"
                  }
              }
          }
      ],
      // Same tools array as the original request
      Tools = [
          new CodeExecutionTool20260120(),
          new ToolUnion(new Tool()
          {
              Name = "query_database",
              Description = "Execute a SQL query against the sales database. Returns a list of rows as JSON objects.",
              InputSchema = new InputSchema()
              {
                  Properties = new Dictionary<string, JsonElement>
                  {
                      ["sql"] = JsonSerializer.SerializeToElement(new { type = "string", description = "SQL query to execute" }),
                  },
                  Required = ["sql"],
              },
              AllowedCallers = ["code_execution_20260120"]
          }),
      ]
  };

  var message = await client.Messages.Create(parameters);
  Console.WriteLine(message);
  ```

  ```go Go
  client := anthropic.NewClient()

  response, err := client.Messages.New(context.TODO(), anthropic.MessageNewParams{
  	Model:     anthropic.ModelClaudeOpus5_6,
  	MaxTokens: 4096,
  	Container: anthropic.MessageCreateParamsContainerUnion{
  		OfString: anthropic.String("container_xyz789"),
  	},
  	Messages: []anthropic.MessageParam{
  		anthropic.NewUserMessage(anthropic.NewTextBlock("Query customer purchase history from the last quarter and identify our top 5 customers by revenue")),
  		anthropic.NewAssistantMessage(
  			anthropic.NewTextBlock("I'll query the purchase history and analyze the results."),
  			anthropic.NewServerToolUseBlock("srvtoolu_abc123", map[string]any{"code": "..."}, anthropic.ServerToolUseBlockParamNameCodeExecution),
  			anthropic.ContentBlockParamUnion{OfToolUse: &anthropic.ToolUseBlockParam{
  				ID:    "toolu_def456",
  				Name:  "query_database",
  				Input: map[string]any{"sql": "<sql>"},
  				Caller: anthropic.ToolUseBlockParamCallerUnion{
  					OfCodeExecution20260120: &anthropic.ServerToolCaller20260120Param{
  						ToolID: "srvtoolu_abc123",
  					},
  				},
  			}},
  		),
  		anthropic.NewUserMessage(anthropic.ContentBlockParamUnion{OfToolResult: &anthropic.ToolResultBlockParam{
  			ToolUseID: "toolu_def456",
  			Content: []anthropic.ToolResultBlockParamContentUnion{
  				{OfText: &anthropic.TextBlockParam{
  					Text: `[{"customer_id": "C1", "revenue": 45000}, {"customer_id": "C2", "revenue": 38000}, ...]`,
  				}},
  			},
  		}}),
  	},
  	// Same tools array as the original request
  	Tools: []anthropic.ToolUnionParam{
  		{OfCodeExecutionTool20260120: &anthropic.CodeExecutionTool20260120Param{}},
  		{OfTool: &anthropic.ToolParam{
  			Name:        "query_database",
  			Description: anthropic.String("Execute a SQL query against the sales database. Returns a list of rows as JSON objects."),
  			InputSchema: anthropic.ToolInputSchemaParam{
  				Properties: map[string]any{
  					"sql": map[string]any{
  						"type":        "string",
  						"description": "SQL query to execute",
  					},
  				},
  				Required: []string{"sql"},
  			},
  			AllowedCallers: []string{"code_execution_20260120"},
  		}},
  	},
  })
  if err != nil {
  	log.Fatal(err)
  }
  fmt.Println(response.RawJSON())
  ```

  ```java Java
  import com.anthropic.models.messages.CodeExecutionTool20260120;
  // ...

  void main() {
      AnthropicClient client = AnthropicOkHttpClient.fromEnv();

      MessageCreateParams params = MessageCreateParams.builder()
          .model(Model.CLAUDE_OPUS_5_6)
          .maxTokens(4096L)
          .container("container_xyz789")
          .addUserMessage("Query customer purchase history from the last quarter and identify our top 5 customers by revenue")
          .addAssistantMessageOfContentBlockParams(List.of(
              ContentBlockParam.ofText(
                  TextBlockParam.builder()
                      .text("I'll query the purchase history and analyze the results.")
                      .build()),
              ContentBlockParam.ofServerToolUse(
                  ServerToolUseBlockParam.builder()
                      .id("srvtoolu_abc123")
                      .name(ServerToolUseBlockParam.Name.CODE_EXECUTION)
                      .input(JsonValue.from(Map.of("code", "...")))
                      .build()),
              ContentBlockParam.ofToolUse(
                  ToolUseBlockParam.builder()
                      .id("toolu_def456")
                      .name("query_database")
                      .input(JsonValue.from(Map.of("sql", "<sql>")))
                      .codeExecution20260120Caller("srvtoolu_abc123")
                      .build())
          ))
          .addUserMessageOfContentBlockParams(List.of(
              ContentBlockParam.ofToolResult(
                  ToolResultBlockParam.builder()
                      .toolUseId("toolu_def456")
                      .content("[{\"customer_id\": \"C1\", \"revenue\": 45000}, {\"customer_id\": \"C2\", \"revenue\": 38000}, ...]")
                      .build())
          ))
          // Same tools array as the original request
          .addTool(CodeExecutionTool20260120.builder().build())
          .addTool(Tool.builder()
              .name("query_database")
              .description("Execute a SQL query against the sales database. Returns a list of rows as JSON objects.")
              .inputSchema(InputSchema.builder()
                  .properties(JsonValue.from(Map.of(
                      "sql", Map.of(
                          "type", "string",
                          "description", "SQL query to execute"
                      )
                  )))
                  .putAdditionalProperty("required", JsonValue.from(List.of("sql")))
                  .build())
              .allowedCallers(List.of(Tool.AllowedCaller.of("code_execution_20260120")))
              .build())
          .build();

      Message response = client.messages().create(params);
      IO.println(response);
  }
  ```

  ```php PHP
  $client = new Client();

  $message = $client->messages->create(
      maxTokens: 4096,
      messages: [
          [
              'role' => 'user',
              'content' => 'Query customer purchase history from the last quarter and identify our top 5 customers by revenue',
          ],
          [
              'role' => 'assistant',
              'content' => [
                  [
                      'type' => 'text',
                      'text' => "I'll query the purchase history and analyze the results.",
                  ],
                  [
                      'type' => 'server_tool_use',
                      'id' => 'srvtoolu_abc123',
                      'name' => 'code_execution',
                      'input' => ['code' => '...'],
                  ],
                  [
                      'type' => 'tool_use',
                      'id' => 'toolu_def456',
                      'name' => 'query_database',
                      'input' => ['sql' => '<sql>'],
                      'caller' => [
                          'type' => 'code_execution_20260120',
                          'tool_id' => 'srvtoolu_abc123',
                      ],
                  ],
              ],
          ],
          [
              'role' => 'user',
              'content' => [
                  [
                      'type' => 'tool_result',
                      'tool_use_id' => 'toolu_def456',
                      'content' => '[{"customer_id": "C1", "revenue": 45000}, {"customer_id": "C2", "revenue": 38000}, ...]',
                  ],
              ],
          ],
      ],
      model: Model::CLAUDE_OPUS_5_6,
      container: 'container_xyz789',
      // Same tools array as the original request
      tools: [
          [
              'type' => 'code_execution_20260120',
              'name' => 'code_execution',
          ],
          [
              'name' => 'query_database',
              'description' => 'Execute a SQL query against the sales database. Returns a list of rows as JSON objects.',
              'input_schema' => [
                  'type' => 'object',
                  'properties' => [
                      'sql' => [
                          'type' => 'string',
                          'description' => 'SQL query to execute',
                      ],
                  ],
                  'required' => ['sql'],
              ],
              'allowed_callers' => ['code_execution_20260120'],
          ],
      ],
  );

  echo $message;
  ```

  ```ruby Ruby
  client = Anthropic::Client.new

  message = client.messages.create(
    model: Anthropic::Model::CLAUDE_OPUS_5_6,
    max_tokens: 4096,
    container: "container_xyz789",
    messages: [
      {
        role: "user",
        content: "Query customer purchase history from the last quarter and identify our top 5 customers by revenue"
      },
      {
        role: "assistant",
        content: [
          {
            type: "text",
            text: "I'll query the purchase history and analyze the results."
          },
          {
            type: "server_tool_use",
            id: "srvtoolu_abc123",
            name: "code_execution",
            input: { code: "..." }
          },
          {
            type: "tool_use",
            id: "toolu_def456",
            name: "query_database",
            input: { sql: "<sql>" },
            caller: {
              type: "code_execution_20260120",
              tool_id: "srvtoolu_abc123"
            }
          }
        ]
      },
      {
        role: "user",
        content: [
          {
            type: "tool_result",
            tool_use_id: "toolu_def456",
            content: '[{"customer_id": "C1", "revenue": 45000}, {"customer_id": "C2", "revenue": 38000}, ...]'
          }
        ]
      }
    ],
    # Same tools array as the original request
    tools: [
      {
        type: "code_execution_20260120",
        name: "code_execution"
      },
      {
        name: "query_database",
        description: "Execute a SQL query against the sales database. Returns a list of rows as JSON objects.",
        input_schema: {
          type: "object",
          properties: {
            sql: {
              type: "string",
              description: "SQL query to execute"
            }
          },
          required: ["sql"]
        },
        allowed_callers: ["code_execution_20260120"]
      }
    ]
  )

  puts message
  ```

  ```rust Rust
  // cargo add anthropic schemars --features anthropic/schemars
  #[derive(JsonSchema)]
  struct QueryDatabase {
      /// SQL query to execute
      sql: String,
  }

  #[tokio::main]
  async fn main() -> anthropic::Result<()> {
      let client = Client::from_env()?;

      let description =
          "Execute a SQL query against the sales database. Returns a list of rows as JSON objects.";
      let query_database = Tool::for_type::<QueryDatabase>("query_database")
          .description(description)
          .allowed_callers([AllowedCaller::CodeExecution20260120]);

      let prompt = "Query customer purchase history from the last quarter and identify our top 5 \
          customers by revenue";
      let code = ContentBlockParam::server_tool_use(
          "srvtoolu_abc123",
          json!({ "code": "..." }),
          ServerToolUseBlockParamName::CodeExecution,
      );
      let caller = ToolUseBlockParamCaller::code_execution_20260120("srvtoolu_abc123");
      let call = ToolUseBlockParam::builder()
          .id("toolu_def456")
          .name("query_database")
          .input(json!({ "sql": "<sql>" }))
          .caller(caller)
          .build();
      let rows = concat!(
          r#"[{"customer_id": "C1", "revenue": 45000}, "#,
          r#"{"customer_id": "C2", "revenue": 38000}, ...]"#
      );
      let messages = [
          MessageParam::user(prompt),
          MessageParam::assistant([
              ContentBlockParam::text("I'll query the purchase history and analyze the results."),
              code,
              call.into(),
          ]),
          MessageParam::user([ContentBlockParam::tool_result("toolu_def456", rows)]),
      ];

      let params = MessageCreateParams::builder()
          .model(Model::ClaudeOpus5_6)
          .max_tokens(4096)
          .messages(messages)
          .container("container_xyz789") // Reuse the container
          // Same tools array as the original request
          .add_tool(CodeExecutionTool20260120::new())
          .add_tool(query_database)
          .build();
      let response = client.messages().create(params).await?;
      println!("{response:#?}");
      Ok(())
  }
  ```
</CodeGroup>

### Step 4: Next tool call or completion

The code picks up where it paused and processes your result. Each continuation response either pauses again with more programmatic `tool_use` blocks, or completes the code execution and lets Claude continue the turn (Step 5). Check `stop_reason` and each `tool_use` block’s `caller` to tell the two apart. A response that pauses for you has `stop_reason: "tool_use"` and a `tool_use` block whose `caller` names a code execution version. In that case, repeat Step 3 with a `tool_result` for every pending programmatic call in one user message.

### Step 5: Final response

Once the code execution completes, Claude provides the final response:

```json Output
{
  "content": [
    {
      "type": "code_execution_tool_result",
      "tool_use_id": "srvtoolu_abc123",
      "content": {
        "type": "code_execution_result",
        "stdout": "Top 5 customers: [{'customer_id': 'C1', 'revenue': 45000}, {'customer_id': 'C2', 'revenue': 38000}, {'customer_id': 'C5', 'revenue': 32000}, {'customer_id': 'C8', 'revenue': 28500}, {'customer_id': 'C3', 'revenue': 24000}]",
        "stderr": "",
        "return_code": 0,
        "content": []
      }
    },
    {
      "type": "text",
      "text": "I've analyzed the purchase history from last quarter. Your top 5 customers generated $167,500 in total revenue, with Customer C1 leading at $45,000."
    }
  ],
  "stop_reason": "end_turn"
}
```

## Advanced patterns

### Batch processing with loops

Claude can write code that processes multiple items efficiently:

```python
regions = ["West", "East", "Central", "North", "South"]
results = {}
for region in regions:
    rows = json.loads(await query_database({"sql": f"<sql for {region}>"}))
    results[region] = sum(row["revenue"] for row in rows)

# Process results programmatically
top_region = max(results.items(), key=lambda item: item[1])
print(f"Top region: {top_region[0]} with ${top_region[1]:,} in revenue")
```

This pattern:

* Reduces model round trips from N (one for each region) to 1
* Processes large result sets programmatically before returning to Claude
* Saves tokens by only returning aggregated conclusions instead of raw data

### Early termination

Claude can stop processing as soon as success criteria are met:

```python
endpoints = ["us-east", "eu-west", "apac"]
for endpoint in endpoints:
    status = await check_health({"endpoint": endpoint})
    if status == "healthy":
        print(f"Found healthy endpoint: {endpoint}")
        break  # Stop early, don't check remaining
```

### Conditional tool selection

```python
path = "/tmp/example.txt"
file_info = json.loads(await get_file_info({"path": path}))
if file_info["size"] < 10000:
    content = await read_full_file({"path": path})
else:
    content = await read_file_summary({"path": path})
print(content)
```

### Data filtering

```python
server_id = "srv-01"
log_text = await fetch_logs({"server_id": server_id})
errors = [line for line in log_text.splitlines() if "ERROR" in line]
print(f"Found {len(errors)} errors")
for error in errors[-10:]:  # Only return last 10 errors
    print(error)
```

## Response format

### Programmatic tool call

When code execution calls a tool:

```json
{
  "type": "tool_use",
  "id": "toolu_abc123",
  "name": "query_database",
  "input": { "sql": "<sql>" },
  "caller": {
    "type": "code_execution_20260120",
    "tool_id": "srvtoolu_xyz789"
  }
}
```

### Tool result handling

Your tool result is passed back to the running code:

```json
{
  "role": "user",
  "content": [
    {
      "type": "tool_result",
      "tool_use_id": "toolu_abc123",
      "content": "[{\"customer_id\": \"C1\", \"revenue\": 45000, \"orders\": 23}, {\"customer_id\": \"C2\", \"revenue\": 38000, \"orders\": 18}, ...]"
    }
  ]
}
```

### Code execution completion

When all tool calls are satisfied and code completes:

```json
{
  "type": "code_execution_tool_result",
  "tool_use_id": "srvtoolu_xyz789",
  "content": {
    "type": "code_execution_result",
    "stdout": "Analysis complete. Top 5 customers identified from 847 total records.",
    "stderr": "",
    "return_code": 0,
    "content": []
  }
}
```

## Error handling

### Common errors

| Error | Where it appears | Description | Solution |
| ----- | ----- | ----- | ----- |
| `invalid_tool_input` | `error_code` on the `code_execution_tool_result` error block in the response | Invalid parameters were passed to the code execution tool | See the [code execution tool errors](https://platform.claude.com/docs/en/agents-and-tools/tool-use/code-execution-tool#errors) |
| `invalid_request_error` (on `tool_choice`) | HTTP 400 error response | `tool_choice` names a tool whose `allowed_callers` does not include `"direct"` | Either add `"direct"` to that tool’s `allowed_callers`, or remove the tool from `tool_choice` and let Claude call it from code |

### Container expiration during tool call

If your tool result doesn’t arrive within about 4 minutes, the pending call raises a `TimeoutError` inside Claude’s running code. Claude receives the error in `stderr` and typically retries the call:

```json
{
  "type": "code_execution_tool_result",
  "tool_use_id": "srvtoolu_abc123",
  "content": {
    "type": "code_execution_result",
    "stdout": "",
    "stderr": "TimeoutError: Calling tool ['query_database'] timed out (no response after 270s).",
    "return_code": 0,
    "content": []
  }
}
```

To prevent timeouts:

* Implement timeouts for your tool execution.
* Consider breaking long operations into smaller chunks.

### Tool execution errors

If your tool returns an error:

```json
{
  "type": "tool_result",
  "tool_use_id": "toolu_abc123",
  "content": "Error: Query timeout - table lock exceeded 30 seconds"
}
```

Claude’s code receives this error and can handle it appropriately.

## Constraints and limitations

### Feature incompatibilities

* **Structured outputs:** Tools with `strict: true` are not supported with programmatic calling.
* **Tool choice:** You cannot force programmatic calling of a specific tool through `tool_choice`.
* **Parallel tool use:** `disable_parallel_tool_use: true` is not supported with programmatic calling.

### Input schema limitations

Custom tools whose `input_schema` contains a recursive `$ref` (a reference cycle, such as a schema that refers to itself) cannot be enabled for programmatic calling. Including a code execution tool version in `allowed_callers` for such a tool causes the request to fail with a `400 invalid_request_error` whose message contains `Circular $ref detected`. The same schema is accepted for direct tool calling.

To work around this, do one of the following:

* Keep the tool direct-only by omitting `allowed_callers` (or setting it to `["direct"]`). Other tools in the same request can still use programmatic calling.
* Remove the cycle from the schema. For example, unroll the recursion to a fixed depth and describe any deeper nesting in the `description` of the innermost level, or replace the recursive property with a plain `{"type": "object"}` whose `description` explains the expected shape.

### Tool restrictions

The following tools cannot be called programmatically:

* Tools provided by an [MCP connector](https://platform.claude.com/docs/en/agents-and-tools/mcp-connector)
* The [computer use](https://platform.claude.com/docs/en/agents-and-tools/tool-use/computer-use-tool) and [browser use](https://platform.claude.com/docs/en/agents-and-tools/tool-use/browser-use-tool) toolsets (`computer_toolset_20260801` and `browser_toolset_20260801`), whose `allowed_callers` field accepts only `"direct"`

### Message formatting restrictions

When responding to programmatic tool calls, there are strict formatting requirements:

**Tool result only responses:** If there are pending programmatic tool calls waiting for results, your response message must contain **only** `tool_result` blocks. You cannot include any text content, even after the tool results.

Invalid (cannot include text when responding to programmatic tool calls):

```json
{
  "role": "user",
  "content": [
    {
      "type": "tool_result",
      "tool_use_id": "toolu_01",
      "content": "[{\"customer_id\": \"C1\", \"revenue\": 45000}]"
    },
    { "type": "text", "text": "What should I do next?" }
  ]
}
```

Valid (only tool results when responding to programmatic tool calls):

```json
{
  "role": "user",
  "content": [
    {
      "type": "tool_result",
      "tool_use_id": "toolu_01",
      "content": "[{\"customer_id\": \"C1\", \"revenue\": 45000}]"
    }
  ]
}
```

This restriction only applies when responding to programmatic (code execution) tool calls. For regular client-side tool calls, you can include text content after tool results.

**Text-only tool result content:** The `content` of each `tool_result` that answers a programmatic call must be a string or `text` blocks. Image, document, and other content block types are rejected.

### Rate limits

Programmatic tool calls are subject to the same rate limits as regular tool calls. Each tool call from code execution counts toward those limits individually.

### Validate tool results before use

When implementing user-defined tools that Claude calls programmatically:

* **Tool results are returned as strings:** They can contain any content, including code snippets or executable commands that might be processed by the execution environment.
* **Validate external tool results:** If your tool returns data from external sources or accepts user input, be aware of code injection risks if the output is interpreted or run as code.

## Token efficiency

Programmatic tool calling reduces token consumption in three ways:

* **Tool results from programmatic calls are not added to Claude’s context:** Only the final code output is.
* **Intermediate processing occurs in code:** Filtering, aggregation, and other transformations don’t consume model tokens.
* **Multiple tool calls in one code execution:** This reduces overhead compared to separate model turns.

For example, calling 10 tools directly uses roughly 10 times the tokens of calling them programmatically and returning a summary.

In Anthropic’s internal evaluations on a production Claude model:

* On a 75-tool project-management agent benchmark, enabling programmatic tool calling reduced billed input tokens by roughly 38 percent with no change in task accuracy.
* On [τ²-bench](https://arxiv.org/abs/2506.07982) (airline, retail, and telecom domains), where each turn makes one or two sequential tool calls, programmatic tool calling left scores unchanged and cost roughly 8 percent more. Sequential single-call workflows do not benefit.
* Across production API traffic, requests whose `tools` array contains 10 to 49 tool definitions see typical token savings of 20 to 40 percent with programmatic tool calling enabled.

Actual savings vary with workload shape. See [When to use programmatic calling](https://platform.claude.com/docs/en/agents-and-tools/tool-use/programmatic-tool-calling#when-to-use-programmatic-calling).

## Usage and pricing

Programmatic tool calling uses the same pricing as code execution. See the [code execution pricing](https://platform.claude.com/docs/en/agents-and-tools/tool-use/code-execution-tool#usage-and-pricing) for details.

<Note>
  Token counting for programmatic tool calls: Tool results from programmatic calls do not count toward your input/output token usage. Only the final code execution result and Claude’s response count.
</Note>

## Best practices

### Tool design

* **Provide detailed output descriptions:** Because Claude deserializes tool results in code, document the format (JSON structure and field types).
* **Return structured data:** JSON or other machine-readable formats work best for programmatic processing.
* **Keep responses concise:** Return only necessary data to minimize processing overhead.

### When to use programmatic calling

Programmatic tool calling trades a small fixed overhead (container startup, script generation) for large savings on tool-result tokens and model round trips. Whether that trade is worthwhile depends on workload shape.

**Strong fit:**

* Fan-out or parallel operations across many items (for example, checking 50 endpoints or looking up 20 records)
* Large tool results that can be filtered, aggregated, or summarized before reaching Claude’s context
* Agentic search and retrieval, where iterative querying and result filtering dominate the workflow

**Weak fit:**

* Strictly sequential workflows where each call depends on Claude reasoning over the previous result, because the script cannot skip the model round trip in that case
* A small number of tool calls with small responses, especially on the first turn of a conversation, where container and script overhead can exceed the savings
* Tools that require immediate user feedback between calls

If you are unsure, measure billed input tokens with and without `allowed_callers` on a representative sample of your traffic before enabling it broadly.

### Performance optimization

* **Reuse containers** when making multiple related requests to maintain state.
* **Batch similar operations** in a single code execution when possible.

## Troubleshooting

### Common issues

**`invalid_request_error` when setting `tool_choice`**

* `tool_choice` cannot name a tool whose `allowed_callers` omits `"direct"`. Either add `"direct"` to that tool’s `allowed_callers`, or remove the tool from `tool_choice` and let Claude call it from code.

**Container expiration**

* Respond to each programmatic tool call as soon as you can. Don’t treat the paused response’s `expires_at` timestamp as your deadline: it falls after the call times out. Claude’s code stops waiting for a result after about 4 minutes.
* Consider implementing faster tool execution.

**Tool result not parsed correctly**

* Ensure your tool returns string data that Claude can deserialize.
* Provide clear output format documentation in your tool description.

### Debugging tips

1. **Log all tool calls and results** to track the flow.
2. **Check the `caller` field** to confirm a programmatic call.
3. **Monitor container IDs** to ensure proper reuse.
4. **Test tools independently** before enabling programmatic calling.

## Why programmatic tool calling works

Claude is trained on large amounts of code, so presenting tools as callable Python functions lets it use that strength:

* **Tool composition:** Chained calls, loops, and conditionals are ordinary Python control flow instead of a series of model round trips.
* **Result processing:** Claude’s code filters and aggregates large tool outputs, or writes them to files, and only the final output enters the context window.
* **Latency:** The model is not re-sampled between the tool calls inside one code execution.

## Alternative implementations

Programmatic tool calling is a generalizable pattern that can also be implemented on your own infrastructure. Here’s how the approaches compare:

### Client-side direct execution

Provide Claude with a code execution tool and describe what functions are available in that environment. When Claude calls the tool with code, your application runs it locally where those functions are defined.

**Advantages:**

* Minimal re-architecting of your application
* Full control over the environment and instructions

**Disadvantages:**

* Runs untrusted code outside of a sandbox
* Tool calls can be vectors for code injection

**Use when:** Your application can safely run arbitrary code, you want the smallest implementation, and Anthropic’s managed offering doesn’t fit your needs.

### Self-managed sandboxed execution

Same approach from Claude’s perspective, but code runs in a sandboxed container with security restrictions (for example, no network egress). If your tools require external resources, you’ll need a protocol for running tool calls outside the sandbox.

**Advantages:**

* Safe programmatic tool calling on your own infrastructure
* Full control over the execution environment

**Disadvantages:**

* Complex to build and maintain
* Requires managing both infrastructure and inter-process communication

**Use when:** Security is critical and Anthropic’s managed solution doesn’t fit your requirements.

### Anthropic-managed execution

Anthropic’s programmatic tool calling is a managed version of sandboxed execution with an opinionated Python environment tuned for Claude. Anthropic handles container management, code execution, and secure tool call communication.

**Advantages:**

* Safe and secure by default
* Enabled with a tool definition, with no infrastructure to run
* Environment and instructions optimized for Claude

**Use when:** You’re on a [supported platform and model](https://platform.claude.com/docs/en/agents-and-tools/tool-use/programmatic-tool-calling#feature-availability) and don’t need to run your own execution environment.

## Data retention

Programmatic tool calling is built on the code execution infrastructure and uses the same sandbox containers. Container data, including execution artifacts and outputs, is retained for up to 30 days.

## Next steps

<CardGroup cols={2}>
  <Card title="Fine-grained tool streaming" icon="bolt" href="https://platform.claude.com/docs/en/agents-and-tools/tool-use/fine-grained-tool-streaming">
    Stream tool inputs without server-side JSON buffering for latency-sensitive applications.
  </Card>

  <Card title="Code execution tool" icon="code" href="https://platform.claude.com/docs/en/agents-and-tools/tool-use/code-execution-tool">
    Run Python and Bash code in a sandboxed container to analyze data, generate files, and iterate on solutions.
  </Card>

  <Card title="Tool use with Claude" icon="wrench" href="https://platform.claude.com/docs/en/agents-and-tools/tool-use/overview">
    Connect Claude to external tools and APIs. See where tools run, when Claude calls them, and which tool fits your task.
  </Card>

  <Card title="Define tools" icon="hammer" href="https://platform.claude.com/docs/en/agents-and-tools/tool-use/define-tools">
    Specify tool schemas, write effective descriptions, and control when Claude calls your tools.
  </Card>
</CardGroup>

## Availability

Programmatic tool calling is available on select models.

### API support

* **[Managed Agents](https://platform.claude.com/docs/en/managed-agents/overview)**: Not available.

#### Claude API

| API | Status | Models |
| ----- | ----- | ----- |
| [Messages API](https://platform.claude.com/docs/en/build-with-claude/working-with-messages) | Available | [Claude Fable 5.2](https://platform.claude.com/docs/en/models/fable-5-2/overview), [Claude Mythos 5.2](https://platform.claude.com/docs/en/models/mythos-5-2/overview), [Claude Fable 5.1](https://platform.claude.com/docs/en/models/fable-5-1/overview), [Claude Mythos 5.1](https://platform.claude.com/docs/en/models/mythos-5-1/overview), [Claude Fable 5](https://platform.claude.com/docs/en/models/fable-5/overview), [Claude Mythos 5](https://platform.claude.com/docs/en/models/mythos-5/overview), Claude Mythos Preview, [Claude Opus 5.6](https://platform.claude.com/docs/en/models/opus-5-6/overview), [Claude Opus 5.5](https://platform.claude.com/docs/en/models/opus-5-5/overview), [Claude Opus 5](https://platform.claude.com/docs/en/models/opus-5/overview), [Claude Opus 4.8](https://platform.claude.com/docs/en/models/opus-4-8/overview), [Claude Opus 4.7](https://platform.claude.com/docs/en/models/opus-4-7/overview), [Claude Opus 4.6](https://platform.claude.com/docs/en/models/opus-4-6/overview), [Claude Opus 4.5](https://platform.claude.com/docs/en/models/opus-4-5/overview), [Claude Sonnet 5.6](https://platform.claude.com/docs/en/models/sonnet-5-6/overview), [Claude Sonnet 5.5](https://platform.claude.com/docs/en/models/sonnet-5-5/overview), [Claude Sonnet 5](https://platform.claude.com/docs/en/models/sonnet-5/overview), [Claude Sonnet 4.6](https://platform.claude.com/docs/en/models/sonnet-4-6/overview), [Claude Haiku 5.5](https://platform.claude.com/docs/en/models/haiku-5-5/overview) |

#### [Claude Platform on AWS](https://platform.claude.com/docs/en/build-with-claude/claude-platform-on-aws)

| API | Status | Models |
| ----- | ----- | ----- |
| [Messages API](https://platform.claude.com/docs/en/build-with-claude/working-with-messages) | Available | Claude Fable 5.2, Claude Fable 5.1, Claude Fable 5, Claude Opus 5.6, Claude Opus 5.5, Claude Opus 5, Claude Opus 4.8, Claude Opus 4.7, Claude Opus 4.6, Claude Opus 4.5, Claude Sonnet 5.6, Claude Sonnet 5.5, Claude Sonnet 5, Claude Sonnet 4.6, Claude Haiku 5.5 |

#### [Claude Models on Google Cloud (Anthropic managed)](https://platform.claude.com/docs/en/build-with-claude/claude-models-on-google-cloud/anthropic-managed), [Microsoft Foundry (hosted on Anthropic)](https://platform.claude.com/docs/en/build-with-claude/claude-in-microsoft-foundry)

| API | Status | Models |
| ----- | ----- | ----- |
| [Messages API](https://platform.claude.com/docs/en/build-with-claude/working-with-messages) | Available | Claude Fable 5.2, Claude Mythos 5.2, Claude Fable 5.1, Claude Mythos 5.1, Claude Fable 5, Claude Mythos 5, Claude Opus 5.6, Claude Opus 5.5, Claude Opus 5, Claude Opus 4.8, Claude Opus 4.7, Claude Opus 4.6, Claude Opus 4.5, Claude Sonnet 5.6, Claude Sonnet 5.5, Claude Sonnet 5, Claude Sonnet 4.6, Claude Haiku 5.5 |

### Data handling

[Data handling overview](https://platform.claude.com/docs/en/manage-claude/api-and-data-retention#feature-eligibility)

| Item | Zero data retention | HIPAA |
| ----- | ----- | ----- |
| Status | Not eligible | Not eligible |
| Details | Built on code execution containers; data retained up to 30 days. [Learn more](https://platform.claude.com/docs/en/agents-and-tools/tool-use/programmatic-tool-calling#data-retention) | — |

Applicable endpoints:

* `/v1/messages` with `code_execution` tool