---
title: Tool combinations
url: https://platform.claude.com/docs/en/agents-and-tools/tool-use/tool-combinations
description: Common Anthropic tool pairings for research agents, coding agents, and long-running agents.
---

Anthropic-provided tools are designed to work together. Common agent patterns pair tools that cover complementary stages of a workflow: one tool gathers or discovers, another processes or acts. The following combinations are starting points, not prescriptions. Mix them to fit your task.

Each snippet shows only the `tools` array. See [Handle tool calls](https://platform.claude.com/docs/en/agents-and-tools/tool-use/handle-tool-calls) for the full request shape.

## Research agent: web\_search + code\_execution

Search finds sources; code execution analyzes and synthesizes. Claude searches for data, then writes Python to process, tabulate, or visualize it. This pairing is a good fit for questions that require both up-to-date information and nontrivial computation over that information, such as “compare this quarter’s earnings across the top five cloud providers.”

```json
{
  "tools": [
    { "type": "web_search_20260209", "name": "web_search" },
    { "type": "code_execution_20260521", "name": "code_execution" }
  ]
}
```

The flow is typically search, then run code, then optionally search again if the first pass surfaced a gap. Code execution runs server-side, so there’s no client-side sandbox to manage.

## Coding agent: text\_editor + bash

The text editor reads and modifies files; bash runs tests and build commands. This is the canonical software-development loop: inspect the code, make an edit, run the tests, repeat. Both tools are client-executed, so your application controls which files and commands are accessible.

```json
{
  "tools": [
    { "type": "text_editor_20250728", "name": "str_replace_based_edit_tool" },
    { "type": "bash_20250124", "name": "bash" }
  ]
}
```

Pair this with a constrained working directory and a command allowlist if the agent operates on untrusted code. See [Text editor tool](https://platform.claude.com/docs/en/agents-and-tools/tool-use/text-editor-tool) and [Bash tool](https://platform.claude.com/docs/en/agents-and-tools/tool-use/bash-tool) for the execution contracts.

## Cite-then-fetch: web\_search + web\_fetch

Search surfaces candidate URLs; fetch retrieves full page content for the relevant ones. This avoids fetching everything upfront. Claude runs a search, inspects the snippets, picks the two or three results that actually look relevant, and fetches only those.

```json
{
  "tools": [
    { "type": "web_search_20260209", "name": "web_search" },
    { "type": "web_fetch_20260209", "name": "web_fetch" }
  ]
}
```

This pairing is useful when the answer lives in long-form content (documentation pages, articles, specifications) that a search snippet can’t fully capture. Fetch pulls the complete page so Claude can cite specific passages.

## Long-running agent: memory + any other tools

Memory persists state across conversations; the other tools do the work. Add memory to any agent that needs to remember prior sessions, such as a support agent that recalls a customer’s earlier issues or a project assistant that tracks decisions made last week.

```json
{
  "tools": [{ "type": "memory_20250818", "name": "memory" }]
}
```

Add your other tools alongside `memory` in the same array.

Memory is orthogonal to your other tools. It doesn’t change how they behave; it gives Claude a place to write down and later retrieve facts that would otherwise be lost when the context window resets. See [Memory tool](https://platform.claude.com/docs/en/agents-and-tools/tool-use/memory-tool) for the storage model.

## All-in-one: computer\_use

The computer use tool subsumes most others by operating a full desktop. Claude receives screenshots and issues mouse and keyboard actions, which means it can drive any application a human can. Use this when the task requires arbitrary GUI interaction that more specific tools can’t reach: legacy software without an API, visual verification steps, or workflows that span multiple desktop apps.

```json
{
  "tools": [{ "type": "computer_toolset_20260801" }]
}
```

The toolset entry takes no `name` or display dimensions: coordinates are expressed in the pixel space of the screenshots you return, and you can turn individual actions off through the entry’s `configs` field.

Computer use is the most general option and also the slowest, because Claude typically needs a fresh screenshot after each batch of actions. Prefer narrower tools when they cover your use case, and reach for computer use when nothing else fits. If the task stays inside a web browser, use the browser agent pattern in the next section. See [Computer use tool](https://platform.claude.com/docs/en/agents-and-tools/tool-use/computer-use-tool) for the sandbox setup.

## Browser agent: browser\_use

When the whole task occurs inside webpages (filling forms, reading page content, working across tabs), the browser use tool is a closer fit than computer use. Your application drives a browser it controls and returns screenshots or page state; Claude calls page-aware member tools such as `read_page`, `find`, `form_input`, and `get_page_text` alongside clicks and typing, so it can act on element references in addition to pixel coordinates.

```json
{
  "tools": [{ "type": "browser_toolset_20260801" }]
}
```

Like the computer use toolset, the entry takes no `name`, and you turn individual member tools off through its `configs` field. See [Browser use tool](https://platform.claude.com/docs/en/agents-and-tools/tool-use/browser-use-tool) for the execution contract.

## Next steps

<CardGroup cols={2}>
  <Card title="Tool reference" icon="book" href="https://platform.claude.com/docs/en/agents-and-tools/tool-use/tool-reference">
    Full catalog of Anthropic-provided tools with type strings and parameters.
  </Card>

  <Card title="Tool use overview" icon="map" href="https://platform.claude.com/docs/en/agents-and-tools/tool-use/overview">
    How tool use works and when to use Anthropic tools versus defining your own.
  </Card>
</CardGroup>