---
title: Tool reference
url: https://platform.claude.com/docs/en/agents-and-tools/tool-use/tool-reference
description: Directory of Anthropic-provided server tools, client tools, and client toolsets, plus reference for optional tool definition properties.
---

This page is a reference for the tools Anthropic provides and the optional properties you can set on any tool definition. For a conceptual introduction to tool use, see [Tool use with Claude](https://platform.claude.com/docs/en/agents-and-tools/tool-use/overview). For guidance on implementing tool use in your application, see [Define tools](https://platform.claude.com/docs/en/agents-and-tools/tool-use/define-tools).

## Anthropic-provided tools

Anthropic provides two kinds of tools: **server tools** that run on Anthropic’s infrastructure, and **client tools** where Anthropic defines the schema but your application handles execution. Both kinds appear in your request’s `tools` array alongside any user-defined tools.

| Tool | `type` | Execution | [Beta header](https://platform.claude.com/docs/en/api/beta-headers) |
| ----- | ----- | ----- | ----- |
| [Web search tool](https://platform.claude.com/docs/en/agents-and-tools/tool-use/web-search-tool) | `web_search_20260318`<br />`web_search_20260209`<br />`web_search_20250305` | Server | None |
| [Web fetch tool](https://platform.claude.com/docs/en/agents-and-tools/tool-use/web-fetch-tool) | `web_fetch_20260318`<br />`web_fetch_20260309`<br />`web_fetch_20260209`<br />`web_fetch_20250910` | Server | None |
| [Code execution tool](https://platform.claude.com/docs/en/agents-and-tools/tool-use/code-execution-tool) | `code_execution_20260521`<br />`code_execution_20260120`<br />`code_execution_20250825` | Server | None |
| [Advisor tool](https://platform.claude.com/docs/en/agents-and-tools/tool-use/advisor-tool) | `advisor_20260301` | Server | `advisor-tool-2026-03-01` |
| [Tool search tool](https://platform.claude.com/docs/en/agents-and-tools/tool-use/tool-search-tool) | `tool_search_tool_regex_20251119`<br />`tool_search_tool_bm25_20251119` | Server | None |
| [MCP connector](https://platform.claude.com/docs/en/agents-and-tools/mcp-connector) | `mcp_toolset` | Server | One that [your platform accepts](https://platform.claude.com/docs/en/agents-and-tools/mcp-connector#feature-availability):<br />`mcp-client-2026-11-21`<br />`mcp-client-2026-09-15`<br />`mcp-client-2025-11-20` |
| [Memory tool](https://platform.claude.com/docs/en/agents-and-tools/tool-use/memory-tool) | `memory_20250818` | Client | None |
| [Bash tool](https://platform.claude.com/docs/en/agents-and-tools/tool-use/bash-tool) | `bash_20250124` | Client | None |
| [Text editor tool](https://platform.claude.com/docs/en/agents-and-tools/tool-use/text-editor-tool) | `text_editor_20250728`<br />`text_editor_20250124` | Client | None |
| [Computer use tool](https://platform.claude.com/docs/en/agents-and-tools/tool-use/computer-use-tool) | `computer_toolset_20260801`<br />`computer_20251124`<br />`computer_20250124` | Client | None<br />`computer-use-2025-11-24`<br />`computer-use-2025-01-24` |
| [Browser use tool](https://platform.claude.com/docs/en/agents-and-tools/tool-use/browser-use-tool) | `browser_toolset_20260801` | Client | None |
| [Wait tool](https://platform.claude.com/docs/en/agents-and-tools/tool-use/make-tool-calls-async#declare-the-wait-tool) | `wait_20261101` | Client | None |

For model compatibility, see each tool’s page. Supported models vary by tool and by tool version. To check from your code whether a model accepts web search or code execution, see [Using the Models API](https://platform.claude.com/docs/en/models/overview#using-the-models-api).

The wait tool is part of [async tools](https://platform.claude.com/docs/en/agents-and-tools/tool-use/async-tools). That page lists its models, and [Make tool calls async](https://platform.claude.com/docs/en/agents-and-tools/tool-use/make-tool-calls-async) covers its use.

<Note>
  The tool search `type` values also accept undated aliases: `tool_search_tool_regex` and `tool_search_tool_bm25`. These resolve to the latest dated version.
</Note>

### Tool versioning

Most Anthropic-provided tools carry a `_YYYYMMDD` suffix in the `type` string. A new version is released when the tool’s behavior, schema, or model support changes. Older versions remain available so that existing integrations continue to work.

When a tool has multiple active versions, the relationship between them varies:

* **Capability-keyed:** `web_search_20260209` and `web_fetch_20260209` add dynamic content filtering over their predecessors; `web_fetch_20260309` adds a cache-bypass option; `web_search_20260318` and `web_fetch_20260318` add response-inclusion control. `code_execution_20260120` adds [programmatic tool calling](https://platform.claude.com/docs/en/agents-and-tools/tool-use/programmatic-tool-calling) from within the sandbox; `code_execution_20260521` discloses the per-cell time limit in the tool description. In each case, both the new and old versions are current; which one you use depends on whether you need the new capability.
* **Model-keyed:** `text_editor_20250728` is for Claude 4 and later models and `text_editor_20250124` is for earlier models. The version you use depends on the model you target.
* **Variant, not version:** `tool_search_tool_regex_20251119` and `tool_search_tool_bm25_20251119` are two search algorithms released together. Neither supersedes the other.
* **Legacy:** `code_execution_20250522` supports only Python. `code_execution_20250825` adds Bash and file operations.
* **Successor:** `computer_toolset_20260801` is the stable successor to the beta `computer_20251124` and `computer_20250124` versions, which are available on the models listed for them under [Earlier tool versions](https://platform.claude.com/docs/en/agents-and-tools/tool-use/computer-use-tool#earlier-tool-versions). `browser_toolset_20260801` is the first version of the browser use tool. Both are [client toolsets](https://platform.claude.com/docs/en/agents-and-tools/tool-use/tool-reference#client-toolsets).

The `mcp_toolset` type is not date-versioned; versioning is carried in the `anthropic-beta` header instead.

### Client toolsets

The [computer use tool](https://platform.claude.com/docs/en/agents-and-tools/tool-use/computer-use-tool) and [browser use tool](https://platform.claude.com/docs/en/agents-and-tools/tool-use/browser-use-tool) are Anthropic-defined client toolsets: one entry in `tools` declares a fixed set of member tools whose names, descriptions, and input schemas Anthropic defines, and your application runs every call. The entry takes no `name`, because the dated `type` fixes the member names. `configs`, `cache_control`, and `allowed_callers` (which accepts only `["direct"]`) are optional.

Client toolsets are Messages API tools. They aren’t currently available as agent tools in [Claude Managed Agents](https://platform.claude.com/docs/en/managed-agents/tools), which provides its own built-in agent toolset, MCP toolsets, and custom tools.

```json
{
  "type": "browser_toolset_20260801",
  "configs": {
    "javascript_exec": { "enabled": true }
  },
  "cache_control": { "type": "ephemeral" }
}
```

`configs` adjusts individual members:

* Keys are member names, and each value accepts only `enabled` and `defer_loading`.
* A member you omit keeps its defaults. An absent value, `{}`, and a restated default are equivalent.
* An unknown member name or any other field in a member’s value is rejected, as is a `configs` that disables every member (omit the entry instead).
* A disabled member is removed from the tools Claude receives. If Claude still names it, return an error `tool_result`.

Set `defer_loading` for each member, never on the entry, and give every enabled member the same value: under [tool search](https://platform.claude.com/docs/en/agents-and-tools/tool-use/tool-search-tool#deferred-tool-loading) the toolset loads and expands as one definition. When every enabled member defers, only a [tool search tool](https://platform.claude.com/docs/en/agents-and-tools/tool-use/tool-search-tool) that isn’t itself deferred can surface the toolset, so declare one in the same request. Don’t put `cache_control` on a toolset entry whose members defer; set the breakpoint on a non-deferred tool instead, because deferred definitions are not part of the cached prefix.

`cache_control` goes on the entry only; to learn where the breakpoint lands, including markers inside a batch action, see [Tool use with prompt caching](https://platform.claude.com/docs/en/agents-and-tools/tool-use/tool-use-with-prompt-caching#cache-control-on-tool-definitions).

**Handle member tool calls.** Claude calls a member with a `tool_use` block whose `name` is the member name and whose `toolset_name` is `computer` or `browser`; `input` holds that member’s parameters and no `action` field. Dispatch on the `toolset_name` and `name` pair, because a custom tool might share a member’s name and the two toolsets share names such as `screenshot`. Only member results echo `toolset_name`. Several member calls in one turn form a batch action that you run in order ([computer use](https://platform.claude.com/docs/en/agents-and-tools/tool-use/computer-use-tool#batch-actions), [browser use](https://platform.claude.com/docs/en/agents-and-tools/tool-use/browser-use-tool#batch-actions)). New members arrive only with a new dated `type`.

**Not supported on toolset entries.** The API rejects each of these with an `invalid_request_error`:

* `strict: true` or `input_examples`.
* `defer_loading` on the entry, or enabled members whose `defer_loading` values differ (set it for each member in `configs`, all to the same value).
* A code execution caller in `allowed_callers` (no [programmatic tool calling](https://platform.claude.com/docs/en/agents-and-tools/tool-use/programmatic-tool-calling)).
* The `fine-grained-tool-streaming-2025-05-14` beta header. When you stream, each member’s `input` arrives as one complete `input_json_delta`.
* A `tool_choice` of type `tool` that names the toolset or a member (use `auto`, `any`, or `none`).
* Two entries of the same toolset, or another tool that carries that toolset’s name: a tool named `computer` alongside `computer_toolset_20260801`, or a tool named `browser` alongside `browser_toolset_20260801`. The two toolsets can be declared together.

## Tool definition properties

Every tool in the `tools` array, including user-defined tools, accepts optional properties that control how the tool is loaded, who can call it, and how its inputs are validated. You can combine these properties, with two exceptions: a tool with `defer_loading: true` can’t also carry `cache_control`, and a user-defined tool with `strict: true` can’t list a code execution caller in `allowed_callers`.

| Property | Purpose | Available on |
| ----- | ----- | ----- |
| `cache_control` | Set a prompt-cache breakpoint at this tool definition. See [Prompt caching](https://platform.claude.com/docs/en/build-with-claude/prompt-caching). | All tools (on `computer_toolset_20260801` and `browser_toolset_20260801`, set it on the toolset entry itself, not inside member `configs`) |
| `strict` | Make tool names and inputs follow your tool definitions. See [Strict tool use](https://platform.claude.com/docs/en/agents-and-tools/tool-use/strict-tool-use). | All tools except `mcp_toolset`, `computer_toolset_20260801`, and `browser_toolset_20260801` |
| `defer_loading` | Exclude the tool from the initial system prompt; load it on demand when tool search returns a `tool_reference` for it. See [Tool search tool](https://platform.claude.com/docs/en/agents-and-tools/tool-use/tool-search-tool). | All tools (for `mcp_toolset`, see [MCP toolset configuration](https://platform.claude.com/docs/en/agents-and-tools/mcp-connector#mcp-toolset-configuration)). On the computer use and browser use toolsets, set it per member inside `configs`; see [Client toolsets](https://platform.claude.com/docs/en/agents-and-tools/tool-use/tool-reference#client-toolsets). |
| `allowed_callers` | Restrict which callers can call the tool. See [Programmatic tool calling](https://platform.claude.com/docs/en/agents-and-tools/tool-use/programmatic-tool-calling#the-allowed-callers-field). | All tools except `mcp_toolset` (on `computer_toolset_20260801` and `browser_toolset_20260801`, only `["direct"]` is accepted; see [Client toolsets](https://platform.claude.com/docs/en/agents-and-tools/tool-use/tool-reference#client-toolsets)) |
| `input_examples` | Provide example input objects to show Claude how to call the tool. See [Define tools](https://platform.claude.com/docs/en/agents-and-tools/tool-use/define-tools#providing-tool-use-examples). | User-defined and Anthropic-schema client tools, except `computer_toolset_20260801` and `browser_toolset_20260801`. Not available on server tools. |
| `eager_input_streaming` | Enable fine-grained input streaming (`true`) or keep standard buffered streaming (`false`) for this tool. See [Fine-grained tool streaming](https://platform.claude.com/docs/en/agents-and-tools/tool-use/fine-grained-tool-streaming). | User-defined tools only |

The wait tool is an exception to this table. Of the properties in it, the wait tool accepts only `cache_control`, and the API returns a 400 error for any of the others.

### `allowed_callers` values

`allowed_callers` is an array that accepts any combination of:

| Value | Meaning |
| ----- | ----- |
| `"direct"` | The model can call this tool directly in a `tool_use` block. This is the default if `allowed_callers` is omitted. |
| `"code_execution_20260120"` | Code running inside a `code_execution_20260120` or later sandbox can call this tool. |

Both `"code_execution_20260120"` and `"code_execution_20260521"` are accepted in `allowed_callers` and are interchangeable: a request using either code-execution tool version satisfies tools that list either caller. Response blocks always tag the caller as `code_execution_20260120` regardless of which version the request declared.

Omitting `"direct"` from the array (for example, `"allowed_callers": ["code_execution_20260120"]`) guides Claude to call the tool only from within code execution. The response’s `tool_use` block includes a `caller` field that identifies which caller called the tool. See [Programmatic tool calling](https://platform.claude.com/docs/en/agents-and-tools/tool-use/programmatic-tool-calling#the-allowed-callers-field) for the full treatment, including the `caller` response shape and error behavior.

### `defer_loading` and prompt caching

`defer_loading: true` preserves your prompt cache: tool search can load a deferred tool during a conversation without invalidating an existing cache entry. Put `cache_control` breakpoints on non-deferred tools. To learn how deferred tools keep the cache valid, see [`defer_loading` and cache preservation](https://platform.claude.com/docs/en/agents-and-tools/tool-use/tool-use-with-prompt-caching#defer-loading-and-cache-preservation).