---
title: Tool use with prompt caching
url: https://platform.claude.com/docs/en/agents-and-tools/tool-use/tool-use-with-prompt-caching
description: Cache tool definitions across turns and understand what invalidates your cache.
---

This page covers prompt caching for tool definitions: where to place `cache_control` breakpoints, how `defer_loading` preserves your cache, and what invalidates it. For general prompt caching, see [Prompt caching](https://platform.claude.com/docs/en/build-with-claude/prompt-caching).

## cache\_control on tool definitions

Place `cache_control: {"type": "ephemeral"}` on the last tool in your `tools` array. This caches the entire tool-definitions prefix, from the first tool through the marked breakpoint:

```json
{
  "tools": [
    {
      "name": "get_weather",
      "description": "Get the current weather in a given location",
      "input_schema": {
        "type": "object",
        "properties": {
          "location": { "type": "string" }
        },
        "required": ["location"]
      }
    },
    {
      "name": "get_time",
      "description": "Get the current time in a given time zone",
      "input_schema": {
        "type": "object",
        "properties": {
          "timezone": { "type": "string" }
        },
        "required": ["timezone"]
      },
      "cache_control": { "type": "ephemeral" }
    }
  ]
}
```

For `mcp_toolset`, the `cache_control` breakpoint lands on the last tool in the set. You don’t control tool order within an MCP toolset, so place the breakpoint on the `mcp_toolset` entry itself and the API applies it to the final expanded tool.

The [computer use](https://platform.claude.com/docs/en/agents-and-tools/tool-use/computer-use-tool) and [browser use](https://platform.claude.com/docs/en/agents-and-tools/tool-use/browser-use-tool) toolset entries follow the same rule: place `cache_control` on the toolset entry itself, and the breakpoint lands after the toolset’s definition. It isn’t accepted inside a member’s `configs` entry, because the toolset’s members load as one definition. Within a [batch action](https://platform.claude.com/docs/en/agents-and-tools/tool-use/computer-use-tool#batch-actions), a `cache_control` marker on any of the turn’s member `tool_use` or `tool_result` blocks is accepted and takes effect at the end of that batch, so several markers in one batch act as a single breakpoint. Each marker still counts toward the request’s limit of [four breakpoints](https://platform.claude.com/docs/en/build-with-claude/prompt-caching#when-to-use-multiple-breakpoints), so use at most one in any turn.

## defer\_loading and cache preservation

Deferred tools are not included in the system-prompt prefix. When the model discovers a deferred tool through [tool search](https://platform.claude.com/docs/en/agents-and-tools/tool-use/tool-search-tool), the definition is appended inline as a `tool_reference` block in the conversation history. The prefix is untouched, so prompt caching is preserved.

You can start a conversation with a small set of always-loaded tools (cached), let the model discover additional tools as needed, and keep the same cache hit across every turn.

On [Claude 5.5 and earlier models](https://platform.claude.com/docs/en/build-with-claude/structured-outputs/earlier-models#grammar-compilation-and-caching), `defer_loading` also acts independently of grammar construction for [strict mode](https://platform.claude.com/docs/en/agents-and-tools/tool-use/strict-tool-use). The grammar builds from the full list of tools regardless of which tools are deferred, so grammar caching is also preserved when tools load dynamically.

## What invalidates your cache

The cache follows a prefix hierarchy (`tools` → `system` → `messages`), so a change at one level invalidates that level and everything after it:

| Change | Invalidates |
| ----- | ----- |
| Modifying tool definitions | Entire cache (tools, system, messages) |
| Toggling web search or citations | System and messages caches |
| Changing `tool_choice` | Messages cache |
| Changing `disable_parallel_tool_use` | Messages cache |
| Toggling images present/absent | Messages cache |
| Changing thinking parameters | Messages cache always; tool and system caches too on models that render the thinking configuration ahead of them (see [Thinking context and caching](https://platform.claude.com/docs/en/build-with-claude/thinking/reference/context-and-caching#prompt-caching)) |
| Changing `output_config.effort` | Can invalidate the messages cache, and on some models the tool and system caches too (see [Thinking context and caching](https://platform.claude.com/docs/en/build-with-claude/thinking/reference/context-and-caching#prompt-caching)); sending the default explicitly equals omitting it |

<Note>
  If you need to vary `tool_choice` mid-conversation, consider placing cache breakpoints before the variation point.
</Note>

### Changes that can also cause a 400 error

On [models with preserved thinking](https://platform.claude.com/docs/en/build-with-claude/preserved-thinking/prefix-checks#outcomes), editing the tools, the system prompt, or an earlier message also invalidates the thinking blocks after the edit. For example, if you modify a tool definition or add the web search tool, a request that sends those blocks back can get a 400 error. To avoid the error, [change tools or instructions by appending a message](https://platform.claude.com/docs/en/build-with-claude/preserved-thinking/change-tools-or-instructions).

Changing `tool_choice` (java, php: `toolChoice`; csharp, go: `ToolChoice`) or the effort level [leaves thinking blocks valid](https://platform.claude.com/docs/en/build-with-claude/preserved-thinking/prefix-checks#what-doesnt-count), even when it invalidates the cache.

## Server tool results are cached automatically

When your request has prompt caching enabled and Claude uses a [server tool](https://platform.claude.com/docs/en/agents-and-tools/tool-use/server-tools) such as web search, web fetch, or code execution, the API automatically places a cache breakpoint on the server tool result before running the next iteration of the agentic loop. This lets later iterations within the same request read the growing prefix from cache instead of reprocessing it.

This automatic breakpoint always uses the default 5-minute TTL, independent of any TTL you set on your own `cache_control` markers. In the response `usage`, these writes appear under `cache_creation.ephemeral_5m_input_tokens`, so you might see 5-minute cache writes even when every `cache_control` you set uses a 1-hour TTL.

This behavior only applies when your request already has at least one `cache_control` marker. Requests without prompt caching do not receive the automatic breakpoint.

## Per-tool interaction table

| Tool | Caching considerations |
| ----- | ----- |
| [Web search](https://platform.claude.com/docs/en/agents-and-tools/tool-use/web-search-tool) | Enabling or disabling invalidates the system and messages caches |
| [Web fetch](https://platform.claude.com/docs/en/agents-and-tools/tool-use/web-fetch-tool) | Enabling or disabling invalidates the system and messages caches |
| [Code execution](https://platform.claude.com/docs/en/agents-and-tools/tool-use/code-execution-tool) | Container state is independent of prompt cache |
| [Tool search](https://platform.claude.com/docs/en/agents-and-tools/tool-use/tool-search-tool) | Discovered tools load as `tool_reference` blocks, preserving prefix cache |
| [Computer use](https://platform.claude.com/docs/en/agents-and-tools/tool-use/computer-use-tool) | Screenshot presence affects messages cache; `cache_control` goes on the toolset entry (see [cache\_control on tool definitions](https://platform.claude.com/docs/en/agents-and-tools/tool-use/tool-use-with-prompt-caching#cache-control-on-tool-definitions)) |
| [Browser use](https://platform.claude.com/docs/en/agents-and-tools/tool-use/browser-use-tool) | Screenshot presence affects messages cache; `cache_control` goes on the toolset entry (see [cache\_control on tool definitions](https://platform.claude.com/docs/en/agents-and-tools/tool-use/tool-use-with-prompt-caching#cache-control-on-tool-definitions)) |
| [Text editor](https://platform.claude.com/docs/en/agents-and-tools/tool-use/text-editor-tool) | Standard client tool, no special caching interaction |
| [Bash](https://platform.claude.com/docs/en/agents-and-tools/tool-use/bash-tool) | Standard client tool, no special caching interaction |
| [Memory](https://platform.claude.com/docs/en/agents-and-tools/tool-use/memory-tool) | Standard client tool, no special caching interaction |

## Next steps

<CardGroup cols={3}>
  <Card title="Prompt caching" icon="database" href="https://platform.claude.com/docs/en/build-with-claude/prompt-caching">
    Learn the full prompt caching model, including TTLs and pricing.
  </Card>

  <Card title="Tool search tool" icon="magnifying-glass" href="https://platform.claude.com/docs/en/agents-and-tools/tool-use/tool-search-tool">
    Load tools on demand without breaking your cache.
  </Card>

  <Card title="Tool reference" icon="book" href="https://platform.claude.com/docs/en/agents-and-tools/tool-use/tool-reference">
    Browse all available tools and their parameters.
  </Card>
</CardGroup>
